Claude Cookbook

Classification with Claude

Build classification systems with Claude using RAG and chain-of-thought for insurance tickets.

Garvan Doyle
Garvan Doyle
@GarvanD
Published on May 19, 2024
Was this page helpful?

Classification with Claude: Insurance Support Ticket Classifier

In this guide, you'll build a high-accuracy classification system that categorizes insurance support tickets into 10 categories. You'll learn how to progressively improve classification accuracy from 70% to 95%+ by combining prompt engineering, retrieval-augmented generation (RAG), and chain-of-thought reasoning.

By the end of this guide, you'll understand how to design classification systems that handle complex business rules, work with limited training data, and provide explainable results.

Prerequisites

  • Python 3.11+ with basic familiarity
  • Anthropic API key (get one here)
  • VoyageAI API key (optional - embeddings are pre-computed)
  • Understanding of classification problems

Setup

First, we will install the required packages

  • anthropic
  • voyageai
  • pandas
  • matplotlib
  • sklearn
  • numpy

We will also load the API keys from the environment and set our model name.

%%capture
%pip install -U anthropic voyageai pandas numpy matplotlib scikit-learn
# Setup our environment
import os
import anthropic
MODEL = "claude-haiku-5-5"
client = anthropic.Anthropic(
# This is the default and can be omitted
api_key=os.getenv("ANTHROPIC_API_KEY"),
)

Classification with Claude

Large Language Models (LLMs) have revolutionized the field of classification, particularly in areas where traditional machine learning systems have faced challenges. LLMs have demonstrated remarkable success in handling classification problems characterized by complex business rules and scenarios with low-quality or limited training data. Additionally, LLMs have the capability of providing natural language explanations and justifications for their actions, enhancing the interpretability and transparency of the classification process. By leveraging the power of LLMs, we can build classification systems that go beyond the capabilities of traditional machine learning approaches and excel in scenarios where data is scarce or business requirements are intricate.

In this guide, we will explore how LLMs can be leveraged to tackle advanced classification tasks. We will cover the following key components and steps:

  1. Data Preparation: We will begin by preparing our training and test data. The training data will be used to build the classification model, while the test data will be utilized to assess its performance. Proper data preparation is crucial to ensure the effectiveness of our classification system.

  2. Prompt Engineering: Prompt engineering plays a vital role in harnessing the power of LLMs for classification. We will design a prompt template that defines the structure and format of the prompts used for classification. The prompt template will incorporate the user query, class definitions, and relevant examples from the vector database. By carefully crafting the prompts, we can guide the LLM to generate accurate and contextually relevant classifications.

  3. Implementing Retrieval-Augmented Generation (RAG): To enhance the classification process, we will employ a vector database to store and efficiently retrieve embeddings of our training data. The vector database enables similarity searches, allowing us to find the most relevant examples for a given query. By augmenting the LLM with retrieved examples, we can provide additional context and improve the accuracy of the generated classifications.

  4. Testing and Evaluation: Once our classification system is built, we will rigorously test its performance using the transformed test data. We will iterate over the test queries, classify each query using the classification function, and compare the predicted categories with the expected categories. By analyzing the classification results, we can evaluate the effectiveness of our system and identify areas for improvement.

Problem Definition: Insurance Support Ticket Classifier

Note: The problem definition, data, and labels used in this example were synthetically generated by Claude 3 Opus

In the insurance industry, customer support plays a crucial role in ensuring client satisfaction and retention. Insurance companies receive a high volume of support tickets daily, covering a wide range of topics such as billing, policy administration, claims assistance, and more. Manually categorizing these tickets can be time-consuming and inefficient, leading to longer response times and potentially impacting customer experience.

Category Definitions

  1. Billing Inquiries
  • Questions about invoices, charges, fees, and premiums
  • Requests for clarification on billing statements
  • Inquiries about payment methods and due dates
  1. Policy Administration
  • Requests for policy changes, updates, or cancellations
  • Questions about policy renewals and reinstatements
  • Inquiries about adding or removing coverage options
  1. Claims Assistance
  • Questions about the claims process and filing procedures
  • Requests for help with submitting claim documentation
  • Inquiries about claim status and payout timelines
  1. Coverage Explanations
  • Questions about what is covered under specific policy types
  • Requests for clarification on coverage limits and exclusions
  • Inquiries about deductibles and out-of-pocket expenses
  1. Quotes and Proposals
  • Requests for new policy quotes and price comparisons
  • Questions about available discounts and bundling options
  • Inquiries about switching from another insurer
  1. Account Management
  • Requests for login credentials or password resets
  • Questions about online account features and functionality
  • Inquiries about updating contact or personal information
  1. Billing Disputes
  • Complaints about unexpected or incorrect charges
  • Requests for refunds or premium adjustments
  • Inquiries about late fees or collection notices
  1. Claims Disputes
  • Complaints about denied or underpaid claims
  • Requests for reconsideration of claim decisions
  • Inquiries about appealing a claim outcome
  1. Policy Comparisons
  • Questions about the differences between policy options
  • Requests for help deciding between coverage levels
  • Inquiries about how policies compare to competitors' offerings
  1. General Inquiries
  • Questions about company contact information or hours of operation
  • Requests for general information about products or services
  • Inquiries that don't fit neatly into other categories

Loading and Preparing the Data

Now that we've defined our problem and categories, let's load the labeled training and test data. We'll read the TSV files, convert them into a structured format, and prepare our test set for evaluation.

The training data contains 68 labeled examples that we'll use for retrieval-augmented generation (RAG) later. The test set also contains 68 examples that we'll use to evaluate our classification approaches.

We will use the following datasets:

  • ./data/test.tsv
  • ./data/train.tsv
import pandas as pd
data = {
"train": [],
"test": [],
}
# Helper function to convert a DataFrame to a list of dictionaries
def dataframe_to_dict_list(df):
return df.apply(lambda x: {"text": x["text"], "label": x["label"]}, axis=1).tolist()
# Read the TSV file into a DataFrame
test_df = pd.read_csv("./data/test.tsv", sep="\t")
data["test"] = dataframe_to_dict_list(test_df)
train_df = pd.read_csv("./data/train.tsv", sep="\t")
data["train"] = dataframe_to_dict_list(train_df)
# Understand the labels in the dataset
labels = list(set(train_df["label"].unique()))
# Print the first training example and the number of training examples
print(data["train"][0], len(data["train"]))
# Create the test set
X_test = [example["text"] for example in data["test"]]
y_test = [example["label"] for example in data["test"]]
# Print the length of the test set
print(len(X_test), len(y_test))
{'text': 'I just got my auto policy renewal bill and the cost seems to be more than what I usually pay. Could you explain the reason for the increase?', 'label': 'Billing Inquiries'} 68
68 68

Evaluation Framework

Before we build our classifiers, let's set up an evaluation framework to measure their performance. We'll create two key functions:

  1. evaluate(X, y, classifier, batch_size): Runs your classifier on all test examples using concurrent execution for speed, then calculates accuracy metrics and generates a confusion matrix. The batch_size parameter controls how many concurrent API requests to make.

  2. plot_confusion_matrix(cm, labels): Visualizes the confusion matrix to show which categories are being confused with each other, helping identify where the classifier struggles.

This framework allows us to empirically compare different classification approaches and understand not just overall accuracy, but which specific categories are challenging.

Rate Limits: The MAXIMUM_CONCURRENT_REQUESTS is set to 1 by default. If you have a higher usage tier, you can increase this value to speed up evaluation. See rate limits documentation for your usage tier's limits.

import concurrent.futures
import matplotlib.pyplot as plt
import numpy as np
from sklearn.metrics import classification_report, confusion_matrix
MAXIMUM_CONCURRENT_REQUESTS = 5
def plot_confusion_matrix(cm, labels):
# Visualize the confusion matrix
fig, ax = plt.subplots(figsize=(8, 8))
im = ax.imshow(cm, cmap="Blues")
# Add colorbar
ax.figure.colorbar(im, ax=ax)
# Set tick labels and positions
ax.set_xticks(np.arange(len(labels)))
ax.set_yticks(np.arange(len(labels)))
ax.set_xticklabels(labels, rotation=45, ha="right")
ax.set_yticklabels(labels)
# Add labels to each cell
thresh = cm.max() / 2.0
for i in range(len(labels)):
for j in range(len(labels)):
ax.text(
j,
i,
cm[i, j],
ha="center",
va="center",
color="white" if cm[i, j] > thresh else "black",
)
# Set labels and title
plt.xlabel("Predicted Labels")
plt.ylabel("True Labels")
plt.title("Confusion Matrix")
plt.tight_layout()
plt.show()
def evaluate(X, y, classifier, batch_size=MAXIMUM_CONCURRENT_REQUESTS):
# Initialize lists to store the predicted and true labels
y_true = []
y_pred = []
# Store results with their original index to maintain order
results = [None] * len(X)
# Create a ThreadPoolExecutor with limited workers
with concurrent.futures.ThreadPoolExecutor(max_workers=batch_size) as executor:
# Submit tasks one at a time, but executor will only run batch_size concurrently
future_to_index = {executor.submit(classifier, x): i for i, x in enumerate(X)}
# Process results as they complete
for future in concurrent.futures.as_completed(future_to_index):
index = future_to_index[future]
predicted_label = future.result()
results[index] = predicted_label
# Extract predictions and true labels in order
y_pred = results
y_true = y
# Normalize y_true and y_pred
y_true = [label.strip() for label in y_true]
y_pred = [label.strip() for label in y_pred]
# Calculate the classification metrics
report = classification_report(y_true, y_pred, labels=labels, zero_division=1)
cm = confusion_matrix(y_true, y_pred, labels=labels)
print(report)
plot_confusion_matrix(cm, labels)

Baseline: Random Classifier

To establish a performance baseline and verify our evaluation framework works correctly, let's start with a random classifier that picks a category at random for each ticket.

This gives us a lower bound on performance: any real classification approach should significantly outperform random guessing (which should achieve roughly 10% accuracy with 10 categories). This baseline helps us quantify how much value our context engineering actually adds.

import random
def random_classifier(text):
return random.choice(labels)
print("Evaluating the random classification method on the test set...")
evaluate(X_test, y_test, random_classifier)
Evaluating the random classification method on the test set...
                       precision    recall  f1-score   support

    Claims Assistance       0.14      0.17      0.15         6
 Quotes and Proposals       0.40      0.40      0.40         5
      Claims Disputes       0.38      0.33      0.35         9
Coverage Explanations       0.29      0.22      0.25         9
     Billing Disputes       0.20      0.11      0.14         9
Policy Administration       0.25      0.33      0.29         6
    Billing Inquiries       0.00      0.00      0.00         6
    General Inquiries       0.00      0.00      0.00         7
   Policy Comparisons       0.00      0.00      0.00         5
   Account Management       0.00      0.00      0.00         6

             accuracy                           0.16        68
            macro avg       0.17      0.16      0.16        68
         weighted avg       0.18      0.16      0.17        68

Output image

As expected from random guessing, the confusion matrix shows predictions scattered across all categories with no meaningful pattern. The diagonal (correct predictions) shows only 1-4 correct classifications per category, while errors are distributed randomly.

This confirms our baseline of approximately 10% accuracy—purely chance performance with 10 categories. Any structured classification approach should show a much stronger diagonal pattern, indicating the model is actually learning the category distinctions rather than guessing.

Simple Classification Test

Now lets construct a simple classifier using Claude.

First we will encode the categories in XML format. This will make it easier for Claude to interpret the information. Encoding information in XML is a general prompting strategy, for more information see here

import textwrap
categories = textwrap.dedent("""<category>
<label>Billing Inquiries</label>
<content> Questions about invoices, charges, fees, and premiums Requests for clarification on billing statements Inquiries about payment methods and due dates
</content>
</category>
<category>
<label>Policy Administration</label>
<content> Requests for policy changes, updates, or cancellations Questions about policy renewals and reinstatements Inquiries about adding or removing coverage options
</content>
</category>
<category>
<label>Claims Assistance</label>
<content> Questions about the claims process and filing procedures Requests for help with submitting claim documentation Inquiries about claim status and payout timelines
</content>
</category>
<category>
<label>Coverage Explanations</label>
<content> Questions about what is covered under specific policy types Requests for clarification on coverage limits and exclusions Inquiries about deductibles and out-of-pocket expenses
</content>
</category>
<category>
<label>Quotes and Proposals</label>
<content> Requests for new policy quotes and price comparisons Questions about available discounts and bundling options Inquiries about switching from another insurer
</content>
</category>
<category>
<label>Account Management</label>
<content> Requests for login credentials or password resets Questions about online account features and functionality Inquiries about updating contact or personal information
</content>
</category>
<category>
<label>Billing Disputes</label>
<content> Complaints about unexpected or incorrect charges Requests for refunds or premium adjustments Inquiries about late fees or collection notices
</content>
</category>
<category>
<label>Claims Disputes</label>
<content> Complaints about denied or underpaid claims Requests for reconsideration of claim decisions Inquiries about appealing a claim outcome
</content>
</category>
<category>
<label>Policy Comparisons</label>
<content> Questions about the differences between policy options Requests for help deciding between coverage levels Inquiries about how policies compare to competitors' offerings
</content>
</category>
<category>
<label>General Inquiries</label>
<content> Questions about company contact information or hours of operation Requests for general information about products or services Inquiries that don't fit neatly into other categories
</content>
</category>""")

Building the Simple Classifier

Now let's build our first real classifier using Claude. The simple_classify function demonstrates three key prompt engineering techniques:

  1. Structured prompt template: We provide the category definitions and the support ticket in a clear XML format, making it easy for Claude to parse the information.

  2. Controlled output with tags and a stop sequence: The prompt asks for the label between <category> tags and we set stop_sequences=["</category>"], so Claude stops right after the label. We then take whatever follows <category> in the text blocks of the response, which keeps parsing reliable.

  3. Default sampling: current Claude models, including Claude Haiku 5.5, do not accept temperature, top_p, or top_k, so we leave sampling at its defaults. The constrained output format keeps predictions consistent.

def simple_classify(X):
prompt = (
textwrap.dedent("""
You will classify a customer support ticket into one of the following categories:
<categories>
{{categories}}
</categories>
Here is the customer support ticket:
<ticket>
{{ticket}}
</ticket>
Respond with just the label of the category between category tags.
""")
.replace("{{categories}}", categories)
.replace("{{ticket}}", X)
)
response = client.messages.create(
messages=[{"role": "user", "content": prompt}],
stop_sequences=["</category>"],
max_tokens=4096,
model=MODEL,
)
# The reply is "<category>Label" (the stop sequence trims the closing tag) and may be
# preceded by a thinking block, so read only the text blocks and take what follows the tag.
text = "".join(b.text for b in response.content if b.type == "text")
return text.split("<category>")[-1].strip()
print("Evaluating the simple classification method on the test set...")
evaluate(X_test, y_test, simple_classify)
Evaluating the simple classification method on the test set...
                       precision    recall  f1-score   support

    Claims Assistance       1.00      0.67      0.80         6
 Quotes and Proposals       1.00      0.60      0.75         5
      Claims Disputes       1.00      1.00      1.00         9
Coverage Explanations       0.53      1.00      0.69         9
     Billing Disputes       0.67      0.67      0.67         9
Policy Administration       0.71      0.83      0.77         6
    Billing Inquiries       0.50      0.50      0.50         6
    General Inquiries       1.00      0.00      0.00         7
   Policy Comparisons       0.71      1.00      0.83         5
   Account Management       1.00      1.00      1.00         6

             accuracy                           0.74        68
            macro avg       0.81      0.73      0.70        68
         weighted avg       0.80      0.74      0.70        68

Output image

Much better! The confusion matrix shows a strong diagonal pattern with most categories achieving high accuracy.

This ~70% overall accuracy significantly outperforms random guessing, but the confusion between similar categories suggests Claude needs more context to make finer distinctions.

To address these confusion patterns, we'll add retrieval-augmented generation (RAG) by providing Claude with relevant examples from our training data. Here's how it works:

  1. Embed training examples: Convert all 68 training tickets into vector embeddings using VoyageAI's embedding model
  2. Semantic search: For each new ticket, find the 5 most similar training examples based on cosine similarity
  3. Augment the prompt: Include these similar examples in the classification prompt to guide Claude

This approach is particularly effective for classification because:

  • Similar past examples help Claude distinguish between semantically close categories
  • Few-shot learning improves accuracy without fine-tuning
  • The retrieval is dynamic—each query gets the most relevant examples

We'll build a simple VectorDB class to handle embedding storage and similarity search using VoyageAI's embedding models.

import json
import os
import pickle
import numpy as np
import voyageai
class VectorDB:
def __init__(self, api_key=None):
if api_key is None:
api_key = os.getenv("VOYAGE_API_KEY")
self.client = voyageai.Client(api_key=api_key)
self.embeddings = []
self.metadata = []
self.query_cache = {}
self.db_path = "./data/vector_db.pkl"
def load_data(self, data):
# Check if the vector database is already loaded
if self.embeddings and self.metadata:
print("Vector database is already loaded. Skipping data loading.")
return
# Check if vector_db.pkl exists
if os.path.exists(self.db_path):
print("Loading vector database from disk.")
self.load_db()
return
texts = [item["text"] for item in data]
# Embed more than 128 documents with a for loop
batch_size = 128
result = [
self.client.embed(texts[i : i + batch_size], model="voyage-2").embeddings
for i in range(0, len(texts), batch_size)
]
# Flatten the embeddings
self.embeddings = [embedding for batch in result for embedding in batch]
self.metadata = [item for item in data]
self.save_db()
# Save the vector database to disk
print("Vector database loaded and saved.")
def search(self, query, k=5, similarity_threshold=0.75):
query_embedding = None
if query in self.query_cache:
query_embedding = self.query_cache[query]
else:
query_embedding = self.client.embed([query], model="voyage-2").embeddings[0]
self.query_cache[query] = query_embedding
if not self.embeddings:
raise ValueError("No data loaded in the vector database.")
similarities = np.dot(self.embeddings, query_embedding)
top_indices = np.argsort(similarities)[::-1]
top_examples = []
for idx in top_indices:
if similarities[idx] >= similarity_threshold:
example = {
"metadata": self.metadata[idx],
"similarity": similarities[idx],
}
top_examples.append(example)
if len(top_examples) >= k:
break
self.save_db()
return top_examples
def save_db(self):
data = {
"embeddings": self.embeddings,
"metadata": self.metadata,
"query_cache": json.dumps(self.query_cache),
}
with open(self.db_path, "wb") as file:
pickle.dump(data, file)
def load_db(self):
if not os.path.exists(self.db_path):
raise ValueError(
"Vector database file not found. Use load_data to create a new database."
)
with open(self.db_path, "rb") as file:
data = pickle.load(file)
self.embeddings = data["embeddings"]
self.metadata = data["metadata"]
self.query_cache = json.loads(data["query_cache"])

We can define the vector db and load our training data.

VoyageAI has a rate limit of 3RPM for accounts without an associated credit card. For ease of demonstration we will leverage a cache.

vectordb = VectorDB()
vectordb.load_data(data["train"])
Loading vector database from disk.

RAG-Enhanced Classifier

Now let's rebuild our classifier with retrieval-augmented generation. The rag_classify function enhances the simple classifier by:

  1. Retrieving similar examples: For each ticket, we search the vector database for the 5 most semantically similar training examples
  2. Formatting as few-shot examples: We structure these examples in XML format with <query> and <label> tags, showing Claude how similar tickets were classified
  3. Augmenting the prompt: We inject these examples into the prompt before asking Claude to classify the new ticket

This few-shot learning approach helps Claude make better distinctions between similar categories by showing concrete examples of how tickets with similar language should be categorized. For instance, if the test ticket mentions "unexpected charges," retrieving examples of past "Billing Disputes" vs "Billing Inquiries" helps Claude understand the subtle difference.

Let's see how much this improves our accuracy on the confused categories from the previous run.

def rag_classify(X):
rag = vectordb.search(X, 5)
rag_string = ""
for example in rag:
rag_string += textwrap.dedent(f"""
<example>
<query>
"{example["metadata"]["text"]}"
</query>
<label>
{example["metadata"]["label"]}
</label>
</example>
""")
prompt = (
textwrap.dedent("""
You will classify a customer support ticket into one of the following categories:
<categories>
{{categories}}
</categories>
Here is the customer support ticket:
<ticket>
{{ticket}}
</ticket>
Use the following examples to help you classify the query:
<examples>
{{examples}}
</examples>
Respond with just the label of the category between category tags.
""")
.replace("{{categories}}", categories)
.replace("{{ticket}}", X)
.replace("{{examples}}", rag_string)
)
response = client.messages.create(
messages=[{"role": "user", "content": prompt}],
stop_sequences=["</category>"],
max_tokens=4096,
model=MODEL,
)
text = "".join(b.text for b in response.content if b.type == "text")
return text.split("<category>")[-1].strip()
print("Evaluating the RAG method on the test set...")
evaluate(X_test, y_test, rag_classify)
Evaluating the RAG method on the test set...
                       precision    recall  f1-score   support

    Claims Assistance       1.00      1.00      1.00         6
 Quotes and Proposals       1.00      1.00      1.00         5
      Claims Disputes       1.00      1.00      1.00         9
Coverage Explanations       0.82      1.00      0.90         9
     Billing Disputes       0.82      1.00      0.90         9
Policy Administration       1.00      1.00      1.00         6
    Billing Inquiries       1.00      0.67      0.80         6
    General Inquiries       1.00      0.71      0.83         7
   Policy Comparisons       1.00      1.00      1.00         5
   Account Management       1.00      1.00      1.00         6

             accuracy                           0.94        68
            macro avg       0.96      0.94      0.94        68
         weighted avg       0.95      0.94      0.94        68

Output image

RAG Results Analysis

RAG boosted our accuracy from ~70% to 94%. The confusion matrix shows a much stronger diagonal, with most categories now achieving perfect or near-perfect accuracy.

The few remaining errors suggest that even with relevant examples, some edge cases remain ambiguous. This is where chain-of-thought reasoning can help Claude think through the subtle distinctions more carefully.

RAG with Chain-of-Thought Reasoning

Chain-of-thought (CoT) prompting asks Claude to "think out loud" before making a classification decision.

This explicit reasoning process helps Claude catch subtle distinctions that might be missed with direct classification. For example, distinguishing "I have a question about my bill" (Billing Inquiry) from "This charge seems wrong" (Billing Dispute) requires understanding intent and tone—something that benefits from step-by-step analysis.

The rag_chain_of_thought_classify function adds a <scratchpad> section where Claude works through this reasoning before outputting the final <category>.

def rag_chain_of_thought_classify(X):
rag = vectordb.search(X, 5)
rag_string = ""
for example in rag:
rag_string += textwrap.dedent(f"""
<example>
<query>
"{example["metadata"]["text"]}"
</query>
<label>
{example["metadata"]["label"]}
</label>
</example>
""")
prompt = (
textwrap.dedent("""
You will classify a customer support ticket into one of the following categories:
<categories>
{{categories}}
</categories>
Here is the customer support ticket:
<ticket>
{{ticket}}
</ticket>
Use the following examples to help you classify the query:
<examples>
{{examples}}
</examples>
First you will think step-by-step about the problem in scratchpad tags.
You should consider all the information provided and create a concrete argument for your classification.
Respond using this format:
<response>
<scratchpad>Your thoughts and analysis go here</scratchpad>
<category>The category label you chose goes here</category>
</response>
""")
.replace("{{categories}}", categories)
.replace("{{ticket}}", X)
.replace("{{examples}}", rag_string)
)
response = client.messages.create(
messages=[{"role": "user", "content": prompt}],
stop_sequences=["</category>"],
max_tokens=4096,
model=MODEL,
)
# The prompt asks for <response><scratchpad>...</scratchpad><category>Label</category>;
# take what follows <category> in the text blocks.
text = "".join(b.text for b in response.content if b.type == "text")
return text.split("<category>")[-1].strip()
print("Evaluating the RAG method with Chain of Thought on the test set...")
evaluate(X_test, y_test, rag_chain_of_thought_classify)
Evaluating the RAG method with Chain of Thought on the test set...
                       precision    recall  f1-score   support

    Claims Assistance       1.00      1.00      1.00         6
 Quotes and Proposals       1.00      1.00      1.00         5
      Claims Disputes       1.00      1.00      1.00         9
Coverage Explanations       1.00      1.00      1.00         9
     Billing Disputes       0.82      1.00      0.90         9
Policy Administration       1.00      1.00      1.00         6
    Billing Inquiries       1.00      0.67      0.80         6
    General Inquiries       1.00      1.00      1.00         7
   Policy Comparisons       1.00      1.00      1.00         5
   Account Management       1.00      1.00      1.00         6

             accuracy                           0.97        68
            macro avg       0.98      0.97      0.97        68
         weighted avg       0.98      0.97      0.97        68

Output image

Chain-of-Thought Results Analysis

Chain-of-thought reasoning pushed our accuracy to 97%, resolving most of the edge cases that challenged the previous approaches.

Progressive improvement summary:

  • Random baseline: ~10% accuracy
  • Simple classifier: ~70% accuracy
  • RAG classifier: 94% accuracy
  • RAG + Chain-of-Thought: 97% accuracy

By explicitly reasoning through each classification decision, Claude better distinguishes between ambiguous cases.

Scaling Evaluation with Promptfoo

Throughout this guide, we've demonstrated the importance of empirical evaluation when engineering prompts. Rather than relying on intuition, we measured performance at each step:

  • Random baseline: ~10% → Simple: ~70% → RAG: 94% → RAG + CoT: 97%

This data-driven approach revealed exactly which techniques (RAG, chain-of-thought) added value and by how much. For more on this methodology, see our prompt engineering guide.

Moving Beyond Notebooks

While Jupyter notebooks are excellent for rapid iteration and exploration, production classification systems require more robust evaluation infrastructure:

  • Larger test sets: You'll want to evaluate on hundreds or thousands of examples, not just 68
  • Multiple prompt variants: A/B testing different phrasings, structures, and approaches
  • Model comparisons: Testing across different Claude models (Haiku vs Sonnet) or temperature settings
  • Regression detection: Ensuring prompt changes don't accidentally hurt accuracy
  • Version control: Tracking prompt performance over time as your system evolves

This is where dedicated evaluation tools like Promptfoo become essential.

Running Promptfoo Evaluation

Promptfoo is an open-source LLM evaluation toolkit that automates prompt testing across multiple configurations. For this guide, we've set up a Promptfoo evaluation that tests all three approaches (Simple, RAG, RAG w/ CoT). The checked-in configuration and data/results.csv were recorded with claude-haiku-4-5 across five temperature settings; current models no longer accept temperature, so to re-run it on Claude Haiku 5.5 drop the temperature lines and compare models instead.

To run the evaluation:

  1. Navigate to the evaluation directory: cd ./evaluation
  2. Follow the setup instructions in ./evaluation/README.md
  3. Run the evaluation and return here to analyze the results below

The results will show how each prompt variant performs across the full test set, revealing patterns that might not be obvious from notebook testing alone.

import json
import pandas as pd
promptfoo_results = pd.read_csv("./data/results.csv")
examples_columns = promptfoo_results.columns[2:]
number_of_providers = 5
number_of_prompts = 3
prompts = ["Simple", "RAG", "RAG w/ CoT"]
columns = ["label", "text"] + [
json.loads(examples_columns[prompt * number_of_providers + provider])["provider"]
+ " Prompt: "
+ str(prompts[prompt])
for prompt in range(number_of_prompts)
for provider in range(number_of_providers)
]
promptfoo_results.columns = columns
result = (
promptfoo_results.iloc[:, 2:].astype(str).apply(lambda x: x.str.count("PASS")).sum()
/ len(promptfoo_results)
* 100
).sort_values(ascending=False)
print(result)
Haiku: T-0.0 Prompt: RAG w/ CoT    95.588235
Haiku: T-0.2 Prompt: RAG w/ CoT    95.588235
Haiku: T-0.8 Prompt: RAG w/ CoT    95.588235
Haiku: T-0.0 Prompt: RAG           94.117647
Haiku: T-0.4 Prompt: RAG           94.117647
Haiku: T-0.6 Prompt: RAG           94.117647
Haiku: T-0.4 Prompt: RAG w/ CoT    94.117647
Haiku: T-0.6 Prompt: RAG w/ CoT    94.117647
Haiku: T-0.2 Prompt: RAG           92.647059
Haiku: T-0.8 Prompt: RAG           89.705882
Haiku: T-0.6 Prompt: Simple        72.058824
Haiku: T-0.0 Prompt: Simple        70.588235
Haiku: T-0.2 Prompt: Simple        70.588235
Haiku: T-0.8 Prompt: Simple        70.588235
Haiku: T-0.4 Prompt: Simple        69.117647
dtype: float64

Systematic Evaluation with Promptfoo

The results above demonstrate the power of systematic prompt evaluation at scale. While our notebook provided quick iteration during development, Promptfoo enabled us to rigorously test our prompts across multiple dimensions:

What We Tested

Using Promptfoo, we evaluated all three prompt approaches (Simple, RAG, RAG w/ CoT) across:

  • Multiple temperature settings (0.0, 0.2, 0.4, 0.6, 0.8), recorded with claude-haiku-4-5: testing whether deterministic classification (T=0.0) outperforms slightly randomized outputs. Current models do not accept temperature, so this axis only applies to that recorded run.
  • The same test set (68 examples): Ensuring fair comparison across all configurations
  • Automated pass/fail checking: Each prediction is automatically compared against ground truth labels

Key Findings

The Promptfoo results confirm our notebook findings while revealing additional insights:

  1. Temperature has minimal impact on CoT: RAG w/ CoT achieves 95.59% accuracy consistently across T=0.0, 0.2, and 0.8, suggesting the chain-of-thought reasoning stabilizes outputs regardless of sampling randomness

  2. RAG is robust to temperature variation: RAG performance stays strong (89-94%) across most temperature settings, though T=0.0 performs best (94.12%)

  3. Simple prompts are temperature-agnostic: The simple classifier hovers around 70% accuracy regardless of temperature, confirming that without RAG or CoT, the model relies primarily on category definitions

  4. Production recommendation: Use RAG w/ CoT (95.59% in the recorded run) for the best accuracy; on current models leave sampling at its defaults

To run these evaluations yourself, see ./evaluation/README.md for setup instructions.

Was this page helpful?