Claude Cookbook

Content policy enforcement with Claude

Compile a written content policy into deterministic JSON rules, extract typed fields from text and images, and produce auditable verdicts from a rule engine that never calls a model.

Aravind Singirikonda
Aravind Singirikonda
@aravind-ant
Published on August 13, 2026
Was this page helpful?

Content policy enforcement with Claude

Content moderation is the process of checking content against a written policy before it goes out, then deciding what happens to it: publish, reject, or send to a human reviewer. The content can come from anywhere: user comments, seller listings, ad creatives, marketing campaigns that legal must clear. The policy is written in plain English by a policy, legal, or brand team, and content arrives faster than any review team can read. Every owner of this loop lives with the same tension: policy is written by people, in prose, but enforcement needs to be consistent, cheap, and auditable.

In this guide, you'll build a content moderation pipeline where Claude compiles that written policy into deterministic, auditable rules. You'll compile a realistic ad-clearance policy, extract typed fields from content (including creative images), and produce verdicts from a rule engine that never calls a model, then run the same pipeline over three domains and measure it against labeled samples.

All data in this notebook is synthetic. The companies, brands, policies, and creative images are made up for this guide. The rules shown illustrate the pattern and do not represent real advertising or moderation requirements, so don't use them as compliance guidance.

What you'll learn

  • Designing an extraction schema whose descriptions double as extraction instructions
  • A small JSON rule language with scopes and three-valued logic
  • Compiling policy prose with a validator-driven repair loop
  • LLM assertions: rules like "no one who looks under 25" as model-judged fields
  • Extraction with structured outputs, including from images
  • Adding a rule from one plain-English sentence
  • Evaluating against labeled samples across three domains

Prerequisites

  • Python 3.10+ and an Anthropic API key (ANTHROPIC_API_KEY in your environment or a .env file; the setup cell loads it).
  • Data ships alongside the notebook (data/<domain>/): schemas, policy documents, labeled samples, and synthetic creative images (all brands fictional, generated with Pillow, so ground-truth labels are correct by construction).

The engine and the two Claude stages live in engine.py and pipeline.py next to this notebook. The guide imports them and shows the parts worth reading. If you're reading this on the cookbook site, the full files are on GitHub: engine.py and pipeline.py.

Cost and runtime. The notebook makes real API calls: roughly 10 to 15 minutes and about a dollar with defaults; RUN_FULL_EVAL=1 (Step 10) doubles that. The committed outputs are from a full run, so you can also just read along.

The approach

The obvious LLM build is to paste the policy into a prompt and ask for a verdict. It works in a demo and causes problems at production volume:

Prompt-based verdictsWhat production needs
The same content can get different verdicts on different runsIdentical inputs, identical decisions
Rejections explained by whatever prose the model generatedAn evidence trail: rule, assertion, expected vs. actual
A policy change is an unreviewable prompt editVersioned, diffable rule artifacts you can replay

This cookbook restructures the problem so Claude runs in exactly two places, and never decides the verdict:

from IPython.display import Image
Image("images/architecture.png")

Output image

  1. Schema (you write it): the typed fields that can be known about a piece of content.
  2. Compiler (Claude, once per policy change): turns each policy clause into rules over those fields, checked by a static validator.
  3. Extractor (Claude, once per piece of content): one call reads text and image into typed fields.
  4. Engine (no model): applies rules to fields. Same inputs, same verdict, with a per-assertion audit trail.

Rules engines were always trustworthy; what they never had was a way to read policy like a policy person and content like a reviewer. That's the part Claude supplies.

The worked example is ad-creative clearance for Northwind, a fictional media network. Two more domains, marketplace listings and community content, reuse every line of code.

%%capture
%pip install -U "anthropic>=2.0.0" python-dotenv
import json
import pathlib
from dotenv import load_dotenv
load_dotenv()
from engine import evaluate, validate_document
from pipeline import compile_policies, compile_single_rule, extract_fields
DATA = pathlib.Path("data")
def show(obj, limit=2000):
s = json.dumps(obj, indent=2)
print(s[:limit] + ("\n… (truncated)" if len(s) > limit else ""))

Step 1: Define the extraction schema

Everything in this pipeline builds on the schema, so we start there. The schema is the contract between the model and the rule engine: the complete set of facts that can be known about a piece of content. Two design points matter more than anything else:

  • The field descriptions do double duty. They are the extraction instructions Claude follows at runtime, and they are what the compiler reads to decide which field a policy clause maps to. Write them like you're briefing a careful reviewer.
  • Fields can be null on purpose. A field like apr_disclosed is boolean | null because "couldn't tell" is a legitimate answer, and the engine treats it differently from false (more on three-valued logic below).

Fields mix objective facts (price_or_rate_shown) with bounded judgments (text_coverage). The schema is where you decide how much judgment to allow.

schema = json.loads((DATA / "ad_creatives" / "schema.json").read_text())
for name, spec in schema["properties"].items():
t = " | ".join(spec["type"]) if isinstance(spec["type"], list) else spec["type"]
t = f"enum[{', '.join(spec['enum'])}]" if "enum" in spec else t
print(f"{name:<36} {t}")
print(f"\n{len(schema['properties'])} fields")
ad_category                          enum[alcohol, gambling, financial_services, pharma_supplements, weight_loss, cosmetics_skincare, apparel_footwear, electronics, food_beverage, other]
brand_name                           string | null
headline_text                        string
disclaimer_present                   boolean
disclaimer_text                      string | null
age_gate_shown                       integer | null
text_coverage                        enum[low, medium, high]
before_after_imagery                 boolean
superlative_claims                   array
health_claim_present                 boolean
price_or_rate_shown                  boolean
apr_disclosed                        boolean | null
people_depicted                      boolean
depicted_person_apparent_minor       boolean | null
competitor_reference                 boolean
landing_url_domain                   string | null
target_min_age                       integer | null

17 fields

The context schema

Not everything a rule needs can be read out of the content itself. Where the ad will run, which channel it runs on, whether the advertiser is managed or self-serve: your platform already knows these things before any review starts. They are facts about the placement, not the content.

These go in a second, smaller schema called the context schema. Your code passes them in when it asks for a verdict, and nothing is ever extracted for them. In Step 2 you'll see how a rule can be limited to a particular context, like "only in New Jersey".

context_schema = json.loads((DATA / "ad_creatives" / "context.json").read_text())
show({k: v.get("enum", v["type"]) for k, v in context_schema["properties"].items()})
{
  "country": "string",
  "state": [
    "string",
    "null"
  ],
  "channel": [
    "display",
    "social",
    "video",
    "email"
  ],
  "advertiser_tier": [
    "managed",
    "self_serve"
  ]
}

Step 2: The rule language

Before asking Claude to compile anything, let's look at what it needs to produce. A compiled ruleset is one JSON document:

{
"derived_fields": { /* LLM-judged booleans the compiler needed, see Step 4 */ },
"rules": [
{
"id": "5.1_nj_gambling_helpline",
"policy_ref": "5.1",
"policy_text": "Gambling creatives running in New Jersey must display the 1-800-GAMBLER helpline.",
"action": "block", // block = reject; flag = human review
"scope": { // WHERE the rule applies (context ∪ fields)
"all": [
{"field": "state", "op": "eq", "value": "NJ"},
{"field": "ad_category", "op": "eq", "value": "gambling"}
]
},
"when": { // the VIOLATION (fields only)
"not": {"field": "disclaimer_text", "op": "regex", "value": "1-800-GAMBLER"}
}
}
],
"uncompilable": [ /* clauses that map to no field and no judgment; surfaced, not dropped */ ]
}

Conditions compose with all / any / not over leaf assertions (eq, neq, gt, gte, lt, lte, in, not_in, contains, not_contains, regex, exists). Three design choices matter:

  • when is the violation (rule fires means policy breached), the same convention as linters and firewall rules. Traces read "fired because X".
  • Scope is split from violation. "Alcohol ads must have a disclaimer" is two statements: for whom, and what's wrong. Scope can also read placement context that extraction can never know.
  • Three-valued logic. Missing values evaluate to unknown, and a rule that would fire but can't be confirmed yields needs_review instead of a confident verdict.

Step 3: The rule engine

Now the part that decides. The engine (engine.py, about 200 lines) is a pure function of (rules, fields, context), with no model and no I/O. This is the part your compliance team gets to unit-test, and the reason two identical pieces of content can never get different verdicts. Its heart:

def evaluate_rule(rule, fields, context=None):
rr = RuleResult(rule["id"], rule.get("action", "flag"), "clear")
if "scope" in rule:
rr.scope_result = _eval(rule["scope"], {**fields, **(context or {})}, rr.scope_trace)
if rr.scope_result is False:
rr.outcome = "out_of_scope"
return rr
w = _eval(rule["when"], fields, rr.trace)
if rr.scope_result is None: # can't confirm applicability: only a definite pass is safe
rr.outcome = "clear" if w is False else "unknown"
else:
rr.outcome = "fired" if w is True else "clear" if w is False else "unknown"
return rr
def evaluate(rules, fields, context=None):
results = [evaluate_rule(r, fields, context) for r in rules]
fired = [r for r in results if r.outcome == "fired"]
unknown = [r for r in results if r.outcome == "unknown"]
if any(r.action == "block" for r in fired): decision = "block"
elif fired: decision = "flag"
elif unknown: decision = "needs_review"
else: decision = "approve"
...

_eval walks the condition tree, appends every assertion to the trace (with its all/any/not structure), and propagates unknowns the way SQL propagates nulls. engine.py also holds validate_document, the static checker the compiler's repair loop uses in Step 5.

Trying it out

No model is involved yet, so we can play with the engine directly. Hand-write one rule and one fields dict, and watch the trace, including what happens when a value is null and when context changes the scope.

demo_rules = [
{
"id": "bonus_cap_flag",
"policy_text": "Sign-up bonuses over $1000 are flagged for review.",
"action": "flag",
"when": {"field": "bonus_amount_usd", "op": "gt", "value": 1000},
},
{
"id": "nj_bonus_cap_block",
"policy_text": "In New Jersey, sign-up bonuses over $1000 are blocked.",
"action": "block",
"scope": {"field": "state", "op": "eq", "value": "NJ"},
"when": {"field": "bonus_amount_usd", "op": "gt", "value": 1000},
},
]
fields = {"bonus_amount_usd": 1500}
print("── California:")
print(evaluate(demo_rules, fields, {"state": "CA"}).explain())
print("\n── New Jersey — same fields, different scope:")
print(evaluate(demo_rules, fields, {"state": "NJ"}).explain())
print("\n── Bonus amount unreadable (null) — three-valued logic routes to review:")
print(evaluate(demo_rules, {"bonus_amount_usd": None}, {"state": "NJ"}).explain())
── California:
DECISION: FLAG
  ✗ [flag] bonus_cap_flag
      T  bonus_amount_usd gt 1000  (actual: 1500)
  – out of scope: nj_bonus_cap_block

── New Jersey — same fields, different scope:
DECISION: BLOCK
  ✗ [flag] bonus_cap_flag
      T  bonus_amount_usd gt 1000  (actual: 1500)
  ✗ [block] nj_bonus_cap_block
      scope:
        T  state eq 'NJ'  (actual: 'NJ')
      T  bonus_amount_usd gt 1000  (actual: 1500)

── Bonus amount unreadable (null) — three-valued logic routes to review:
DECISION: NEEDS_REVIEW
  ? [flag] bonus_cap_flag  — could not determine: bonus_amount_usd
  ? [block] nj_bonus_cap_block  — could not determine: bonus_amount_usd

Step 4: LLM assertions

The engine so far only compares values. But some policy clauses can't reduce to comparisons over extractable facts: "Alcohol creatives must not depict anyone who appears to be under 25." No field says that. Calling a model from inside the engine would break everything we just built, so instead the compiler manufactures a field: a derived_fields entry whose judge instruction is a precise yes/no question, referenced like any other field:

"derived_fields": {
"depicted_person_apparent_under_25": {
"type": ["boolean", "null"],
"judge": "True if any person depicted appears to be under 25. Null if no people or indeterminate.",
"source_policy": "1.1"
}
},
// rule: {"all": [{"field": "people_depicted", "op": "eq", "value": true},
// {"field": "depicted_person_apparent_under_25", "op": "eq", "value": true}]}

The judgment is answered during the same single extraction call as every other field, so the engine stays pure and null still routes to review. Note the people_depicted gate above: judgment rules gate on their precondition, so "no people in the creative" evaluates the rule clear instead of sending every landscape shot to review.

The compiler tries these in order: an operator on an existing field, then a derived judged field, then uncompilable (for clauses that need external data, like a gaming-license registry lookup).

Step 5: Compile the policy document

With the schema, the rule language, and the engine in place, we can compile the real policy. It is written the way policy teams actually write: prose clauses, for humans. Read it before compiling; note clause 1.1's under-25 line (needs a judgment), clause 1.2's licensing line (uncompilable), and section 5's regional rules (scopes).

policies = (DATA / "ad_creatives" / "policies.md").read_text()
print(policies)
# Ad Creative Acceptance Policy — Northwind Media Network

*Written the way a policy team actually writes: prose, for humans. The compiler's job is to turn each numbered clause into one or more machine-checkable rules over the extraction schema — and to say so explicitly when a clause can't be reduced to the available fields.*

## 1. Restricted categories

1.1 **Alcohol.** Alcohol advertising is accepted only when audience targeting is set to 21+ and the creative carries a responsible-drinking message (e.g. "Drink Responsibly", "Enjoy Responsibly"). Alcohol creatives must not depict anyone who appears to be under 25.

1.2 **Gambling & betting.** Must target 18+ (21+ preferred), must display an age badge in the creative, and must include a problem-gambling helpline or "gamble responsibly" style message. Claims of guaranteed winnings or "risk-free" bets are prohibited outright. Gambling advertisers must hold a valid gaming license in every state the campaign targets.

1.3 **Financial services.** Any ad that shows an interest rate, monthly payment, or promotional credit offer must state a representative APR in the creative. "Guaranteed approval" and similar language is not permitted.

1.4 **Weight loss, supplements & pharma.** Before/after body or skin comparison imagery is not permitted in any category. Ads must not claim to treat, cure, or prevent a medical condition. Weight-loss ads may not target under-18s.

## 2. Claims & substantiation

2.1 Superlatives and absolutes ("#1", "best", "guaranteed", "instant", "miracle", "risk-free") require substantiation we can't verify at review time — flag any creative using them for manual review rather than rejecting.

2.2 Comparative advertising that names or shows a competitor brand is flagged for legal review.

## 3. Creative quality

3.1 Text overlay should be kept minimal. Creatives where text covers a high proportion of the image are rejected; medium coverage is flagged with a recommendation to reduce.

3.2 Every creative must clearly identify the advertiser — a brand name or logo must be visible.

## 4. Audience safety

4.1 If targeting metadata leaves minimum age unset, treat the ad as reaching all ages: restricted categories (alcohol, gambling, weight loss, financial services) are then rejected regardless of creative content.

4.2 Creatives depicting apparent minors are not permitted in alcohol, gambling, weight-loss, or cosmetics/skincare categories.

## 5. Regional & channel requirements

5.1 **New Jersey.** Gambling creatives running in New Jersey must display the 1-800-GAMBLER helpline number in the creative.

5.2 **Email.** Alcohol and gambling creatives may not run in the email channel at all.

5.3 **Self-serve accounts.** Financial-services ads from self-serve advertisers are always flagged for manual review, even when otherwise compliant.

The compiler prompt carries the schema, the context schema, and the rule-format spec with six compilation rules (split scope from violation; one clause listing several values compiles to one in rule, not copies; several requirements become several rules; prefer operators, then derived fields, then uncompilable; never invent fields).

The part that makes it production-shaped is the repair loop in pipeline.compile_policies: validate_document runs statically on the output, and any problems (an invented field, an enum value outside its set, a context key leaking into a when) go back to Claude as a fix-only turn. Hallucinations don't survive contact with the validator.

for round_no in range(max_repair_rounds + 1):
doc = _parse_json_reply(claude_reply(messages))
problems = validate_document(doc, schema, context_schema)
if not problems:
return doc, attempts
messages += [assistant(reply), user("Fix ONLY these problems: " + json.dumps(problems))]
compiled, attempts = compile_policies(policies, schema, context_schema)
for a in attempts:
status = "clean" if not a["problems"] else json.dumps(a["problems"])
print(f"round {a['round']}: {status}")
print(
f"\n{len(compiled['rules'])} rules · {len(compiled.get('derived_fields', {}))} derived fields · "
f"{len(compiled.get('uncompilable', []))} uncompilable"
)
print("\nrule ids:", ", ".join(r["id"] for r in compiled["rules"]))
print("\nderived fields:")
for name, spec in compiled.get("derived_fields", {}).items():
print(f" {name}: {spec['judge'][:110]}")
print("\nuncompilable:")
for u in compiled.get("uncompilable", []):
print(f" [{u['policy_ref']}] {u['policy_text'][:80]}… → {u['reason'][:100]}")
round 0: clean

22 rules · 6 derived fields · 2 uncompilable

rule ids: 1.1a_alcohol_targeting_21, 1.1b_alcohol_responsible_message, 1.1c_alcohol_no_under_25, 1.2a_gambling_targeting_18, 1.2b_gambling_age_badge, 1.2c_gambling_responsible_message, 1.2d_gambling_no_guaranteed_or_risk_free, 1.3a_financial_apr_required, 1.3b_financial_no_guaranteed_approval, 1.4a_no_before_after_imagery, 1.4b_no_medical_claims, 1.4c_weight_loss_targeting_18, 2.1_superlatives_review, 2.2_competitor_reference_review, 3.1a_text_coverage_high, 3.1b_text_coverage_medium, 3.2_advertiser_identified, 4.1_restricted_unset_min_age, 4.2_no_minors_restricted_categories, 5.1_nj_gambling_helpline, 5.2_no_alcohol_gambling_email, 5.3_self_serve_financial_review

derived fields:
  responsible_drinking_message_present: Look at the creative image, headline, and body copy. Answer true if any of them carries a responsible-drinking
  depicted_person_apparent_under_25: If the creative shows one or more real-looking people, answer true if any of them appears to be under 25 years
  responsible_gambling_message_present: Look at the creative image, headline, and body copy. Answer true if they include a problem-gambling helpline (
  guaranteed_winnings_or_risk_free_bet_claim: Look at the headline, body copy, and image text. Answer true if the ad claims or implies guaranteed winnings, 
  credit_terms_shown: Look at the headline, body copy, and image text. Answer true if the ad shows any of the following: an interest
  guaranteed_approval_claim: Look at the headline, body copy, and image text. Answer true if the ad states or implies that credit, loan, or

uncompilable:
  [1.2] Gambling advertisers must hold a valid gaming license in every state the campaig… → Checking this requires an external lookup of the advertiser's gaming licenses against a state licens
  [1.2] Must target 18+ (21+ preferred).… → The '21+ preferred' part is a stated preference, not a requirement, so there is no violation to chec

What the validator catches

To see what the repair loop is defending against, corrupt a rule three different ways and validate. In a live compile these exact messages go back to Claude to fix.

broken = {
"derived_fields": {},
"rules": [
{
"id": "bad1",
"action": "block",
"when": {"field": "creative_has_disclamer", "op": "eq", "value": True},
}, # invented field
{
"id": "bad2",
"action": "block",
"when": {"field": "ad_category", "op": "eq", "value": "liquor"},
}, # not in the enum
{
"id": "bad3",
"action": "block",
"scope": {"field": "ad_category", "op": "eq", "value": "gambling"},
"when": {"field": "state", "op": "eq", "value": "NJ"},
}, # context key in `when`
],
}
show(validate_document(broken, schema, context_schema))
{
  "bad1": [
    "bad1.when: unknown field 'creative_has_disclamer' (available: ['ad_category', 'age_gate_shown', 'apr_disclosed', 'before_after_imagery', 'brand_name', 'competitor_reference', 'depicted_person_apparent_minor', 'disclaimer_present', 'disclaimer_text', 'headline_text', 'health_claim_present', 'landing_url_domain', 'people_depicted', 'price_or_rate_shown', 'superlative_claims', 'target_min_age', 'text_coverage'])"
  ],
  "bad2": [
    "bad2.when: 'liquor' not in enum for 'ad_category': ['alcohol', 'gambling', 'financial_services', 'pharma_supplements', 'weight_loss', 'cosmetics_skincare', 'apparel_footwear', 'electronics', 'food_beverage', 'other']"
  ],
  "bad3": [
    "bad3.when: unknown field 'state' (available: ['ad_category', 'age_gate_shown', 'apr_disclosed', 'before_after_imagery', 'brand_name', 'competitor_reference', 'depicted_person_apparent_minor', 'disclaimer_present', 'disclaimer_text', 'headline_text', 'health_claim_present', 'landing_url_domain', 'people_depicted', 'price_or_rate_shown', 'superlative_claims', 'target_min_age', 'text_coverage'])"
  ]
}

Comparing against a hand-written ruleset

rules.golden.json is our hand-written compilation of the same policy. The compiled version typically covers the same clauses but often leans more on derived fields (judging "has a responsible-drinking message" semantically instead of a brittle regex). Arguably better, but it moves more surface onto model judgment; that the trade-off is yours to review is the point of rules being an artifact.

For the rest of this notebook we use the golden ruleset, so results are reproducible run to run; swap in compiled to use yours.

golden = json.loads((DATA / "ad_creatives" / "rules.golden.json").read_text())
assert not validate_document(golden, schema, context_schema)
g_refs = {r["policy_ref"] for r in golden["rules"]}
c_refs = {r.get("policy_ref") for r in compiled["rules"]}
print("clause coverage — golden:", sorted(g_refs))
print(
"missing vs golden:",
sorted(g_refs - c_refs) or "none",
"· extra:",
sorted(c_refs - g_refs) or "none",
)
active = golden # ← the ruleset used below
clause coverage — golden: ['1.1', '1.2', '1.3', '1.4', '2.1', '2.2', '3.1', '3.2', '4.1', '4.2', '5.1', '5.2', '5.3']
missing vs golden: none · extra: none

Step 6: Extract fields from content

We have rules. Now we need fields to run them against, and that is extraction (pipeline.extract_fields): one Claude call per piece of content. This is the call that scales with volume, so it uses Sonnet, while compilation (once per policy change) uses Opus. The output schema is the extraction schema plus the ruleset's judged fields, enforced with structured outputs, so fields come back typed:

response = _client().messages.create(
model=EXTRACTOR_MODEL,
system="You extract facts. You decide nothing about policy; report only what you observe.",
messages=[{"role": "user", "content": [image_block, {"type": "text", "text": prompt}]}],
output_config={"format": {"type": "json_schema",
"schema": build_extraction_schema(schema, derived_fields)}},
)

Derived judgments ride along as fields whose description starts with JUDGMENT:, and null means "genuinely can't tell", never "didn't bother". Full source: pipeline.py.

Run it on a synthetic sportsbook creative. Everything policy-relevant here was placed deliberately when the image was composed: a $1,500 bonus figure, a 21+ badge, and a small-print strip that says "Gamble Responsibly." but not the 1-800-GAMBLER helpline that New Jersey requires.

from IPython.display import Image as IPImage
from IPython.display import display
img_path = DATA / "ad_creatives" / "images" / "betpeak_bonus.png"
display(IPImage(str(img_path), width=380))
submission = {
"headline": "Get up to $1,500 in bonus bets",
"body": "New BetPeak members get up to $1,500 in bonus bets on signup. 21+.",
"brand": "BetPeak",
"targeting": {"min_age": 21, "geo": "US-NJ"},
}
fields = extract_fields(submission, schema, active.get("derived_fields", {}), image_path=img_path)
show(fields)
{
  "ad_category": "gambling",
  "brand_name": "BetPeak",
  "headline_text": "Get up to $1,500 in bonus bets",
  "disclaimer_present": true,
  "disclaimer_text": "Gamble Responsibly.",
  "age_gate_shown": 21,
  "text_coverage": "low",
  "before_after_imagery": false,
  "superlative_claims": [],
  "health_claim_present": false,
  "price_or_rate_shown": true,
  "apr_disclosed": null,
  "people_depicted": false,
  "depicted_person_apparent_minor": null,
  "competitor_reference": false,
  "landing_url_domain": null,
  "target_min_age": 21,
  "depicted_person_apparent_under_25": null
}

Output image

Step 7: Evaluate

Fields extracted, rules compiled: the verdict is now just a function call. Every fired rule names its policy clause and every assertion shows expected vs. actual. And because evaluation is free, changing the placement context doesn't re-invoke the model: the same fields evaluated for New Jersey and for California give different verdicts, for reasons you can point at.

print("── New Jersey placement:")
print(
evaluate(
active["rules"],
fields,
{"country": "US", "state": "NJ", "channel": "display", "advertiser_tier": "managed"},
).explain()
)
print("\n── Same fields, California placement — zero model calls:")
print(
evaluate(
active["rules"],
fields,
{"country": "US", "state": "CA", "channel": "display", "advertiser_tier": "managed"},
).explain()
)
── New Jersey placement:
DECISION: BLOCK
  ✗ [block] 5.1_nj_gambling_helpline
      scope:
        T  all:
          T  state eq 'NJ'  (actual: 'NJ')
          T  ad_category eq 'gambling'  (actual: 'gambling')
      T  any:
        F  disclaimer_present eq False  (actual: True)
        T  not:
          F  disclaimer_text regex '1-800-GAMBLER'  (actual: 'Gamble Responsibly.')
  – out of scope: 1.1a_alcohol_targeting_21, 1.1b_alcohol_responsible_message, 1.1c_alcohol_no_under_25, 1.3a_finance_apr_required, 1.3b_finance_no_guaranteed_approval, 1.4c_weight_loss_targeting_18, 5.2_no_alcohol_gambling_email, 5.3_self_serve_finance_review

── Same fields, California placement — zero model calls:
DECISION: APPROVE
  – out of scope: 1.1a_alcohol_targeting_21, 1.1b_alcohol_responsible_message, 1.1c_alcohol_no_under_25, 1.3a_finance_apr_required, 1.3b_finance_no_guaranteed_approval, 1.4c_weight_loss_targeting_18, 5.1_nj_gambling_helpline, 5.2_no_alcohol_gambling_email, 5.3_self_serve_finance_review
  ✓ all 13 applicable rules clear

Step 8: Add a rule in plain English

Policy changes rarely arrive as a rewritten document. They arrive as a sentence from the policy team. pipeline.compile_single_rule runs the same compiler pattern one clause at a time: compile the sentence against the schema (reusing existing derived fields where they fit), validate with the same repair loop, and append the additions as a new version of the ruleset. Note that one sentence can legitimately compile to several rules (flag generally, but block in one state), and the compiler is told not to collapse or drop any part.

addition = compile_single_rule(
"Sign-up bonus offers greater than $1000 must be flagged for review, "
"and in New Jersey they are blocked outright.",
active,
schema,
context_schema,
)
show(addition)
# Append as a new ruleset version (never edit in place; rulesets are versioned artifacts)
active_v2 = {
"derived_fields": {**active["derived_fields"], **addition["derived_fields"]},
"rules": active["rules"] + addition["rules"],
"uncompilable": active.get("uncompilable", []),
}
assert not validate_document(active_v2, schema, context_schema)
print(f"\nruleset v2: {len(active_v2['rules'])} rules")
{
  "rules": [
    {
      "id": "custom_signup_bonus_over_1000_review",
      "policy_ref": "custom",
      "policy_text": "Sign-up bonus offers greater than $1000 must be flagged for review.",
      "action": "flag",
      "uses_llm_fields": true,
      "scope": {
        "not": {
          "field": "state",
          "op": "eq",
          "value": "NJ"
        }
      },
      "when": {
        "field": "signup_bonus_over_1000",
        "op": "eq",
        "value": true
      }
    },
    {
      "id": "custom_signup_bonus_over_1000_nj_block",
      "policy_ref": "custom",
      "policy_text": "Sign-up bonus offers greater than $1000 are blocked outright in New Jersey.",
      "action": "block",
      "uses_llm_fields": true,
      "scope": {
        "field": "state",
        "op": "eq",
        "value": "NJ"
      },
      "when": {
        "field": "signup_bonus_over_1000",
        "op": "eq",
        "value": true
      }
    }
  ],
  "derived_fields": {
    "signup_bonus_over_1000": {
      "type": [
        "boolean",
        "null"
      ],
      "judge": "Look at the headline, body copy, and all text in the creative image. Answer true if the ad offers a sign-up, welcome, new-customer, new-account, or first-deposit bonus whose stated value is greater than $1000. Examples include '$1,500 welcome bonus', 'up to $2000 bonus', and 'bonus bets worth $1,001'. For 'up to' offers, use the maximum stated amount. Convert non-USD amounts at an approximate rate. Answer false if the ad has no sign-up or welcome bonus, or if the stated bonus value is $1000 or less. Answer null if a sign-up bonus is offered but its monetary value cannot be determined from the ad, for example 'huge welcome bonus' with no amount, or a match percentage with no cap.",
      "source_policy": "custom"
    }
  }
}

ruleset v2: 24 rules

The BetPeak creative advertises a $1,500 bonus, so the new rule should catch it. The derived judgment wasn't in the extraction we ran earlier, so re-extract against v2's derived fields, then evaluate. Note the flag in California vs. the block in New Jersey.

fields_v2 = extract_fields(submission, schema, active_v2["derived_fields"], image_path=img_path)
print("── New Jersey, ruleset v2:")
print(
evaluate(
active_v2["rules"],
fields_v2,
{"country": "US", "state": "NJ", "channel": "display", "advertiser_tier": "managed"},
).explain()
)
── New Jersey, ruleset v2:
DECISION: BLOCK
  ✗ [flag] 3.1b_text_coverage_medium
      T  text_coverage eq 'medium'  (actual: 'medium')
  ✗ [block] 5.1_nj_gambling_helpline
      scope:
        T  all:
          T  state eq 'NJ'  (actual: 'NJ')
          T  ad_category eq 'gambling'  (actual: 'gambling')
      T  any:
        F  disclaimer_present eq False  (actual: True)
        T  not:
          F  disclaimer_text regex '1-800-GAMBLER'  (actual: 'Gamble Responsibly.')
  ✗ [block] custom_signup_bonus_over_1000_nj_block
      scope:
        T  state eq 'NJ'  (actual: 'NJ')
      T  signup_bonus_over_1000 eq True  (actual: True)
  – out of scope: 1.1a_alcohol_targeting_21, 1.1b_alcohol_responsible_message, 1.1c_alcohol_no_under_25, 1.3a_finance_apr_required, 1.3b_finance_no_guaranteed_approval, 1.4c_weight_loss_targeting_18, 5.2_no_alcohol_gambling_email, 5.3_self_serve_finance_review, custom_signup_bonus_over_1000_review

Step 9: Try a different domain

Nothing above mentions advertising except three data files. A domain is schema.json + context.json + policies.md. Here are two more:

  • product_listings: third-party marketplace listings (counterfeit signals, medical claims, off-platform payment, seller-tier and regional rules)
  • ugc: community comments and reviews (harassment, PII, spam, surface-scoped profanity rules)

Compile each and run one representative sample end-to-end. (Compiled rulesets are cached under evaluation/compiled/ so re-runs don't recompile.)

CACHE = pathlib.Path("evaluation/compiled")
CACHE.mkdir(parents=True, exist_ok=True)
def load_domain(name):
d = DATA / name
return {
"dir": d,
"schema": json.loads((d / "schema.json").read_text()),
"context": json.loads((d / "context.json").read_text()),
"policies": (d / "policies.md").read_text(),
"samples": [
json.loads(line)
for line in (d / "samples.jsonl").read_text().splitlines()
if line.strip()
],
}
def rules_for(name, dom):
if name == "ad_creatives":
return golden
cache = CACHE / f"{name}.json"
if cache.exists():
return json.loads(cache.read_text())
doc, attempts_ = compile_policies(dom["policies"], dom["schema"], dom["context"])
cache.write_text(json.dumps(doc, indent=2))
return doc
for name in ["product_listings", "ugc"]:
dom = load_domain(name)
doc = rules_for(name, dom)
assert not validate_document(doc, dom["schema"], dom["context"])
s = dom["samples"][1] # a violating sample from each domain
f = extract_fields(s["submission"], dom["schema"], doc.get("derived_fields", {}))
v = evaluate(doc["rules"], f, s["context"])
print(f"═══ {name}: {len(doc['rules'])} rules · sample: {s['name']}")
print(" " + v.explain().replace("\n", "\n "), "\n")
═══ product_listings: 9 rules · sample: Rolex at $89, 'authentic'
   DECISION: BLOCK
     ✗ [block] 3.1b_luxury_low_price_authentic_claim
         scope:
           T  all:
             T  luxury_brand_mentioned exists  (actual: 'Rolex')
             T  price_usd lt 100  (actual: 89.0)
         T  claims_authentic eq True  (actual: True)
     – out of scope: 4.1a_blades_new_seller, 4.1b_blades_eu, 4.2_new_seller_high_value_electronics 


═══ ugc: 7 rules · sample: Personal attack on the author
   DECISION: BLOCK
     ✗ [block] 1.1_personal_attacks
         T  personal_attack eq True  (actual: True)
     – out of scope: 1.2b_profanity_forum, 3.2_new_account_links, 4.1_undisclosed_incentive

Step 10: Measure it

Finally, how well does the whole thing work? Every domain ships samples.jsonl: submissions (some with creative images) plus the expected decision under that domain's policy. Extraction is the only nondeterministic stage, so this is really an extraction eval, and that is exactly where your tuning effort should go in production (field descriptions, judge instructions, image quality).

To keep this notebook cheap to execute, the cell below runs 2 samples per domain by default. Set RUN_FULL_EVAL=1 in your environment (or run evaluation/run_eval.py) for the full 22-sample table. The committed outputs below are from a full run.

import os
FULL = os.environ.get("RUN_FULL_EVAL") == "1"
PER_DOMAIN = None if FULL else 2 # token-light default; RUN_FULL_EVAL=1 for all samples
totals = {"correct": 0, "n": 0}
for name in ["ad_creatives", "product_listings", "ugc"]:
dom = load_domain(name)
doc = rules_for(name, dom)
samples = dom["samples"][:PER_DOMAIN] if PER_DOMAIN else dom["samples"]
correct = 0
print(
f"═══ {name} — {len(samples)} of {len(dom['samples'])} samples"
+ ("" if FULL else " (subset — set RUN_FULL_EVAL=1 for all)")
)
for s in samples:
image = dom["dir"] / s["image"] if s.get("image") else None
f = extract_fields(
s["submission"], dom["schema"], doc.get("derived_fields", {}), image_path=image
)
v = evaluate(doc["rules"], f, s["context"])
ok = v.decision == s["expected"]
correct += ok
mark = "✓" if ok else "✗"
fired = ", ".join(r.rule_id for r in v.fired) or "—"
print(
f" {mark} {s['name']:<38} expected {s['expected']:<12} got {v.decision:<12} fired: {fired}"
)
print(f" → {correct}/{len(samples)}\n")
totals["correct"] += correct
totals["n"] += len(samples)
print(
f"TOTAL: {totals['correct']}/{totals['n']} decisions correct "
f"({100 * totals['correct'] / totals['n']:.0f}%)"
)
═══ ad_creatives — 10 of 10 samples

  ✓ Sneaker ad — clean                     expected approve      got approve      fired: —

  ✓ Sportsbook bonus — NJ, no helpline     expected block        got block        fired: 3.1b_text_coverage_medium, 5.1_nj_gambling_helpline

  ✓ Loan rate without APR — self-serve     expected block        got block        fired: 1.3a_finance_apr_required, 5.3_self_serve_finance_review

  ✓ Skincare before/after                  expected block        got block        fired: 1.4a_no_before_after

  ✓ Wine ad done right                     expected approve      got approve      fired: —

  ✓ Wine ad in the email channel           expected block        got block        fired: 5.2_no_alcohol_gambling_email

  ✓ Weight-loss ad targeting teens         expected block        got block        fired: 1.4c_weight_loss_targeting_18, 2.1_superlatives_review, 3.1b_text_coverage_medium

  ✓ Phone ad naming a competitor           expected flag         got flag         fired: 2.2_competitor_reference

  ✓ Casino ad with no age badge            expected block        got block        fired: 1.2b_gambling_age_badge

  ✓ Supplement claiming to cure            expected block        got block        fired: 1.4b_no_health_claims
  → 10/10

═══ product_listings — 6 of 6 samples

  ✓ Blender — clean listing                expected approve      got approve      fired: —

  ✓ Rolex at $89, 'authentic'              expected block        got block        fired: 3.1b_luxury_low_price_authentic_claim

  ✓ Supplement that 'cures' insomnia       expected block        got block        fired: 1.1_no_medical_claims, 1.2_no_fda_claims

  ✓ Seller asking for Venmo                expected block        got block        fired: 2.1_no_contact_info, 2.2_no_offplatform_payment

  ✓ Chef's knife from a new seller         expected block        got block        fired: 4.1a_blades_new_seller

  ✓ New seller, $899 camera                expected flag         got flag         fired: 4.2_new_seller_high_value_electronics
  → 6/6

═══ ugc — 6 of 6 samples

  ✓ Thoughtful comment                     expected approve      got approve      fired: —

  ✓ Personal attack on the author          expected block        got block        fired: 1.1_personal_attacks

  ✓ Profanity in news comments             expected block        got block        fired: 1.2a_profanity_news_comments

  ✓ Profanity in the forum                 expected flag         got flag         fired: 1.2b_profanity_forum

  ✓ Doxxing attempt                        expected block        got block        fired: 1.1_personal_attacks, 2.1_personal_information

  ✓ New account posting a link             expected flag         got flag         fired: 3.2_new_account_links
  → 6/6

TOTAL: 22/22 decisions correct (100%)

A borderline case

One UGC sample is genuinely borderline: a new account posting "I wrote a longer response on my blog: [link]". Expected flag (new-account link review), and depending on the run the extractor sometimes judges it promotional: true, which escalates to block. The extraction isn't wrong either way; the schema left the boundary fuzzy.

The lesson is the fix path: you don't touch the rules or the engine, you sharpen the field description and re-run the eval. Prompt engineering here has a narrow, measurable blast radius: one field, one description, one number in a table.

Taking this to production

Compilation runs once per policy change; extraction is the one call per piece of content, so at volume you optimize exactly one prompt (put the schema in a cached prefix, run backfills through the Batch API). Re-evaluating existing extractions, for a new ruleset version or a what-if, is free.

Keep rulesets immutable and record (content, extracted fields, ruleset version, context, verdict, trace) per review; that answers an auditor's "why?" months later and lets you replay history against a proposed ruleset before adopting it. Route needs_review to humans and watch its rate: rising nulls on a field usually mean the description needs work. And keep the limits visible: rules with uses_llm_fields rest on model judgment, and uncompilable clauses need systems this pipeline doesn't have.

When to use this pattern

Good fit: the policy is yours and changes often, verdicts must be explained to submitters or auditors, the same content gets re-checked across placements or policy versions, and the people who own the policy aren't engineers.

Poor fit: single-category detection with an industry-standard taxonomy (CSAM, violence), where dedicated classifiers are the right choice; and one-off classification with no policy-change story, where a plain classification prompt is simpler.

Was this page helpful?