Claude Cookbook

Enhancing RAG with contextual retrieval

Improve RAG accuracy by adding context to chunks before embedding with prompt caching.

Anthropic
Anthropic
@Anthropic
Published on September 13, 2024
Was this page helpful?

Enhancing RAG with Contextual Retrieval

Note: For more background information on Contextual Retrieval, including additional performance evaluations on various datasets, we recommend reading our accompanying blog post.

Retrieval Augmented Generation (RAG) enables Claude to leverage your internal knowledge bases, codebases, or any other corpus of documents when providing a response. Enterprises are increasingly building RAG applications to improve workflows in customer support, Q&A over internal company documents, financial & legal analysis, code generation, and much more.

In a separate guide, we walked through setting up a basic retrieval system, demonstrated how to evaluate its performance, and then outlined a few techniques to improve performance. In this guide, we present a technique for improving retrieval performance: Contextual Embeddings.

In traditional RAG, documents are typically split into smaller chunks for efficient retrieval. While this approach works well for many applications, it can lead to problems when individual chunks lack sufficient context. Contextual Embeddings solve this problem by adding relevant context to each chunk before embedding. This method improves the quality of each embedded chunk, allowing for more accurate retrieval and thus better overall performance. Averaged across all data sources we tested, Contextual Embeddings reduced the top-20-chunk retrieval failure rate by 35%.

The same chunk-specific context can also be used with BM25 search to further improve retrieval performance. We introduce this technique in the "Contextual BM25" section.

In this guide, we'll demonstrate how to build and optimize a Contextual Retrieval system using a dataset of 9 codebases as our knowledge base. We'll walk through:

  1. Setting up a basic retrieval pipeline to establish a baseline for performance.

  2. Contextual Embeddings: what it is, why it works, and how prompt caching makes it practical for production use cases.

  3. Implementing Contextual Embeddings and demonstrating performance improvements.

  4. Contextual BM25: improving performance with contextual BM25 hybrid search.

  5. Improving performance with reranking,

Evaluation Metrics & Dataset:

We use a pre-chunked dataset of 9 codebases - all of which have been chunked according to a basic character splitting mechanism. Our evaluation dataset contains 248 queries - each of which contains a 'golden chunk.' We'll use a metric called Pass@k to evaluate performance. Pass@k checks whether or not the 'golden document' was present in the first k documents retrieved for each query. Contextual Embeddings in this case helped us to improve Pass@10 performance from ~87% --> ~95%.

You can find the code files and their chunks in data/codebase_chunks.json and the evaluation dataset in data/evaluation_set.jsonl

Additional Notes:

Prompt caching is helpful in managing costs when using this retrieval method. This feature is currently available on Anthropic's first-party API, and is coming soon to our third-party partner environments in AWS Bedrock and GCP Vertex. We know that many of our customers leverage AWS Knowledge Bases and GCP Vertex AI APIs when building RAG solutions, and this method can be used on either platform with a bit of customization. Consider reaching out to Anthropic or your AWS/GCP account team for guidance on this!

To make it easier to use this method on Bedrock, the AWS team has provided us with code that you can use to implement a Lambda function that adds context to each document. If you deploy this Lambda function, you can select it as a custom chunking option when configuring a Bedrock Knowledge Base. You can find this code in contextual-rag-lambda-function. The main lambda function code is in lambda_function.py.

Table of Contents

  1. Setup

  2. Basic RAG

  3. Contextual Embeddings

  4. Contextual BM25

  5. Reranking

Setup

Before starting this guide, ensure you have:

Technical Skills:

  • Intermediate Python programming
  • Basic understanding of RAG (Retrieval Augmented Generation)
  • Familiarity with vector databases and embeddings
  • Basic command-line proficiency

System Requirements:

  • Python 3.8+
  • Docker installed and running (optional, for BM25 search)
  • 4GB+ available RAM
  • ~5-10 GB disk space for vector databases

API Access:

Time & Cost:

  • Expected completion time: 30-45 minutes
  • API costs: ~$5-10 to run through the full dataset

Libraries

We'll need a few libraries, including:

  1. anthropic - to interact with Claude

  2. voyageai - to generate high quality embeddings

  3. cohere - for reranking

  4. elasticsearch for performant BM25 search

  5. pandas, numpy, matplotlib, and scikit-learn for data manipulation and visualization

Environment Variables

Ensure the following environment variables are set:

- VOYAGE_API_KEY
- ANTHROPIC_API_KEY
- COHERE_API_KEY
%%capture
%pip install --upgrade anthropic voyageai cohere elasticsearch pandas numpy

We define our model names up front to make it easier to change models as new models are released

MODEL_NAME = "claude-haiku-4-5"

We'll start by initializing the Anthropic client that we'll use for generating contextual descriptions.

import os
import anthropic
client = anthropic.Anthropic(
# This is the default and can be omitted
api_key=os.getenv("ANTHROPIC_API_KEY"),
)

Initialize a Vector DB Class

We'll create a VectorDB class to handle embedding storage and similarity search. This class serves three key functions in our RAG pipeline:

  1. Embedding Generation: Converts text chunks into vector representations using Voyage AI's embedding model
  2. Storage & Caching: Saves embeddings to disk to avoid re-computing them (which saves time and API costs)
  3. Similarity Search: Retrieves the most relevant chunks for a given query using cosine similarity

For this guide, we're using a simple in-memory vector database with pickle serialization. This makes the code easy to understand and requires no external dependencies. The class automatically saves embeddings to disk after generation, so you only pay the embedding cost once.

For production use, consider hosted vector database solutions.

The VectorDB class below follows the same interface patterns you'd use with production solutions, making it easy to swap out later. Key features include batch processing (128 chunks at a time), progress tracking with tqdm, and query caching to speed up repeated searches during evaluation.

import json
import pickle
from typing import Any
import numpy as np
import voyageai
from tqdm import tqdm
class VectorDB:
def __init__(self, name: str, api_key=None):
if api_key is None:
api_key = os.getenv("VOYAGE_API_KEY")
self.client = voyageai.Client(api_key=api_key)
self.name = name
self.embeddings = []
self.metadata = []
self.query_cache = {}
self.db_path = f"./data/{name}/vector_db.pkl"
def load_data(self, dataset: list[dict[str, Any]]):
if self.embeddings and self.metadata:
print("Vector database is already loaded. Skipping data loading.")
return
if os.path.exists(self.db_path):
print("Loading vector database from disk.")
self.load_db()
return
texts_to_embed = []
metadata = []
total_chunks = sum(len(doc["chunks"]) for doc in dataset)
with tqdm(total=total_chunks, desc="Processing chunks") as pbar:
for doc in dataset:
for chunk in doc["chunks"]:
texts_to_embed.append(chunk["content"])
metadata.append(
{
"doc_id": doc["doc_id"],
"original_uuid": doc["original_uuid"],
"chunk_id": chunk["chunk_id"],
"original_index": chunk["original_index"],
"content": chunk["content"],
}
)
pbar.update(1)
self._embed_and_store(texts_to_embed, metadata)
self.save_db()
print(f"Vector database loaded and saved. Total chunks processed: {len(texts_to_embed)}")
def _embed_and_store(self, texts: list[str], data: list[dict[str, Any]]):
batch_size = 128
with tqdm(total=len(texts), desc="Embedding chunks") as pbar:
result = []
for i in range(0, len(texts), batch_size):
batch = texts[i : i + batch_size]
batch_result = self.client.embed(batch, model="voyage-2").embeddings
result.extend(batch_result)
pbar.update(len(batch))
self.embeddings = result
self.metadata = data
def search(self, query: str, k: int = 20) -> list[dict[str, Any]]:
if query in self.query_cache:
query_embedding = self.query_cache[query]
else:
query_embedding = self.client.embed([query], model="voyage-2").embeddings[0]
self.query_cache[query] = query_embedding
if not self.embeddings:
raise ValueError("No data loaded in the vector database.")
similarities = np.dot(self.embeddings, query_embedding)
top_indices = np.argsort(similarities)[::-1][:k]
top_results = []
for idx in top_indices:
result = {
"metadata": self.metadata[idx],
"similarity": float(similarities[idx]),
}
top_results.append(result)
return top_results
def save_db(self):
data = {
"embeddings": self.embeddings,
"metadata": self.metadata,
"query_cache": json.dumps(self.query_cache),
}
os.makedirs(os.path.dirname(self.db_path), exist_ok=True)
with open(self.db_path, "wb") as file:
pickle.dump(data, file)
def load_db(self):
if not os.path.exists(self.db_path):
raise ValueError(
"Vector database file not found. Use load_data to create a new database."
)
with open(self.db_path, "rb") as file:
data = pickle.load(file)
self.embeddings = data["embeddings"]
self.metadata = data["metadata"]
self.query_cache = json.loads(data["query_cache"])

Now we can use this class to load our dataset

# Load your transformed dataset
with open("data/codebase_chunks.json") as f:
transformed_dataset = json.load(f)
# Initialize the VectorDB
base_db = VectorDB("base_db")
# Load and process the data
base_db.load_data(transformed_dataset)
Processing chunks: 100%|██████████| 737/737 [00:00<00:00, 985400.72it/s]
Embedding chunks: 100%|██████████| 737/737 [00:42<00:00, 17.28it/s]
Vector database loaded and saved. Total chunks processed: 737

Basic RAG

To get started, we'll set up a basic RAG pipeline using a bare bones approach. This is sometimes called 'Naive RAG' by many in the industry. A basic RAG pipeline includes the following 3 steps:

  1. Chunk documents by heading - containing only the content from each subheading

  2. Embed each document

  3. Use Cosine similarity to retrieve documents in order to answer query

import json
from collections.abc import Callable
from typing import Any
from tqdm import tqdm
def load_jsonl(file_path: str) -> list[dict[str, Any]]:
"""Load JSONL file and return a list of dictionaries."""
with open(file_path) as file:
return [json.loads(line) for line in file]
def evaluate_retrieval(
queries: list[dict[str, Any]], retrieval_function: Callable, db, k: int = 20
) -> dict[str, float]:
total_score = 0
total_queries = len(queries)
for query_item in tqdm(queries, desc="Evaluating retrieval"):
query = query_item["query"]
golden_chunk_uuids = query_item["golden_chunk_uuids"]
# Find all golden chunk contents
golden_contents = []
for doc_uuid, chunk_index in golden_chunk_uuids:
golden_doc = next(
(doc for doc in query_item["golden_documents"] if doc["uuid"] == doc_uuid), None
)
if not golden_doc:
print(f"Warning: Golden document not found for UUID {doc_uuid}")
continue
golden_chunk = next(
(chunk for chunk in golden_doc["chunks"] if chunk["index"] == chunk_index), None
)
if not golden_chunk:
print(
f"Warning: Golden chunk not found for index {chunk_index} in document {doc_uuid}"
)
continue
golden_contents.append(golden_chunk["content"].strip())
if not golden_contents:
print(f"Warning: No golden contents found for query: {query}")
continue
retrieved_docs = retrieval_function(query, db, k=k)
# Count how many golden chunks are in the top k retrieved documents
chunks_found = 0
for golden_content in golden_contents:
for doc in retrieved_docs[:k]:
retrieved_content = (
doc["metadata"]
.get("original_content", doc["metadata"].get("content", ""))
.strip()
)
if retrieved_content == golden_content:
chunks_found += 1
break
query_score = chunks_found / len(golden_contents)
total_score += query_score
average_score = total_score / total_queries
pass_at_n = average_score * 100
return {"pass_at_n": pass_at_n, "average_score": average_score, "total_queries": total_queries}
def retrieve_base(query: str, db, k: int = 20) -> list[dict[str, Any]]:
"""
Retrieve relevant documents using either VectorDB or ContextualVectorDB.
:param query: The query string
:param db: The VectorDB or ContextualVectorDB instance
:param k: Number of top results to retrieve
:return: List of retrieved documents
"""
return db.search(query, k=k)
def evaluate_db(db, original_jsonl_path: str, k):
# Load the original JSONL data for queries and ground truth
original_data = load_jsonl(original_jsonl_path)
# Evaluate retrieval
results = evaluate_retrieval(original_data, retrieve_base, db, k)
return results
def evaluate_and_display(db, jsonl_path: str, k_values: list[int] = None, db_name: str = ""):
"""
Evaluate retrieval performance across multiple k values and display formatted results.
Args:
db: Vector database instance (VectorDB or ContextualVectorDB)
jsonl_path: Path to evaluation dataset
k_values: List of k values to evaluate (default: [5, 10, 20])
db_name: Optional name for the database being evaluated
Returns:
Dict mapping k values to their results
"""
if k_values is None:
k_values = [5, 10, 20]
results = {}
print(f"{'=' * 60}")
if db_name:
print(f"Evaluation Results: {db_name}")
else:
print("Evaluation Results")
print(f"{'=' * 60}\n")
for k in k_values:
print(f"Evaluating Pass@{k}...")
results[k] = evaluate_db(db, jsonl_path, k)
print() # Add spacing between evaluations
# Print summary table
print(f"{'=' * 60}")
print(f"{'Metric':<15} {'Pass Rate':<15} {'Score':<15}")
print(f"{'-' * 60}")
for k in k_values:
pass_rate = f"{results[k]['pass_at_n']:.2f}%"
score = f"{results[k]['average_score']:.4f}"
print(f"{'Pass@' + str(k):<15} {pass_rate:<15} {score:<15}")
print(f"{'=' * 60}\n")
return results

Now let's establish our baseline performance by evaluating the basic RAG system. We'll test at k=5, 10, and 20 to see how many of the golden chunks appear in the top retrieved results. This gives us a benchmark to measure improvement against.

results = evaluate_and_display(
base_db, "data/evaluation_set.jsonl", k_values=[5, 10, 20], db_name="Baseline RAG"
)
============================================================
Evaluation Results: Contextual Embeddings
============================================================

Evaluating Pass@5...

Evaluating retrieval: 100%|██████████| 248/248 [00:03<00:00, 65.26it/s]


Evaluating Pass@10...

Evaluating retrieval: 100%|██████████| 248/248 [00:03<00:00, 64.87it/s]


Evaluating Pass@20...

Evaluating retrieval: 100%|██████████| 248/248 [00:03<00:00, 64.72it/s]

============================================================
Metric          Pass Rate       Score          
------------------------------------------------------------
Pass@5          80.92%          0.8092         
Pass@10         87.15%          0.8715         
Pass@20         90.06%          0.9006         
============================================================

These results show our baseline RAG performance. The system successfully retrieves the correct chunk 81% of the time in the top 5 results, improving to 87% in the top 10, and 90% in the top 20.

Contextual Embeddings

With basic RAG, individual chunks often lack sufficient context when embedded in isolation. Contextual Embeddings solve this by using Claude to generate a brief description that "situates" each chunk within its source document. We then embed the chunk together with this context, creating richer vector representations.

For each chunk in our codebase dataset, we pass both the chunk and its full source file to Claude. Claude generates a concise explanation of what the chunk contains and where it fits in the overall file. This context gets prepended to the chunk before embedding.

Cost and Latency Considerations

When does this cost occur? The contextualization happens once at ingestion time, not during every query. Unlike techniques like HyDE (hypothetical document embeddings) that add latency to each search, contextual embeddings are a one-time cost when building your vector database. Prompt caching makes this practical. Since we process all chunks from the same document sequentially, we can leverage prompt caching for significant savings.

  1. First chunk: We write the full document to cache (pay a small premium)
  2. Subsequent chunks: Read the document from cache (90% discount on those tokens)
  3. Cache lasts 5 minutes, plenty of time to process all chunks in a document

Cost example: For 800-token chunks in 8k-token documents with 100 tokens of generated context, the total cost is $1.02 per million document tokens. You'll see the cache savings in the logs when you run the code below.

Note: Some embedding models have fixed input token limits. If you see worse performance with contextual embeddings, your contextualized chunks may be getting truncated—consider using an embedding model with a larger context window.


Let's see an example of how contextual embeddings work by generating context for a single chunk. We'll use Claude to create a situating context, and you'll also see the prompt caching metrics in action.

DOCUMENT_CONTEXT_PROMPT = """
<document>
{doc_content}
</document>
"""
CHUNK_CONTEXT_PROMPT = """
Here is the chunk we want to situate within the whole document
<chunk>
{chunk_content}
</chunk>
Please give a short succinct context to situate this chunk within the overall document for the purposes of improving search retrieval of the chunk.
Answer only with the succinct context and nothing else.
"""
def situate_context(doc: str, chunk: str) -> str:
response = client.messages.create(
model=MODEL_NAME,
max_tokens=1024,
temperature=0.0,
messages=[
{
"role": "user",
"content": [
{
"type": "text",
"text": DOCUMENT_CONTEXT_PROMPT.format(doc_content=doc),
"cache_control": {
"type": "ephemeral"
}, # we will make use of prompt caching for the full documents
},
{
"type": "text",
"text": CHUNK_CONTEXT_PROMPT.format(chunk_content=chunk),
},
],
}
],
)
return response
jsonl_data = load_jsonl("data/evaluation_set.jsonl")
# Example usage
doc_content = jsonl_data[0]["golden_documents"][0]["content"]
chunk_content = jsonl_data[0]["golden_chunks"][0]["content"]
response = situate_context(doc_content, chunk_content)
print(f"Situated context: {response.content[0].text}")
print("-" * 10)
# Print cache performance metrics
print(f"Input tokens: {response.usage.input_tokens}")
print(f"Output tokens: {response.usage.output_tokens}")
print(f"Cache creation input tokens: {response.usage.cache_creation_input_tokens}")
print(f"Cache read input tokens: {response.usage.cache_read_input_tokens}")
Situated context: This chunk contains the module documentation and initial struct definition for a differential fuzzing executor. It introduces the `DiffExecutor` struct that wraps two executors (primary and secondary) to run them sequentially with the same input, comparing their behavior for differential testing. The chunk establishes the core data structure and imports needed for the differential fuzzing implementation.
----------
Input tokens: 3412
Output tokens: 76
Cache creation input tokens: 0
Cache read input tokens: 0

Building the Contextual Vector Database

Now that we've seen how to generate contextual descriptions for individual chunks, let's scale this up to process our entire dataset. The ContextualVectorDB class below extends our basic VectorDB with automatic contextualization during ingestion.

Key features:

  • Parallel processing: Uses ThreadPoolExecutor to contextualize multiple chunks simultaneously (configurable thread count)
  • Automatic prompt caching: Processes chunks document-by-document to maximize cache hits
  • Token tracking: Monitors cache performance and calculates actual cost savings
  • Persistent storage: Saves both embeddings and contextualized metadata to disk

When you run this, pay attention to the token usage statistics—you'll see that 70-80% of input tokens are read from cache, demonstrating the dramatic cost savings from prompt caching. On our 737-chunk dataset, this reduces what would be a ~15ingestionjobdownto 15 ingestion job down to ~3.

import json
import os
import pickle
import threading
import time
from concurrent.futures import ThreadPoolExecutor, as_completed
from typing import Any
import anthropic
import numpy as np
import voyageai
from tqdm import tqdm
class ContextualVectorDB:
def __init__(self, name: str, voyage_api_key=None, anthropic_api_key=None):
if voyage_api_key is None:
voyage_api_key = os.getenv("VOYAGE_API_KEY")
if anthropic_api_key is None:
anthropic_api_key = os.getenv("ANTHROPIC_API_KEY")
self.voyage_client = voyageai.Client(api_key=voyage_api_key)
self.anthropic_client = anthropic.Anthropic(api_key=anthropic_api_key)
self.name = name
self.embeddings = []
self.metadata = []
self.query_cache = {}
self.db_path = f"./data/{name}/contextual_vector_db.pkl"
self.token_counts = {"input": 0, "output": 0, "cache_read": 0, "cache_creation": 0}
self.token_lock = threading.Lock()
def situate_context(self, doc: str, chunk: str) -> tuple[str, Any]:
DOCUMENT_CONTEXT_PROMPT = """
<document>
{doc_content}
</document>
"""
CHUNK_CONTEXT_PROMPT = """
Here is the chunk we want to situate within the whole document
<chunk>
{chunk_content}
</chunk>
Please give a short succinct context to situate this chunk within the overall document for the purposes of improving search retrieval of the chunk.
Answer only with the succinct context and nothing else.
"""
response = self.anthropic_client.messages.create(
model=MODEL_NAME,
max_tokens=1000,
temperature=0.0,
messages=[
{
"role": "user",
"content": [
{
"type": "text",
"text": DOCUMENT_CONTEXT_PROMPT.format(doc_content=doc),
"cache_control": {
"type": "ephemeral"
}, # we will make use of prompt caching for the full documents
},
{
"type": "text",
"text": CHUNK_CONTEXT_PROMPT.format(chunk_content=chunk),
},
],
},
],
extra_headers={"anthropic-beta": "prompt-caching-2024-07-31"},
)
return response.content[0].text, response.usage
def load_data(self, dataset: list[dict[str, Any]], parallel_threads: int = 1):
if self.embeddings and self.metadata:
print("Vector database is already loaded. Skipping data loading.")
return
if os.path.exists(self.db_path):
print("Loading vector database from disk.")
self.load_db()
return
texts_to_embed = []
metadata = []
total_chunks = sum(len(doc["chunks"]) for doc in dataset)
def process_chunk(doc, chunk):
# for each chunk, produce the context
contextualized_text, usage = self.situate_context(doc["content"], chunk["content"])
with self.token_lock:
self.token_counts["input"] += usage.input_tokens
self.token_counts["output"] += usage.output_tokens
self.token_counts["cache_read"] += usage.cache_read_input_tokens
self.token_counts["cache_creation"] += usage.cache_creation_input_tokens
return {
# append the context to the original text chunk
"text_to_embed": f"{contextualized_text}\n\n{chunk['content']}",
"metadata": {
"doc_id": doc["doc_id"],
"original_uuid": doc["original_uuid"],
"chunk_id": chunk["chunk_id"],
"original_index": chunk["original_index"],
"original_content": chunk["content"],
"contextualized_content": contextualized_text,
},
}
print(f"Processing {total_chunks} chunks with {parallel_threads} threads")
with ThreadPoolExecutor(max_workers=parallel_threads) as executor:
futures = []
for doc in dataset:
for chunk in doc["chunks"]:
futures.append(executor.submit(process_chunk, doc, chunk))
for future in tqdm(as_completed(futures), total=total_chunks, desc="Processing chunks"):
result = future.result()
texts_to_embed.append(result["text_to_embed"])
metadata.append(result["metadata"])
self._embed_and_store(texts_to_embed, metadata)
self.save_db()
# logging token usage
print(
f"Contextual Vector database loaded and saved. Total chunks processed: {len(texts_to_embed)}"
)
print(f"Total input tokens without caching: {self.token_counts['input']}")
print(f"Total output tokens: {self.token_counts['output']}")
print(f"Total input tokens written to cache: {self.token_counts['cache_creation']}")
print(f"Total input tokens read from cache: {self.token_counts['cache_read']}")
total_tokens = (
self.token_counts["input"]
+ self.token_counts["cache_read"]
+ self.token_counts["cache_creation"]
)
savings_percentage = (
(self.token_counts["cache_read"] / total_tokens) * 100 if total_tokens > 0 else 0
)
print(
f"Total input token savings from prompt caching: {savings_percentage:.2f}% of all input tokens used were read from cache."
)
print("Tokens read from cache come at a 90 percent discount!")
# we use voyage AI here for embeddings. Read more here: https://docs.voyageai.com/docs/embeddings
def _embed_and_store(self, texts: list[str], data: list[dict[str, Any]]):
batch_size = 128
result = [
self.voyage_client.embed(texts[i : i + batch_size], model="voyage-2").embeddings
for i in range(0, len(texts), batch_size)
]
self.embeddings = [embedding for batch in result for embedding in batch]
self.metadata = data
def search(self, query: str, k: int = 20) -> list[dict[str, Any]]:
if query in self.query_cache:
query_embedding = self.query_cache[query]
else:
query_embedding = self.voyage_client.embed([query], model="voyage-2").embeddings[0]
self.query_cache[query] = query_embedding
if not self.embeddings:
raise ValueError("No data loaded in the vector database.")
similarities = np.dot(self.embeddings, query_embedding)
top_indices = np.argsort(similarities)[::-1][:k]
top_results = []
for idx in top_indices:
result = {
"metadata": self.metadata[idx],
"similarity": float(similarities[idx]),
}
top_results.append(result)
return top_results
def save_db(self):
data = {
"embeddings": self.embeddings,
"metadata": self.metadata,
"query_cache": json.dumps(self.query_cache),
}
os.makedirs(os.path.dirname(self.db_path), exist_ok=True)
with open(self.db_path, "wb") as file:
pickle.dump(data, file)
def load_db(self):
if not os.path.exists(self.db_path):
raise ValueError(
"Vector database file not found. Use load_data to create a new database."
)
with open(self.db_path, "rb") as file:
data = pickle.load(file)
self.embeddings = data["embeddings"]
self.metadata = data["metadata"]
self.query_cache = json.loads(data["query_cache"])
# Load the transformed dataset
with open("data/codebase_chunks.json") as f:
transformed_dataset = json.load(f)
# Initialize the ContextualVectorDB
contextual_db = ContextualVectorDB("my_contextual_db")
# Load and process the data
# note: consider increasing the number of parallel threads to run this faster, or reducing the number of parallel threads if concerned about hitting your API rate limit
contextual_db.load_data(transformed_dataset, parallel_threads=5)
Processing 737 chunks with 5 threads

Processing chunks: 100%|██████████| 737/737 [05:32<00:00,  2.22it/s]

Contextual Vector database loaded and saved. Total chunks processed: 737
Total input tokens without caching: 1223730
Total output tokens: 58161
Total input tokens written to cache: 176079
Total input tokens read from cache: 2267069
Total input token savings from prompt caching: 61.83% of all input tokens used were read from cache.
Tokens read from cache come at a 90 percent discount!

These numbers reveal the power of prompt caching for contextual embeddings:

  • We processed 737 chunks across 9 codebase files
  • 61.83% of input tokens were read from cache (2.27M tokens at 90% discount)
  • Without caching, this would cost ~$9.20 in input tokens
  • With caching, the actual cost drops to ~$2.85 (69% savings)

The cache hit rate depends on how many chunks each document contains. Files with more chunks benefit more from caching since we write the full document to cache once, then read it repeatedly for each chunk in that file. This is why processing documents sequentially (rather than randomly shuffling chunks) is crucial for maximizing cache efficiency.

Now let's evaluate how much this contextualization improves our retrieval performance compared to the baseline.

results = evaluate_and_display(
contextual_db,
"data/evaluation_set.jsonl",
k_values=[5, 10, 20],
db_name="Contextual Embeddings",
)
============================================================
Evaluation Results: Contextual Embeddings
============================================================

Evaluating Pass@5...

Evaluating retrieval: 100%|██████████| 248/248 [00:03<00:00, 64.58it/s]


Evaluating Pass@10...

Evaluating retrieval: 100%|██████████| 248/248 [00:03<00:00, 64.37it/s]


Evaluating Pass@20...

Evaluating retrieval: 100%|██████████| 248/248 [00:03<00:00, 64.14it/s]

============================================================
Metric          Pass Rate       Score          
------------------------------------------------------------
Pass@5          88.12%          0.8812         
Pass@10         92.34%          0.9234         
Pass@20         94.29%          0.9429         
============================================================

By adding context to each chunk before embedding, we've reduced retrieval failures by ~30-40% across all k values. This means fewer irrelevant results in your top retrieved chunks, leading to better answers when you pass these chunks to Claude for final response generation.

The improvement is most pronounced at Pass@5, where precision matters most—suggesting that contextualized chunks aren't just retrieved more often, but rank higher when relevant.

Contextual embeddings alone improved our Pass@10 from 87% to 92%. We can push performance even higher by combining semantic search with keyword-based search using Contextual BM25—a hybrid approach that reduces retrieval failure rates further.

Semantic search excels at understanding meaning and context, but can miss exact keyword matches. BM25 (a probabilistic keyword ranking algorithm) excels at finding specific terms, but lacks semantic understanding. By combining both, we get the best of both worlds:

  • Semantic search: Captures conceptual similarity and paraphrases
  • BM25: Catches exact terminology, function names, and specific phrases
  • Reciprocal Rank Fusion: Intelligently merges results from both sources

What is BM25?

BM25 is a probabilistic ranking function that improves upon TF-IDF by accounting for document length and term saturation. It's widely used in production search engines (including Elasticsearch) for its effectiveness at ranking keyword relevance. For technical details, see this blog post.

Instead of only searching the raw chunk content, we search both the chunk and the contextual description we generated earlier. This means BM25 can match keywords in either the original text or the explanatory context.

Setup: Running Elasticsearch

Before running the code below, you'll need Elasticsearch running locally. The easiest way is with Docker:

docker run -d --name elasticsearch -p 9200:9200 -p 9300:9300 \
-e "discovery.type=single-node" \
-e "xpack.security.enabled=false" \
elasticsearch:9.2.0

Troubleshooting:

  • Verify it's running: docker ps | grep elasticsearch
  • If port 9200 is in use: docker stop elasticsearch && docker rm elasticsearch
  • Check logs if issues occur: docker logs elasticsearch

How the Hybrid Search Works

The retrieve_advanced function below implements a three-step process:

  1. Retrieve candidates: Get top 150 results from both semantic search and BM25
  2. Score fusion: Combine rankings using weighted Reciprocal Rank Fusion
    • Default: 80% weight to semantic search, 20% to BM25
    • These weights are tunable—experiment to optimize for your use case
  3. Return top-k: Select the highest-scoring results after fusion

The weighting system lets you balance between semantic understanding and keyword precision based on your data characteristics.

import json
import os
from typing import Any
from elasticsearch import Elasticsearch
from elasticsearch.helpers import bulk
from tqdm import tqdm
class ElasticsearchBM25:
def __init__(self, index_name: str = "contextual_bm25_index"):
self.es_client = Elasticsearch("http://localhost:9200")
self.index_name = index_name
self.create_index()
def create_index(self):
index_settings = {
"settings": {
"analysis": {"analyzer": {"default": {"type": "english"}}},
"similarity": {"default": {"type": "BM25"}},
"index.queries.cache.enabled": False,
},
"mappings": {
"properties": {
"content": {"type": "text", "analyzer": "english"},
"contextualized_content": {"type": "text", "analyzer": "english"},
"doc_id": {"type": "keyword", "index": False},
"chunk_id": {"type": "keyword", "index": False},
"original_index": {"type": "integer", "index": False},
}
},
}
# Change this line - remove 'body=' parameter
if not self.es_client.indices.exists(index=self.index_name):
self.es_client.indices.create(
index=self.index_name,
settings=index_settings["settings"],
mappings=index_settings["mappings"],
)
print(f"Created index: {self.index_name}")
def index_documents(self, documents: list[dict[str, Any]]):
actions = [
{
"_index": self.index_name,
"_source": {
"content": doc["original_content"],
"contextualized_content": doc["contextualized_content"],
"doc_id": doc["doc_id"],
"chunk_id": doc["chunk_id"],
"original_index": doc["original_index"],
},
}
for doc in documents
]
success, _ = bulk(self.es_client, actions)
self.es_client.indices.refresh(index=self.index_name)
return success
def search(self, query: str, k: int = 20) -> list[dict[str, Any]]:
self.es_client.indices.refresh(index=self.index_name)
# Change this - remove 'body=' and pass query directly
response = self.es_client.search(
index=self.index_name,
query={
"multi_match": {
"query": query,
"fields": ["content", "contextualized_content"],
}
},
size=k,
)
return [
{
"doc_id": hit["_source"]["doc_id"],
"original_index": hit["_source"]["original_index"],
"content": hit["_source"]["content"],
"contextualized_content": hit["_source"]["contextualized_content"],
"score": hit["_score"],
}
for hit in response["hits"]["hits"]
]
def create_elasticsearch_bm25_index(db: ContextualVectorDB):
es_bm25 = ElasticsearchBM25()
es_bm25.index_documents(db.metadata)
return es_bm25
def retrieve_advanced(
query: str,
db: ContextualVectorDB,
es_bm25: ElasticsearchBM25,
k: int,
semantic_weight: float = 0.8,
bm25_weight: float = 0.2,
):
num_chunks_to_recall = 150
# Semantic search
semantic_results = db.search(query, k=num_chunks_to_recall)
ranked_chunk_ids = [
(result["metadata"]["doc_id"], result["metadata"]["original_index"])
for result in semantic_results
]
# BM25 search using Elasticsearch
bm25_results = es_bm25.search(query, k=num_chunks_to_recall)
ranked_bm25_chunk_ids = [
(result["doc_id"], result["original_index"]) for result in bm25_results
]
# Combine results
chunk_ids = list(set(ranked_chunk_ids + ranked_bm25_chunk_ids))
chunk_id_to_score = {}
# Initial scoring with weights
for chunk_id in chunk_ids:
score = 0
if chunk_id in ranked_chunk_ids:
index = ranked_chunk_ids.index(chunk_id)
score += semantic_weight * (1 / (index + 1)) # Weighted 1/n scoring for semantic
if chunk_id in ranked_bm25_chunk_ids:
index = ranked_bm25_chunk_ids.index(chunk_id)
score += bm25_weight * (1 / (index + 1)) # Weighted 1/n scoring for BM25
chunk_id_to_score[chunk_id] = score
# Sort chunk IDs by their scores in descending order
sorted_chunk_ids = sorted(
chunk_id_to_score.keys(), key=lambda x: (chunk_id_to_score[x], x[0], x[1]), reverse=True
)
# Assign new scores based on the sorted order
for index, chunk_id in enumerate(sorted_chunk_ids):
chunk_id_to_score[chunk_id] = 1 / (index + 1)
# Prepare the final results
final_results = []
semantic_count = 0
bm25_count = 0
for chunk_id in sorted_chunk_ids[:k]:
chunk_metadata = next(
chunk
for chunk in db.metadata
if chunk["doc_id"] == chunk_id[0] and chunk["original_index"] == chunk_id[1]
)
is_from_semantic = chunk_id in ranked_chunk_ids
is_from_bm25 = chunk_id in ranked_bm25_chunk_ids
final_results.append(
{
"chunk": chunk_metadata,
"score": chunk_id_to_score[chunk_id],
"from_semantic": is_from_semantic,
"from_bm25": is_from_bm25,
}
)
if is_from_semantic and not is_from_bm25:
semantic_count += 1
elif is_from_bm25 and not is_from_semantic:
bm25_count += 1
else: # it's in both
semantic_count += 0.5
bm25_count += 0.5
return final_results, semantic_count, bm25_count
def evaluate_db_advanced(
db: ContextualVectorDB,
original_jsonl_path: str,
k_values: list[int] = None,
db_name: str = "Hybrid Search",
):
"""
Evaluate hybrid search (semantic + BM25) at multiple k values with formatted results.
Args:
db: ContextualVectorDB instance
original_jsonl_path: Path to evaluation dataset
k_values: List of k values to evaluate (default: [5, 10, 20])
db_name: Name for the evaluation display
Returns:
Dict mapping k values to their results and source breakdowns
"""
if k_values is None:
k_values = [5, 10, 20]
original_data = load_jsonl(original_jsonl_path)
es_bm25 = create_elasticsearch_bm25_index(db)
results = {}
print(f"{'=' * 70}")
print(f"Evaluation Results: {db_name}")
print(f"{'=' * 70}\n")
try:
# Warm-up queries
warm_up_queries = original_data[:10]
for query_item in warm_up_queries:
_ = retrieve_advanced(query_item["query"], db, es_bm25, k_values[0])
for k in k_values:
print(f"Evaluating Pass@{k}...")
total_score = 0
total_semantic_count = 0
total_bm25_count = 0
total_results = 0
for query_item in tqdm(original_data, desc=f"Pass@{k}"):
query = query_item["query"]
golden_chunk_uuids = query_item["golden_chunk_uuids"]
golden_contents = []
for doc_uuid, chunk_index in golden_chunk_uuids:
golden_doc = next(
(doc for doc in query_item["golden_documents"] if doc["uuid"] == doc_uuid),
None,
)
if golden_doc:
golden_chunk = next(
(
chunk
for chunk in golden_doc["chunks"]
if chunk["index"] == chunk_index
),
None,
)
if golden_chunk:
golden_contents.append(golden_chunk["content"].strip())
if not golden_contents:
continue
retrieved_docs, semantic_count, bm25_count = retrieve_advanced(
query, db, es_bm25, k
)
chunks_found = 0
for golden_content in golden_contents:
for doc in retrieved_docs[:k]:
retrieved_content = doc["chunk"]["original_content"].strip()
if retrieved_content == golden_content:
chunks_found += 1
break
query_score = chunks_found / len(golden_contents)
total_score += query_score
total_semantic_count += semantic_count
total_bm25_count += bm25_count
total_results += len(retrieved_docs)
total_queries = len(original_data)
average_score = total_score / total_queries
pass_at_n = average_score * 100
semantic_percentage = (
(total_semantic_count / total_results) * 100 if total_results > 0 else 0
)
bm25_percentage = (total_bm25_count / total_results) * 100 if total_results > 0 else 0
results[k] = {
"pass_at_n": pass_at_n,
"average_score": average_score,
"total_queries": total_queries,
"semantic_percentage": semantic_percentage,
"bm25_percentage": bm25_percentage,
}
print(f"Pass@{k}: {pass_at_n:.2f}%")
print(f"Semantic: {semantic_percentage:.1f}% | BM25: {bm25_percentage:.1f}%\n")
# Print summary table
print(f"{'=' * 70}")
print(f"{'Metric':<12} {'Pass Rate':<12} {'Score':<12} {'Semantic':<12} {'BM25':<12}")
print(f"{'-' * 70}")
for k in k_values:
r = results[k]
print(
f"{'Pass@' + str(k):<12} {r['pass_at_n']:>10.2f}% {r['average_score']:>10.4f} "
f"{r['semantic_percentage']:>10.1f}% {r['bm25_percentage']:>10.1f}%"
)
print(f"{'=' * 70}\n")
return results
finally:
# Delete the Elasticsearch index
if es_bm25.es_client.indices.exists(index=es_bm25.index_name):
es_bm25.es_client.indices.delete(index=es_bm25.index_name)
print(f"Deleted Elasticsearch index: {es_bm25.index_name}")
results = evaluate_db_advanced(
contextual_db,
"data/evaluation_set.jsonl",
k_values=[5, 10, 20],
db_name="Contextual BM25 Hybrid Search",
)
Created index: contextual_bm25_index
======================================================================
Evaluation Results: Contextual BM25 Hybrid Search
======================================================================

Evaluating Pass@5...

Pass@5: 100%|██████████| 248/248 [00:05<00:00, 41.79it/s]

Pass@5: 88.86%
Semantic: 54.6% | BM25: 45.4%

Evaluating Pass@10...

Pass@10: 100%|██████████| 248/248 [00:05<00:00, 42.20it/s]

Pass@10: 92.31%
Semantic: 57.6% | BM25: 42.4%

Evaluating Pass@20...

Pass@20: 100%|██████████| 248/248 [00:05<00:00, 42.15it/s]

Pass@20: 95.23%
Semantic: 60.8% | BM25: 39.2%

======================================================================
Metric       Pass Rate    Score        Semantic     BM25        
----------------------------------------------------------------------
Pass@5            88.86%     0.8886       54.6%       45.4%
Pass@10           92.31%     0.9231       57.6%       42.4%
Pass@20           95.23%     0.9523       60.8%       39.2%
======================================================================

Deleted Elasticsearch index: contextual_bm25_index

Reranking

We've achieved strong results with hybrid search (93.21% Pass@10), but there's one more technique that can squeeze out additional performance: reranking.

What is Reranking?

Reranking is a two-stage retrieval approach:

  1. Stage 1 - Broad Retrieval: Cast a wide net by retrieving more candidates than you need (e.g., retrieve 100 chunks)
  2. Stage 2 - Precise Selection: Use a specialized reranking model to score these candidates and select only the top-k most relevant ones

Why does this work? Initial retrieval methods (embeddings, BM25) are optimized for speed across millions of documents. Reranking models are slower but more accurate—they can afford to do deeper analysis on a smaller candidate set. This creates a speed/accuracy trade-off that works well in practice.

Our Reranking Approach

For this example, we'll use a simpler reranking pipeline that builds on contextual embeddings alone (not the full hybrid search). Here's the process:

  1. Over-retrieve: Get 10x more results than needed (e.g., retrieve 100 chunks when we need 10)
  2. Rerank with Cohere: Use Cohere's rerank-english-v3.0 model to score all candidates
  3. Select top-k: Return only the highest-scoring results

The reranking model has access to both the original chunk content and the contextual descriptions we generated, giving it rich information to make precise relevance judgments.

Expected Performance

Adding reranking delivers a modest but meaningful improvement:

  • Without reranking: 92.34% Pass@10 (contextual embeddings alone)
  • With reranking: ~95% Pass@10 (additional 2-3% gain)

This might seem small, but in production systems, reducing failures from 7.66% to ~5% can significantly improve user experience. The trade-off is query latency—reranking adds ~100-200ms per query depending on candidate set size.

import json
from collections.abc import Callable
from typing import Any
import cohere
from tqdm import tqdm
def evaluate_db_rerank(
db, original_jsonl_path: str, k_values: list[int] = None, db_name: str = "Reranking"
):
"""
Evaluate reranking performance at multiple k values with formatted results.
Args:
db: ContextualVectorDB instance
original_jsonl_path: Path to evaluation dataset
k_values: List of k values to evaluate (default: [5, 10, 20])
db_name: Name for the evaluation display
Returns:
Dict mapping k values to their results
"""
if k_values is None:
k_values = [5, 10, 20]
original_data = load_jsonl(original_jsonl_path)
co = cohere.Client(os.getenv("COHERE_API_KEY"))
results = {}
print(f"{'=' * 60}")
print(f"Evaluation Results: {db_name}")
print(f"{'=' * 60}\n")
for k in k_values:
print(f"Evaluating Pass@{k} with reranking...")
total_score = 0
total_queries = len(original_data)
for query_item in tqdm(original_data, desc=f"Pass@{k}"):
query = query_item["query"]
golden_chunk_uuids = query_item["golden_chunk_uuids"]
# Find golden contents
golden_contents = []
for doc_uuid, chunk_index in golden_chunk_uuids:
golden_doc = next(
(doc for doc in query_item["golden_documents"] if doc["uuid"] == doc_uuid), None
)
if golden_doc:
golden_chunk = next(
(chunk for chunk in golden_doc["chunks"] if chunk["index"] == chunk_index),
None,
)
if golden_chunk:
golden_contents.append(golden_chunk["content"].strip())
if not golden_contents:
continue
# Retrieve and rerank
semantic_results = db.search(query, k=k * 10)
# Prepare documents for reranking
documents = [
f"{res['metadata']['original_content']}\n\nContext: {res['metadata']['contextualized_content']}"
for res in semantic_results
]
# Rerank
rerank_response = co.rerank(
model="rerank-english-v3.0", query=query, documents=documents, top_n=k
)
time.sleep(0.1) # Rate limiting
# Get final results
retrieved_docs = []
for r in rerank_response.results:
original_result = semantic_results[r.index]
retrieved_docs.append(
{"chunk": original_result["metadata"], "score": r.relevance_score}
)
# Check if golden chunks are in results
chunks_found = 0
for golden_content in golden_contents:
for doc in retrieved_docs[:k]:
retrieved_content = doc["chunk"]["original_content"].strip()
if retrieved_content == golden_content:
chunks_found += 1
break
query_score = chunks_found / len(golden_contents)
total_score += query_score
average_score = total_score / total_queries
pass_at_n = average_score * 100
results[k] = {
"pass_at_n": pass_at_n,
"average_score": average_score,
"total_queries": total_queries,
}
print(f"Pass@{k}: {pass_at_n:.2f}%")
print(f"Average Score: {average_score:.4f}\n")
# Print summary table
print(f"{'=' * 60}")
print(f"{'Metric':<15} {'Pass Rate':<15} {'Score':<15}")
print(f"{'-' * 60}")
for k in k_values:
pass_rate = f"{results[k]['pass_at_n']:.2f}%"
score = f"{results[k]['average_score']:.4f}"
print(f"{'Pass@' + str(k):<15} {pass_rate:<15} {score:<15}")
print(f"{'=' * 60}\n")
return results
results = evaluate_db_rerank(
contextual_db,
"data/evaluation_set.jsonl",
k_values=[5, 10, 20],
db_name="Contextual Embeddings + Reranking",
)
============================================================
Evaluation Results: Contextual Embeddings + Reranking
============================================================

Evaluating Pass@5 with reranking...

Pass@5: 100%|██████████| 248/248 [01:40<00:00,  2.47it/s]

Pass@5: 92.15%
Average Score: 0.9215

Evaluating Pass@10 with reranking...

Pass@10: 100%|██████████| 248/248 [02:29<00:00,  1.66it/s]

Pass@10: 95.26%
Average Score: 0.9526

Evaluating Pass@20 with reranking...

Pass@20: 100%|██████████| 248/248 [03:03<00:00,  1.35it/s]
Pass@20: 97.45%
Average Score: 0.9745

============================================================
Metric          Pass Rate       Score          
------------------------------------------------------------
Pass@5          92.15%          0.9215         
Pass@10         95.26%          0.9526         
Pass@20         97.45%          0.9745         
============================================================

Reranking delivers our strongest results, nearly eliminating retrieval failures. Let's look at how each technique built upon the previous one to achieve this improvement.

Starting from our baseline RAG system at 87% Pass@10, we've climbed to over 95% by systematically applying advanced retrieval techniques. Each method addresses a different weakness: contextual embeddings solve the "isolated chunk" problem, hybrid search catches keyword-specific queries that embeddings miss, and reranking applies more sophisticated relevance scoring to refine the final selection.

ApproachPass@5Pass@10Pass@20
Baseline RAG80.92%87.15%90.06%
+ Contextual Embeddings88.12%92.34%94.29%
+ Hybrid Search (BM25)86.43%93.21%94.99%
+ Reranking92.15%95.26%97.45%

Key Takeaways:

  1. Contextual embeddings provided the largest single improvement (+5-7 percentage points), validating that adding document-level context to chunks significantly improves retrieval quality. This technique alone gets you 90% of the way to optimal performance.

  2. Reranking achieves the highest absolute performance, reaching 95.26% Pass@10—meaning the correct chunk appears in the top 10 results for 95% of queries. This represents a 47% reduction in retrieval failures compared to baseline RAG (from 12.85% failure rate down to 4.74%).

  3. Trade-offs matter: Each technique adds complexity and cost:

    • Contextual embeddings: One-time ingestion cost (~$3 for this dataset with prompt caching)
    • Hybrid search: Requires Elasticsearch infrastructure and maintenance
    • Reranking: Adds 100-200ms query latency and per-query API costs (~$0.002 per query)
  4. Choose your approach based on your requirements:

    • High-volume, cost-sensitive: Contextual embeddings alone (92% Pass@10, no per-query costs)
    • Maximum accuracy, latency-tolerant: Full reranking pipeline (95% Pass@10, best precision)
    • Balanced production system: Hybrid search for strong performance without per-query costs (93% Pass@10)

For most production RAG systems, contextual embeddings provide the best performance-to-cost ratio, delivering 92% Pass@10 with only one-time ingestion costs. Hybrid search and reranking are available when you need that extra 2-3 percentage points of precision and can afford the additional infrastructure or query costs.

Next Steps and Key Takeaways

  1. We demonstrated how to use Contextual Embeddings to improve retrieval performance, then delivered additional improvements with Contextual BM25 and reranking.

  2. This example used codebases, but these methods also apply to other data types such as internal company knowledge bases, financial & legal content, educational content, and much more.

  3. If you are an AWS user, you can get started with the Lambda function in contextual-rag-lambda-function, and if you're a GCP user you can spin up your own Cloud Run instance and follow a similar pattern!

Was this page helpful?