Claude Cookbook

Summarization with Claude

Comprehensive guide to summarizing legal documents with evaluation and advanced techniques.

Alexander Bricken
Alexander Bricken
@Briiick
Published on August 7, 2024
Was this page helpful?

Summarization with Claude

Introduction

Summarization is a crucial task in natural language processing that involves condensing large amounts of text into shorter, more digestible formats while retaining key information. In today's information-rich world, the ability to quickly extract and synthesize essential points from lengthy documents is invaluable across various industries and applications.

This guide focuses on leveraging Claude's capabilities for summarization, with a particular emphasis on legal documents. Legal documents can often be long and tedious to read – particularly where there is a lot of fine print and legal terminology. We'll explore techniques for effective summarization of such documents, methods for evaluating summary quality, and strategies for systematically improving summarization performance.

Key aspects we'll cover include:

  • Crafting effective prompts for summarization
  • Extracting specific metadata from documents
  • Handling longer documents beyond typical token limits
  • Evaluating summary quality using automated methods (e.g., ROUGE scores and Promptfoo custom methods)
  • Iteratively improving summarization performance
  • General conclusive tips on how to optimize your summarization workflows

By the end of this guide, you'll have a solid understanding of how to implement and refine summarization tasks using Claude, along with a framework for applying these techniques to your own specific use cases.

Before we get going, it's worth talking about evaluations in this guide. Evaluating the quality of summarization is a notoriously challenging task. Unlike many other natural language processing tasks, summarization evaluation often lacks clear-cut, objective metrics. The process can be highly subjective, with different readers valuing different aspects of a summary. Traditional empirical methods like ROUGE scores, while useful, have limitations in capturing nuanced aspects such as coherence, factual accuracy, and relevance. Moreover, the "best" summary can vary depending on the specific use case, target audience, and desired level of detail. Despite these challenges, we explore several different approaches in this guide that can be leveraged, combining automated metrics, regular expressions, and task-specific criteria. In this guide we recognize that the most effective approach often involves a tailored combination of techniques suited to the particular summarization task at hand.

Table of Contents

  1. Setup
  2. Data Preparation
  3. Basic Summarization
  4. Multi-Shot Basic Summarization
  5. Advanced Techniques
  6. Summary Indexed Documents: An Advanced RAG Approach
  7. Evaluations
  8. Iterative Improvement
  9. Conclusion and Best Practices

Setup

To complete this guide, you'll need to install the following packages:

You'll also need an Claude API key.

Let's start by installing the required packages and setting up our environment:

# install packages
%pip install anthropic pypdf pandas matplotlib numpy rouge-score nltk seaborn --quiet
import re
import anthropic
import matplotlib.pyplot as plt
import numpy as np
import pandas as pd
import seaborn as sns
# Set up Anthropic client
# You can set up a .env file with your API key to keep it private, and import it like so:
# from dotenv import load_dotenv
# load_dotenv()
# or add your key directly
api_key = "ANTHROPIC_API_KEY" # Replace ANTHROPIC_API_KEY with your actual API key
client = anthropic.Anthropic(api_key=api_key)
def get_text(response):
"""Concatenate the text blocks of a response.
Current models may return a leading thinking block, so don't index content[0].
Raises if there is no text at all (e.g. the whole max_tokens budget went to thinking).
"""
text_blocks = [block.text for block in response.content if block.type == "text"]
if not text_blocks:
raise ValueError(
f"No text block in response (stop_reason={response.stop_reason}); "
"if stop_reason is 'max_tokens', raise max_tokens."
)
return "".join(text_blocks)
print("Setup complete!")
Setup complete!

Data Preparation

Before we can begin summarizing documents, we need to prepare our data. This involves extracting text from PDFs, cleaning the text, and ensuring it's ready for input into our language model. For the purposes of this demo, we have sourced a publicly available Sublease Agreement from the sec.gov website.

If you have any PDF you want to test this on, feel free to import it into this directory, and then change the file path below. If you want to just use a text blob via copy and paste, skip this step and define text = <text blob>.

Here's a set of functions to handle this process:

import re
import pypdf
pdf_path = "data/Sample Sublease Agreement.pdf"
def extract_text_from_pdf(pdf_path):
with open(pdf_path, "rb") as file:
reader = pypdf.PdfReader(file)
text = ""
for page in reader.pages:
text += page.extract_text() + "\n"
return text
def clean_text(text):
# Remove extra whitespace
text = re.sub(r"\s+", " ", text)
# Remove page numbers
text = re.sub(r"\n\s*\d+\s*\n", "\n", text)
return text.strip()
def prepare_for_llm(text, max_tokens=180000):
# Truncate text to fit within token limit (approximate)
return text[: max_tokens * 4] # Assuming average of 4 characters per token
def get_llm_text(path):
extracted_text = extract_text_from_pdf(path)
cleaned_text = clean_text(extracted_text)
llm_ready_text = prepare_for_llm(cleaned_text)
return llm_ready_text
# You can now use get_llm_text in your LLM prompt
text = get_llm_text(pdf_path)
print(text[:500])
EX-10.32 7 dex1032.htm SUBLEASE AGREEMENT Exhibit 10.32 SUBLEASE AGREEMENT THIS SUBLEASE AGREEMENT (“Sublease ”), is dated as of April 1, 2006, by and between COHEN BROTHERS, LLC d/b/a COHEN & COMP ANY (“Sublessor ”) and TABERNA CAPIT AL MANAGEMENT , LLC (“Sublessee ”), collectively , the “ Parties ” and each a “ Party ”. WHEREAS, Sublessor is the lessee under a written lease agreement dated June 22, 2005 wherein Brandywine Cira, L.P ., a Delaware limited partnership (“ Lessor ”), leased Suite N

This setup allows us to easily process PDF documents and prepare them for summarization. In the next section, we'll start with a basic summarization approach and then build upon it with more advanced techniques.

Basic Summarization

Let's start with a simple summarization function using Claude. This is a simple attempt at using Claude to summarize the text from the document above. As we progress through this guide, we will improve on this method.

One thing to note is while this might seem basic, we are actually using some important functionality of Claude already. One piece worth noting is the use of XML tags and stop sequences. The prompt asks Claude to wrap its output in <summary></summary> tags, so we can strip anything before the opening <summary> tag, and the stop sequence </summary> tells Claude to stop generating as soon as the summary is complete. This is a pattern we will continue to use throughout this guide.

def basic_summarize(text, max_tokens=8192):
# Prompt the model to summarize the text
prompt = f"""Summarize the following text in bullet points. Focus on the main ideas and key details:
{text}
Wrap your entire summary in <summary></summary> tags.
"""
response = client.messages.create(
model="claude-sonnet-5-5",
max_tokens=max_tokens,
system="You are a legal analyst known for highly accurate and detailed summaries of legal documents.",
messages=[{"role": "user", "content": prompt}],
stop_sequences=["</summary>"],
)
# The reply is wrapped in <summary> tags (the stop sequence trims the closing one);
# drop anything up to and including the opening tag.
return get_text(response).split("<summary>", 1)[-1].strip()
basic_response = basic_summarize(text, max_tokens=8192)
print(basic_response)
Key Points:
•Between parties: COHEN BROTHERS, LLC d/b/a COHEN & COMPANY (Sublessor) and TABERNA CAPITAL MANAGEMENT, LLC (Sublessee).
•Signed on April 1, 2006.
•Premises: 2,000 square feet of office space in Suite 1703 in the Cira Center at 2929 Arch Street, Philadelphia.

Major Terms:
•Term: 5 years starting April 1, 2006
•Payment: Fixed rent increases annually from $34.50/sf to $37.34/sf over the term.
•Utilities: Tenant pays for electricity and pro rata share of building expenses.
•Use: General office use only.
•Assignment/Subletting: Requires prior written consent of landlord.

Key Obligations:
•Tenant must maintain insurance including liability and property insurance.  
•Tenant responsible for interior maintenance/condition of the premises.
•Tenant must comply with all building rules and regulations.
•Tenant must maintain premises in good order and repair.

Notable Provisions:
•Sublessor can recapture premises if tenant tries to assign/sublet without proper consent.
•Default provisions give sublessor multiple remedies including termination and accelerated rent.  
•Tenant must indemnify landlord for claims related to tenant's use or actions.
•Tenant responsible for maintaining and repairing interior of premises.

This appears to be a fairly standard commercial office sublease with typical provisions regarding tenant obligations, insurance requirements, default remedies, etc. The sublessor retains significant control and remedies while the sublessee has standard obligations for an office tenant.

This basic approach provides a simple summary, but it may not capture all the nuances we need for legal or financial documents. As you'll notice too, when you rerun the cell above, there is no standard, formalized output. Instead, we retrieve a basic summarization of the document, without much structured output to parse through. This makes it harder to read, more difficult to trust (how do we know it didn't miss something?) and thus trickier to use in any real world context.

Let's see if we can tweak our prompt to get a more structure version of our summary.

Multi-Shot Basic Summarization

It's pretty cool that we can summarize massive documents so fast, but we can do even better. Let's try adding a few examples to our prompt to see if we can improve the output and create a bit of structure in our output before we move on to even more advanced techniques.

Note, here we haven't really change the actual format of the request, although we have appended 2 additional pieces:

  1. We've told the model "do not preamble". This can often be a good idea when it comes to constraining the model output to just the answer we want, without that initial form conversational angle you might be familiar with if you've used Claude before. It's particularly important when we aren't using other "instructions" within the prompt (as we might do later in this guide).
  2. We append 3 examples of summarized documents. This is called few-shot or multi-shot learning, and it can help the model understand what we're looking for.

Let's see how the output changes:

# We import from our data directory to save space in our notebook
from data.multiple_subleases import document1, document2, document3, sample1, sample2, sample3
def basic_summarize_multishot(text, max_tokens=8192):
# Prompt the model to summarize the text
prompt = f"""Summarize the following text in bullet points. Focus on the main ideas and key details:
{text}
Do not preamble. Wrap your entire summary in <summary></summary> tags.
Use these examples for guidance in summarizing:
<example1>
<original1>
{document1}
</original1>
<summary1>
{sample1}
</summary1>
</example1>
<example2>
<original2>
{document2}
</original2>
<summary2>
{sample2}
</summary2>
</example2>
<example3>
<original3>
{document3}
</original3>
<summary3>
{sample3}
</summary3>
</example3>
"""
response = client.messages.create(
model="claude-sonnet-5-5",
max_tokens=max_tokens,
system="You are a legal analyst known for highly accurate and detailed summaries of legal documents.",
messages=[{"role": "user", "content": prompt}],
stop_sequences=["</summary>"],
)
# The reply is wrapped in <summary> tags (the stop sequence trims the closing one);
# drop anything up to and including the opening tag.
return get_text(response).split("<summary>", 1)[-1].strip()
basic_multishot_response = basic_summarize_multishot(text, max_tokens=8192)
print(basic_multishot_response)
Description: This is a sublease agreement between Cohen Brothers, LLC (Sublessor) and Taberna Capital Management, LLC (Sublessee) for office space in Philadelphia.

<parties involved>
Sublessor: Cohen Brothers, LLC d/b/a Cohen & Company
Sublessee: Taberna Capital Management, LLC
Original lessor: Brandywine Cira, L.P.
</parties involved>

<property details> 
Address: 2929 Arch Street, Suite 1703, Philadelphia, PA
Description: 2,000 square feet of office space with access to file space, printers, copiers, kitchen, conference rooms
Permitted use: General office use
</property details>

<term and rent>
Start date: April 1, 2006
End date: 5 years from start date
Monthly rent:
• Months 1-12: $5,750
• Months 13-24: $5,865
• Months 25-36: $5,981.67
• Months 37-48: $6,101.67
• Months 49-60: $6,223.33
</term and rent>

<responsibilities>
Utilities: Not explicitly specified
Maintenance: Not explicitly specified
Repairs: Tenant responsible for damage repairs
Insurance: Tenant required to maintain liability insurance with $3M limit and workers compensation insurance
</responsibilities>

<special provisions>
Default: Detailed events of default and remedies specified
Holdover: Double rent for unauthorized holdover period
Assignment/Subletting: Not permitted without landlord consent
Alterations: Require landlord consent
Access to services: Includes file space, copiers, conference rooms, receptionist services
</special provisions>

If you look at the examples we provided, you see see that the format of the output above is the same (go to data/<any of the .txt files> to see). This is interesting – we didn't explicitly tell Claude to follow the format of the examples, but it seems to have picked up on it anyway. This illustrates the power of few-shot learning, and how Claude can generalize from a few examples to new inputs.

Advanced Summarization Techniques

Guided Summarization

Guided summarization is where we explicitly define a framework for the model to abide by in it's summarization task. We can do this all via prompting, changing the details of the prompt to guide Claude to be more or less verbose, include more or less technical terminology, or provide a higher or lower level summary of the context at hand. For legal documents, we can guide the summarization to focus on specific aspects.

Note, we could likely accomplish the same formatted output we reveal below via examples (which we explored above)!

def guided_legal_summary(text, max_tokens=8192):
# Prompt the model to summarize the text
prompt = f"""Summarize the following legal document. Focus on these key aspects:
1. Parties involved
2. Main subject matter
3. Key terms and conditions
4. Important dates or deadlines
5. Any unusual or notable clauses
Provide the summary in bullet points under each category. Wrap your entire summary in <summary></summary> tags.
Document text:
{text}
"""
response = client.messages.create(
model="claude-sonnet-5-5",
max_tokens=max_tokens,
system="You are a legal analyst known for highly accurate and detailed summaries of legal documents.",
messages=[{"role": "user", "content": prompt}],
stop_sequences=["</summary>"],
)
# The reply is wrapped in <summary> tags (the stop sequence trims the closing one);
# drop anything up to and including the opening tag.
return get_text(response).split("<summary>", 1)[-1].strip()
# Example usage
legal_summary = guided_legal_summary(text)
print(legal_summary)
1. Parties Involved
- Sublessor: Cohen Brothers, LLC d/b/a Cohen & Company
- Sublessee: Taberna Capital Management, LLC
- Original Landlord: Brandywine Cira, L.P. (Master Lease landlord)

2. Main Subject Matter
- Sublease agreement for Suite 1703 at Cira Centre, 2929 Arch Street, Philadelphia, PA
- 2,000 square feet of office space within the Master Premises of 13,777 rentable square feet
- Includes furniture, file space, printers, copiers, kitchen, conference room facilities and receptionist/secretarial services

3. Key Terms and Conditions
- Initial Term: 5 years from April 1, 2006 
- Fixed Rent: Escalating annual rent schedule starting at $34.50/sq ft in Year 1 ($69,000 annually) up to $37.34/sq ft in Year 5 ($74,680 annually)
- Pro rata share of operating expenses and utilities
- No assignment or subletting without Sublessor's prior written consent
- Sublessee takes premises "AS IS"
- Sublessee must maintain required insurance coverage
- Default provisions for non-payment, breach of lease terms, bankruptcy, etc.

4. Important Dates/Deadlines  
- Commencement Date: April 1, 2006
- Expiration Date: 5 years from Commencement Date
- Fixed Rent payable monthly in advance on 1st of each month
- 5-day grace period for late payments before default

5. Notable Clauses
- Indemnification requirements for both parties
- Holdover rent at 2x monthly rate if Sublessee remains after term ends
- Sublessor not liable for utilities/services interruption
- Sublessee responsible for any construction liens
- Confession of judgment provision
- Waiver of jury trial provision

This certainly makes it easier to parse out the most relevant sections of the document and understand the implications of specific line items and important clauses.

Domain-Specific Guided Summarization

You could give the above guided summarization prompt to any type of document, but we can make it even more powerful by tailoring it to specific document types. For example, if we know we're dealing with a sublease agreement, we can guide the model to focus on the most relevant legal terms and concepts for that particular type of document. This would be most relevant when we are working on a specific use case using Claude and explicitly know the most relevant values we want to extract.

Here's an example of how we might modify our guided summarization function for sublease agreements. Note that we'll also add the 'model' as an additional parameter to our function so that we can more easily choose different models for summarization based upon the task:

def guided_sublease_summary(text, model="claude-sonnet-5-5", max_tokens=8192):
# Prompt the model to summarize the sublease agreement
prompt = f"""Summarize the following sublease agreement. Focus on these key aspects:
1. Parties involved (sublessor, sublessee, original lessor)
2. Property details (address, description, permitted use)
3. Term and rent (start date, end date, monthly rent, security deposit)
4. Responsibilities (utilities, maintenance, repairs)
5. Consent and notices (landlord's consent, notice requirements)
6. Special provisions (furniture, parking, subletting restrictions)
Provide the summary in bullet points nested within the XML header for each section. For example:
<parties involved>
- Sublessor: [Name]
// Add more details as needed
</parties involved>
If any information is not explicitly stated in the document, note it as "Not specified". Do not preamble. Wrap your entire summary in <summary></summary> tags.
Sublease agreement text:
{text}
"""
response = client.messages.create(
model=model,
max_tokens=max_tokens,
system="You are a legal analyst specializing in real estate law, known for highly accurate and detailed summaries of sublease agreements.",
messages=[{"role": "user", "content": prompt}],
stop_sequences=["</summary>"],
)
# The reply is wrapped in <summary> tags (the stop sequence trims the closing one);
# drop anything up to and including the opening tag.
return get_text(response).split("<summary>", 1)[-1].strip()
# Example usage
sublease_summary = guided_sublease_summary(text)
print(sublease_summary)
<parties involved>
- Sublessor: Cohen Brothers, LLC (d/b/a Cohen & Company) 
- Sublessee: Taberna Capital Management, LLC
- Original Lessor: Brandywine Cira, L.P. (Master Lease holder)
</parties involved>

<property details>
- Address: 2929 Arch Street, Suite 1703, Philadelphia, PA
- Description: 2,000 square feet of office space in Suite 1703 
- Permitted Use: General office use
- Includes: Access to file space, printers, copiers, kitchen, conference rooms, receptionist/secretarial services
</property details>

<term and rent>
- Start Date: April 1, 2006
- End Date: 5 years from commencement
- Monthly Rent: Escalating schedule starting at $5,750 in year 1 up to $6,223.33 in year 5
- Security Deposit: Not specified
</term and rent>

<responsibilities>
- Utilities: Sublessee pays proportional share of utilities and operating expenses
- Maintenance: Sublessor responsible for base building maintenance
- Repairs: Sublessee responsible for repairs due to its use
- Insurance: Sublessee must maintain general liability and property insurance
</responsibilities>

<consent and notices>
- Landlord's Consent: Required for assignment/subletting
- Notice Requirements: All notices must be in writing and delivered to specified addresses
- Sublessor's Consent: Required for alterations, improvements, signage
</consent and notices>

<special provisions>
- Furniture: Included in lease
- Parking: Not included
- Assignment: No assignment/subletting without Sublessor's consent
- Default Remedies: Specified remedies including termination and accelerated rent
</special provisions>

Because we decided to output each section of the summary in XML tags, we can now parse them individually out like so (this could also be done via JSON or any other format):

import re
def parse_sections_regex(text):
pattern = r"<(.*?)>(.*?)</\1>"
matches = re.findall(pattern, text, re.DOTALL)
parsed_sections = {}
for tag, content in matches:
items = [item.strip("- ").strip() for item in content.strip().split("\n") if item.strip()]
parsed_sections[tag] = items
return parsed_sections
# Parse the sections
parsed_sections = parse_sections_regex(sublease_summary)
# Check if parsing was successful
if isinstance(parsed_sections, dict) and "parties involved" in parsed_sections:
print("Parties involved:")
for item in parsed_sections["parties involved"]:
print(f"- {item}")
else:
print("Error: Parsing failed or 'parties involved' section not found.")
print("Parsed result:", parsed_sections)
Parties involved:
- Sublessor: Cohen Brothers, LLC (d/b/a Cohen & Company)
- Sublessee: Taberna Capital Management, LLC
- Original Lessor: Brandywine Cira, L.P. (Master Lease holder)

Including the Context of Multiple Documents (Meta-Summarization)

What if we have a lot of documents related to the same client? We can use a chunking method in order to handle this. This is a technique that involves breaking down documents into smaller, manageable chunks and then processing each chunk separately. We can then combine the summaries of each chunk to create a meta-summary of the entire document. This can be particularly helpful when we want to summarize a large number of documents or when we want to summarize a single document that is very long.

Here's an example of how we might do this:

from data.multiple_subleases import document1, document2, document3
def chunk_text(text, chunk_size=2000):
return [text[i : i + chunk_size] for i in range(0, len(text), chunk_size)]
def summarize_long_document(text, max_tokens=8192):
chunks = chunk_text(text)
# Iterate over chunks and summarize each one
# We use guided_legal_summary here, but you can use basic_summarize or any other summarization function
# Note that we'll also use Haiku for the interim summaries, and Sonnet for the final summary
chunk_summaries = [
guided_sublease_summary(chunk, model="claude-haiku-5-5", max_tokens=max_tokens)
for chunk in chunks
]
final_summary_prompt = f"""
You are looking at the chunked summaries of multiple documents that are all related. Combine the following summaries of the document from different truthful sources into a coherent overall summary:
{"".join(chunk_summaries)}
1. Parties involved (sublessor, sublessee, original lessor)
2. Property details (address, description, permitted use)
3. Term and rent (start date, end date, monthly rent, security deposit)
4. Responsibilities (utilities, maintenance, repairs)
5. Consent and notices (landlord's consent, notice requirements)
6. Special provisions (furniture, parking, subletting restrictions)
Provide the summary in bullet points nested within the XML header for each section. For example:
<parties involved>
- Sublessor: [Name]
// Add more details as needed
</parties involved>
If any information is not explicitly stated in the document, note it as "Not specified". Wrap your entire summary in <summary></summary> tags.
Summary:
"""
response = client.messages.create(
model="claude-sonnet-5-5",
max_tokens=max_tokens,
system="You are a legal expert that summarizes notes on one document.",
messages=[{"role": "user", "content": final_summary_prompt}],
stop_sequences=["</summary>"],
)
# The reply is wrapped in <summary> tags (the stop sequence trims the closing one);
# drop anything up to and including the opening tag.
return get_text(response).split("<summary>", 1)[-1].strip()
# Example usage
# combine 3 documents (all related) together
text = document1 + document2 + document3
long_summary = summarize_long_document(text)
print(long_summary)
<parties involved>
- Sublessor: Apex Innovations, Inc. (Delaware corporation) later identified as TechHub Enterprises, LLC
- Sublessee: NanoSphere Solutions, Inc. and Quantum Dynamics, LLC (California LLC)
- Original Lessor: Innovate Properties, LLP
</parties involved>

<property details>
- Address: 9876 Innovation Park, Building C, San Francisco, CA 94107
- Description: Approximately 15,000-25,000 square feet of office and laboratory space
- Permitted Use: General office purposes, research and development, and laboratory uses consistent with BSL-2 facility requirements
</property details>

<term and rent>
- Start Date: September 1, 2023
- End Date: August 31, 2026 (with option to extend for 3-5 additional years)
- Monthly Rent: Starting at $75,000/month with annual 3% increases
- Security Deposit: $450,000-$787,500
</term and rent>

<responsibilities>
- Utilities: Sublessee responsible for all utilities and services, including electricity, gas, water, sewer, telephone, internet, and janitorial
- Maintenance: Sublessee responsible for interior maintenance, repairs and replacements, including walls, floors, ceilings, doors, windows, fixtures
- Repairs: Sublessee responsible for repairs except building structure, exterior walls, roof which are Sublessor's responsibility
</responsibilities>

<consent and notices>
- Landlord's Consent: Required for assignments, subletting, alterations
- Notice Requirements: 30 days written notice for defaults, insurance changes; 9-12 months notice for term extensions
</consent and notices>

<special provisions>
- Furniture: Right to install furniture/equipment 15-30 days before commencement
- Parking: Non-exclusive right to use common parking facilities
- Subletting Restrictions: No assignment/subletting without prior written consent, except to affiliated entities
- Additional: Hazardous materials restrictions, OFAC compliance requirements, jury trial waiver
</special provisions>

Summary Indexed Documents: An Advanced RAG Approach

Summary Indexed Documents is an advanced approach to Retrieval-Augmented Generation (RAG) that operates at the document level.

This method offers several advantages over traditional RAG techniques, particularly in scenarios involving large documents or when precise information retrieval is crucial.

How It Works

  1. Document Summarization: Generate concise summaries for each document in your corpus (subset of text is queried and quickly summarized).
  2. Context Window Optimization: Ensure all summaries fit within the context window of your language model.
  3. Relevancy Scoring: Ask a model to rank the relevance of each summary to the query being asked.
  4. Reranking (Optional): Apply reranking techniques to further refine and compress the top-K results.
  5. Answer the query at-hand.

There are some distinct advantages to this approach:

  • More efficient way of ranking documents for retrieval, using less context than traditional RAG methods.
  • Superior Performance on Specific Tasks: Outperforms other RAG methods, consistently ranking the correct document first.
  • Optimized Information Retrieval: Reranking helps compress results, ensuring the most concise and relevant information is presented to the model.
class LegalSummaryIndexedDocuments:
def __init__(self, client):
self.client = client # Claude client
self.documents: list[dict[str, str]] = [] # List of docs to store
self.summaries: list[str] = []
def add_document(self, doc_id: str, content: str):
# Adds a document to the index
self.documents.append({"id": doc_id, "content": content})
def generate_summaries(self):
# Generates summaries for all documents in the index
for doc in self.documents:
summary = self._generate_legal_summary(doc["content"])
self.summaries.append(summary)
def _generate_legal_summary(self, content: str) -> str:
# Note how we constrain the content to a maximum of 2000 words. We do this because we don't need that much information for the intial ranking.
prompt = f"""
Summarize the following sublease agreement. Focus on these key aspects:
1. Parties involved (sublessor, sublessee, original lessor)
2. Property details (address, description, permitted use)
3. Term and rent (start date, end date, monthly rent, security deposit)
4. Responsibilities (utilities, maintenance, repairs)
5. Consent and notices (landlord's consent, notice requirements)
6. Special provisions (furniture, parking, subletting restrictions)
Provide the summary in bullet points nested within the XML header for each section. For example:
<parties involved>
- Sublessor: [Name]
// Add more details as needed
</parties involved>
If any information is not explicitly stated in the document, note it as "Not specified". Wrap your entire summary in <summary></summary> tags.
Sublease agreement text:
{content[:2000]}...
Summary:
"""
response = client.messages.create(
model="claude-sonnet-5-5",
max_tokens=8192,
messages=[{"role": "user", "content": prompt}],
stop_sequences=["</summary>"],
)
# Drop anything up to and including the opening <summary> tag
return get_text(response).split("<summary>", 1)[-1].strip()
def rank_documents(self, query: str, top_k: int = 3) -> list[tuple[str, float]]:
"""
Rank documents based on their relevance to the given query.
We use Haiku here as a cheaper, faster model for ranking.
"""
ranked_scores = []
for summary in self.summaries:
prompt = f"Legal document summary: {summary}\n\nLegal query: {query}\n\nRate the relevance of this legal document to the query on a scale of 0 to 10. Only output the numeric value:"
response = client.messages.create(
model="claude-haiku-5-5",
max_tokens=1024,
output_config={"effort": "low"},
messages=[{"role": "user", "content": prompt}],
)
match = re.search(r"\d+(?:\.\d+)?", get_text(response))
ranked_score = float(match.group()) if match else 0.0
ranked_scores.append(ranked_score)
ranked_indices = np.argsort(ranked_scores)[::-1][:top_k]
return [(self.documents[i]["id"], ranked_scores[i]) for i in ranked_indices]
def extract_relevant_clauses(self, doc_id: str, query: str) -> list[str]:
"""
Extracts relevant clauses from a document based on a query.
"""
doc_content = next(doc["content"] for doc in self.documents if doc["id"] == doc_id)
prompt = f"""
Given the following legal query and document content, extract the most relevant clauses or sections and write the answer to the query.
Provide each relevant clause or section separately, preserving the original legal language:
Legal query: {query}
Document content: {doc_content}...
Relevant clauses or sections (separated by '---'):"""
response = client.messages.create(
model="claude-sonnet-5-5",
max_tokens=8192,
messages=[{"role": "user", "content": prompt}],
)
clauses = re.split(r"\n\s*---\s*\n", get_text(response).strip())
return [clause.strip() for clause in clauses if clause.strip()]
from data.multiple_subleases import document1, document2, document3
lsid = LegalSummaryIndexedDocuments(client=client)
# Add documents
lsid.add_document("doc1", document1)
lsid.add_document("doc2", document2)
lsid.add_document("doc3", document3)
# Generate summaries - this would happen at ingestion
lsid.generate_summaries()
# Rank documents for a legal query
legal_query = "What contract is for the sublessor Apex Innovations, LLC?"
ranked_results = lsid.rank_documents(legal_query)
print("Initial ranking:", ranked_results)
# Extract relevant clauses from the top-ranked document
top_doc_id = ranked_results[0][0]
relevant_clauses = lsid.extract_relevant_clauses(top_doc_id, legal_query)
print("\nRelevant clauses from the top-ranked document:")
for i, clause in enumerate(relevant_clauses[1:], 1):
print(f"Clause {i}: {clause}")
Initial ranking: [('doc1', 8.0), ('doc3', 0.0), ('doc2', 0.0)]

Relevant clauses from the top-ranked document:
Clause 1: COMMERCIAL SUBLEASE AGREEMENT

THIS COMMERCIAL SUBLEASE AGREEMENT (hereinafter referred to as the "Sublease") is made and entered into on this 15th day of August, 2023 (the "Effective Date"), by and between:

SUBLESSOR: Apex Innovations, Inc., a Delaware corporation with its principal place of business at 1234 Tech Boulevard, Suite 5000, San Francisco, CA 94105 (hereinafter referred to as the "Sublessor")
Clause 2: WHEREAS, Sublessor is the Tenant under that certain Master Lease Agreement dated January 1, 2020 (hereinafter referred to as the "Master Lease"), wherein Innovate Properties, LLP (hereinafter referred to as the "Master Lessor") leased to Sublessor those certain premises consisting of approximately 50,000 square feet of office space located at 9876 Innovation Park, Building C, Floors 10-12, San Francisco, CA 94107 (hereinafter referred to as the "Master Premises");
Clause 3: Answer: There appears to be an error in the legal query. The query refers to "Apex Innovations, LLC" but the document shows that the sublessor is actually "Apex Innovations, Inc.", a Delaware corporation. The contract for Apex Innovations, Inc. is:

1. A Commercial Sublease Agreement dated August 15, 2023, where they are the Sublessor
2. A Master Lease Agreement dated January 1, 2020, where they are the Tenant under Innovate Properties, LLP

Best Practices for Summarization RAG

  • Optimal Summary Length: Experiment with different summary lengths to find the right balance between conciseness and informativeness.
  • Iterative Reranking: Consider multiple rounds of reranking for more precise results, especially with larger document sets.
  • Caching: Implement caching mechanisms for summaries and initial rankings to improve performance on repeated queries.

Summary Indexed Documents offer a powerful approach to RAG, particularly excelling in scenarios involving large documents or when precise information retrieval is crucial. By leveraging document summarization, log probability scoring, and optional reranking, this method provides an efficient and effective way to retrieve and present relevant information to language models.

Evaluations

As mentioned in the introduction to this cookbook, evaluating the quality of a summary is hard work. This is because there are many ways to summarize a document, and different summaries may be equally valid. Depending on the use case, different aspects of a summary may be more or less important.

You can read more about our empirical methodology to prompt engineering here. Using a Jupyter Notebook is a great way to start prompt engineering but as your datasets grow larger and your prompts more numerous it is important to leverage tooling that will scale with you.

In this section of the guide we will explore using Promptfoo an open source LLM evaluation toolkit. To get started head over to the ./evaluation directory and checkout the ./evaluation/README.md.

When you have successfully run an evaluation come back here to view the results. You can also view the results in a dynamic way using the command npx promptfoo@latest view, after creating some results.

import re
import matplotlib.pyplot as plt
import pandas as pd
import seaborn as sns
%matplotlib inline
plt.style.use("seaborn-v0_8")
# Load the data
df = pd.read_csv("data/results.csv")
# Function to extract PASS/FAIL and score
def extract_result(text):
match = re.search(r"\[(PASS|FAIL)\]\s*\((\d+\.\d+)\)", str(text))
if match:
return match.group(1), float(match.group(2))
return "UNKNOWN", 0.0
# Apply the extraction to relevant columns
for col in df.columns[2:]:
df[f"{col}_result"], df[f"{col}_score"] = zip(*df[col].apply(extract_result), strict=False)
# Prepare data for grouped accuracy score
# These labels match the provider columns in the checked-in data/results.csv, which is a recorded
# run of Claude 3.5 Sonnet vs Claude 3 Haiku. If you re-run the promptfoo eval, change them to
# match the provider labels in evaluation/promptfooconfig.yaml ("Sonnet", "Haiku").
models = ["3.5 Sonnet", "3.0 Haiku"]
prompts = ["basic_summarize", "guided_legal_summary", "summarize_long_document"]
results = []
for model in models:
for prompt in prompts:
col = f"[{model}] prompts.py:{prompt}_result"
if col in df.columns:
pass_rate = (df[col] == "PASS").mean()
results.append({"Model": model, "Prompt": prompt, "Pass Rate": pass_rate})
result_df = pd.DataFrame(results)
# 1. Grouped bar chart for accuracy scores
plt.figure(figsize=(12, 6))
result_pivot = result_df.pivot(index="Prompt", columns="Model", values="Pass Rate")
result_pivot.plot(kind="bar")
plt.title("Pass Rate by Model and Prompt")
plt.ylabel("Pass Rate")
plt.legend(title="Model")
plt.xticks(rotation=45, ha="right")
plt.tight_layout()
plt.show()
# 2. Box plot of scores
plt.figure(figsize=(8, 8))
score_cols = [col for col in df.columns if col.endswith("_score")]
score_data = df[score_cols].melt()
sns.boxplot(x="variable", y="value", data=score_data)
plt.title("Distribution of Scores")
plt.xticks(rotation=90)
plt.xlabel("Model and Prompt")
plt.ylabel("Score")
plt.tight_layout()
plt.show()
# Display summary statistics
summary_stats = df[[col for col in df.columns if col.endswith("_score")]].describe()
display(summary_stats)
/var/folders/c8/rjj6d5_15tj4qh_zhlnz9xxr0000gp/T/ipykernel_58010/2701104606.py:7: MatplotlibDeprecationWarning: The seaborn styles shipped by Matplotlib are deprecated since 3.6, as they no longer correspond to the styles shipped by seaborn. However, they will remain available as 'seaborn-v0_8-<style>'. Alternatively, directly use the seaborn API instead.
  plt.style.use('seaborn')

<Figure size 1200x600 with 0 Axes>
       [3.0 Haiku] prompts.py:basic_summarize_score  \
count                                      9.000000   
mean                                       1.423333   
std                                        0.135647   
min                                        1.190000   
25%                                        1.400000   
50%                                        1.440000   
75%                                        1.510000   
max                                        1.600000   

       [3.0 Haiku] prompts.py:guided_legal_summary_score  \
count                                           9.000000   
mean                                            1.443333   
std                                             0.146969   
min                                             1.270000   
25%                                             1.300000   
50%                                             1.450000   
75%                                             1.490000   
max                                             1.660000   

       [3.0 Haiku] prompts.py:summarize_long_document_score  \
count                                           9.000000      
mean                                            1.522222      
std                                             0.092030      
min                                             1.440000      
25%                                             1.460000      
50%                                             1.460000      
75%                                             1.630000      
max                                             1.660000      

       [3.5 Sonnet] prompts.py:basic_summarize_score  \
count                                       9.000000   
mean                                        1.088889   
std                                         0.535547   
min                                         0.000000   
25%                                         1.210000   
50%                                         1.290000   
75%                                         1.400000   
max                                         1.490000   

       [3.5 Sonnet] prompts.py:guided_legal_summary_score  \
count                                           9.000000    
mean                                            1.330000    
std                                             0.086458    
min                                             1.230000    
25%                                             1.280000    
50%                                             1.310000    
75%                                             1.340000    
max                                             1.480000    

       [3.5 Sonnet] prompts.py:summarize_long_document_score  
count                                           9.000000      
mean                                            1.475556      
std                                             0.285750      
min                                             0.750000      
25%                                             1.450000      
50%                                             1.600000      
75%                                             1.640000      
max                                             1.650000

Output image

Output image

Looking at the results of the recorded run checked in as data/results.csv (Claude 3.5 Sonnet vs Claude 3 Haiku), the best performer was 3.5 Sonnet, with a 66% pass rate across all evals and only 3 failed tests out of 45 (when one test fails for a prompt, it's deemed a fail). And this is just the beginning – we are using entirely notional data here that was either (a) generated by Claude, or (b) taken from the SEC gov website. We can do much better when we have real data, because we know more about the distinct problem set we are working with.

Iterative Improvement

As we look into the eval results more, there's continued room for improvement. This is where the iterative part of prompt engineering comes in. Here are some steps we can take to improve our results:

  1. Analyze the Promptfoo results to identify strengths and weaknesses – for example, it seems our contains eval was failing a lot. This is probably because some of the documents don't contain the information which is required in the XML tags. We should refine this eval if we are to accurately assess performance (but this is just an example!).
  2. Refine prompts to address specific issues (e.g., improve conciseness or completeness) – we saw that multi-shot was an initial really good first attempt. This is somethign we should incorporate alongside some of the advanced techniques to improve performance further.
  3. Experiment with different chunking strategies for long documents.
  4. Tune the max_tokens parameter (sampling parameters such as temperature are not supported on current Claude models).
  5. Implement post-processing steps to enhance summary quality.

Conclusion and Best Practices

In this guide, we've covered a range of techniques for summarizing documents with Claude, with a focus on legal documents. Building a perfect summarization system and eval framework for summarization is an art: it requires a combination of these methods in order to succeed. As we mentioned at the beginning, summarization is a very subjective topic, and yet we've had a good stab at finding feasible ways to evaluate it and feel comfortable with our results. Always remember too – you aren't benchmarking your results against 100% accuracy. You're benchmarking against how well you could perform this complex task yourself; and with the speed and efficiency of Claude as demonstrated in this guide, you start to realise the true benefits to such a methodological approach, so you can spend time on the real decision making.

Wrapping up the advice here, we've included some best practices to keep in mind:

  1. Craft clear and specific prompts. Use things like "don't preamble" to constrain the output.
  2. Use at least 2 examples.
  3. Use guided summarization for domain-specific documents.
  4. Implement effective, advanced strategies for long documents.
  5. Regularly evaluate and refine your approach.
  6. Consider the ethical implications and limitations of AI-generated summaries.
Was this page helpful?