Claude Cookbook

Text to SQL with Claude

Convert natural language queries to SQL using RAG, chain-of-thought, and self-improvement techniques.

Mahesh Murag
Mahesh Murag
@maheshmurag
Published on September 23, 2024
Was this page helpful?

Text to SQL with Claude

Introduction

Text to SQL is a natural language processing task that converts human-readable text queries into structured SQL queries. This lets users interact with databases using natural language.

Claude can understand context, interpret complex queries, and generate accurate SQL statements. This guide focuses on using Claude to build a robust Text to SQL system.

Why is Text to SQL Useful?

Text to SQL is valuable for several reasons:

  1. Accessibility: Non-technical users can query databases without knowing SQL syntax, making data access easier within organizations.

  2. Efficiency: Data analysts and scientists can quickly prototype queries using natural language.

  3. Integration: It enables more intuitive interfaces for database interactions in applications and chatbots.

  4. Complex Query Generation: LLMs can generate complex SQL queries involving multiple joins, subqueries, and aggregations, which can be time-consuming for humans to write.

What This Guide Covers

This guide will walk you through building a Text to SQL system using LLMs. We'll cover:

  1. Setting up a test SQLite database
  2. Effective prompting for Text to SQL conversion
  3. RAG (Retrieval Augmented Generation) to handle more complex database systems
  4. Self-improvement and iteration of Claude's outputs
  5. Evaluations

By the end of this guide, you'll understand how to implement and refine Text to SQL tasks using Claude, and have a framework for applying these techniques to your own projects.

Table of Contents

  1. Introduction
  2. Setup
  3. Creating a Basic Text to SQL Prompt
  4. Improving the Prompt with Examples
  5. Using Chain-of-Thought Prompting
  6. Implementing RAG for Complex Database Schemas
  7. Implementing Query Self-Improvement
  8. Evaluations
  9. Further Exploration & Next Steps

Setup

Let's set up our environment and create a test SQLite database with two tables: employees and departments. We'll use this database throughout our guide.

%pip install -q anthropic pandas voyageai matplotlib seaborn
Note: you may need to restart the kernel to use updated packages.
import os
import sqlite3
import pandas as pd
from anthropic import Anthropic
from IPython.display import display
# Set your Claude API key
os.environ["ANTHROPIC_API_KEY"] = "YOUR_ANTHROPIC_API_KEY"
os.environ["VOYAGE_API_KEY"] = "YOUR_VOYAGE_API_KEY"
# Initialize the Anthropic client
client = Anthropic()
MODEL_NAME = "claude-sonnet-5-5"
# Filepath to the SQLite database
DATABASE_PATH = "data/data.db"

Create a Test Database

import random
from datetime import datetime, timedelta
if not os.path.exists(DATABASE_PATH):
print("Database does not exist. Creating and populating...")
# Create a new SQLite database and tables
with sqlite3.connect(DATABASE_PATH) as conn:
cursor = conn.cursor()
cursor.executescript("""
CREATE TABLE IF NOT EXISTS departments (
id INTEGER PRIMARY KEY,
name TEXT NOT NULL,
location TEXT
);
CREATE TABLE IF NOT EXISTS employees (
id INTEGER PRIMARY KEY,
name TEXT NOT NULL,
age INTEGER,
department_id INTEGER,
salary REAL,
hire_date DATE,
FOREIGN KEY (department_id) REFERENCES departments (id)
);
""")
# Insert sample data
cursor.executemany(
"INSERT INTO departments VALUES (?,?,?)",
[
(1, "HR", "New York"),
(2, "Engineering", "San Francisco"),
(3, "Marketing", "Chicago"),
(4, "Sales", "Los Angeles"),
(5, "Finance", "Boston"),
(6, "Customer Support", "Dallas"),
(7, "Research", "Seattle"),
(8, "Legal", "Washington D.C."),
(9, "Product", "Austin"),
(10, "Operations", "Denver"),
],
)
first_names = [
"John",
"Jane",
"Bob",
"Alice",
"Charlie",
"Diana",
"Edward",
"Fiona",
"George",
"Hannah",
"Ian",
"Julia",
"Kevin",
"Laura",
"Michael",
"Nora",
"Oliver",
"Patricia",
"Quentin",
"Rachel",
"Steve",
"Tina",
"Ulysses",
"Victoria",
"William",
"Xena",
"Yannick",
"Zoe",
]
last_names = [
"Smith",
"Johnson",
"Williams",
"Jones",
"Brown",
"Davis",
"Miller",
"Wilson",
"Moore",
"Taylor",
"Anderson",
"Thomas",
"Jackson",
"White",
"Harris",
"Martin",
"Thompson",
"Garcia",
"Martinez",
"Robinson",
"Clark",
"Rodriguez",
"Lewis",
"Lee",
"Walker",
"Hall",
"Allen",
"Young",
"King",
]
employees_data = []
for i in range(1, 201): # Generate 200 employees
name = f"{random.choice(first_names)} {random.choice(last_names)}"
age = random.randint(22, 65)
department_id = random.randint(1, 10)
salary = round(random.uniform(40000, 200000), 2)
hire_date = (datetime.now() - timedelta(days=random.randint(0, 3650))).strftime(
"%Y-%m-%d"
)
employees_data.append((i, name, age, department_id, salary, hire_date))
cursor.executemany("INSERT INTO employees VALUES (?,?,?,?,?,?)", employees_data)
print("Database created and populated successfully.")
else:
print("Database already exists. Skipping creation and population.")
# Display table contents
with sqlite3.connect(DATABASE_PATH) as conn:
for table in ["departments", "employees"]:
df = pd.read_sql_query(f"SELECT * FROM {table}", conn)
print(f"\n{table.capitalize()} table:")
display(df)
Database already exists. Skipping creation and population.

Departments table:

   id              name         location
0   1                HR         New York
1   2       Engineering    San Francisco
2   3         Marketing          Chicago
3   4             Sales      Los Angeles
4   5           Finance           Boston
5   6  Customer Support           Dallas
6   7          Research          Seattle
7   8             Legal  Washington D.C.
8   9           Product           Austin
9  10        Operations           Denver

Employees table:

      id             name  age  department_id     salary   hire_date
0      1    Michael Allen   57              9  151012.98  2016-02-04
1      2        Nora Hall   23              8  186548.83  2018-01-27
2      3  Patricia Miller   49              5   43540.04  2020-06-07
3      4   Alice Martinez   48              7  131993.17  2021-01-21
4      5  Patricia Walker   59              5  167151.15  2020-05-24
..   ...              ...  ...            ...        ...         ...
195  196     Hannah Clark   31             10  195944.00  2017-11-08
196  197      Alice Davis   46              5  145584.16  2022-02-13
197  198     Charlie Hall   37              1   53690.40  2024-06-18
198  199     Alice Garcia   50              5   92372.26  2024-02-01
199  200      Laura Young   25              9   64738.56  2015-08-02

[200 rows x 6 columns]

Creating a Basic Text to SQL Prompt

Now that we have our database set up, let's create a basic prompt for Text to SQL conversion. A good prompt should include:

  1. Clear instructions for what we want the model to do
  2. The user's query
  3. The database's schema, so Claude knows how to translate the user's query
def get_schema_info(db_path):
conn = sqlite3.connect(db_path)
cursor = conn.cursor()
schema_info = []
# Get all tables
cursor.execute("SELECT name FROM sqlite_master WHERE type='table';")
tables = cursor.fetchall()
for (table_name,) in tables:
# Get columns for this table
cursor.execute(f"PRAGMA table_info({table_name})")
columns = cursor.fetchall()
table_info = f"Table: {table_name}\n"
table_info += "\n".join(f" - {col[1]} ({col[2]})" for col in columns)
schema_info.append(table_info)
conn.close()
return "\n\n".join(schema_info)
# Get the schema info
schema = get_schema_info(DATABASE_PATH)
print(schema)
Table: departments
  - id (INTEGER)
  - name (TEXT)
  - location (TEXT)

Table: employees
  - id (INTEGER)
  - name (TEXT)
  - age (INTEGER)
  - department_id (INTEGER)
  - salary (REAL)
  - hire_date (DATE)

Now that we have our schema information, let's create a basic prompt:

def generate_prompt(schema, query):
return f"""
You are an AI assistant that converts natural language queries into SQL.
Given the following SQL database schema:
<schema>
{schema}
</schema>
Convert the following natural language query into SQL:
<query>
{query}
</query>
Provide only the SQL query in your response, enclosed within <sql> tags.
"""
# Test the prompt
user_query = "What are the names of all employees in the Engineering department?"
prompt = generate_prompt(schema, user_query)
print(prompt)
You are an AI assistant that converts natural language queries into SQL.
        Given the following SQL database schema:

        <schema>
        Table: departments
  - id (INTEGER)
  - name (TEXT)
  - location (TEXT)

Table: employees
  - id (INTEGER)
  - name (TEXT)
  - age (INTEGER)
  - department_id (INTEGER)
  - salary (REAL)
  - hire_date (DATE)
        </schema>

        Convert the following natural language query into SQL:
        <query>
        What are the names of all employees in the Engineering department?
        </query>

        Provide only the SQL query in your response, enclosed within <sql> tags.

Now let's use this prompt with the Claude API to generate SQL:

def generate_sql(prompt):
response = client.messages.create(
model=MODEL_NAME,
max_tokens=1000,
messages=[{"role": "user", "content": prompt}],
)
# Read the text blocks by type; current models may return a leading thinking block
return "".join(block.text for block in response.content if block.type == "text").strip()
# Generate SQL
result = generate_sql(prompt)
sql = result.split("<sql>")[1].split("</sql>")[0].strip()
print("Generated SQL:")
print(sql)
Generated SQL:
SELECT e.name 
FROM employees e
JOIN departments d ON e.department_id = d.id
WHERE d.name = 'Engineering';

Let's test our generated SQL by running it against our database:

def run_sql(sql):
conn = sqlite3.connect(DATABASE_PATH)
result = pd.read_sql_query(sql, conn)
conn.close()
return result
result = run_sql(sql)
print("Query result:")
display(result)
Query result:

                name
0         Nora Lewis
1       Oliver White
2      William Clark
3     Tina Rodriguez
4       Diana Taylor
5        Nora Taylor
6       Steve Taylor
7      Oliver Martin
8     Tina Rodriguez
9   Quentin Anderson
10      Julia Miller
11     Jane Thompson
12       Julia Clark
13       Diana White
14       Xena Garcia
15      Ulysses Hall
16       Diana Brown
17   Charlie Johnson
18     Michael Clark
19    Yannick Harris

Improving the Prompt with Examples

Our basic prompt works, but we can make it more effective by including examples. This technique, called few-shot learning, helps the model understand the task better by providing concrete examples of input-output pairs.

Let's modify our generate_prompt function to include some examples:

def generate_prompt_with_examples(schema, query):
examples = """
Example 1:
<query>List all employees in the HR department.</<query>
<output>SELECT e.name FROM employees e JOIN departments d ON e.department_id = d.id WHERE d.name = 'HR';</output>
Example 2:
User: What is the average salary of employees in the Engineering department?
SQL: SELECT AVG(e.salary) FROM employees e JOIN departments d ON e.department_id = d.id WHERE d.name = 'Engineering';
Example 3:
User: Who is the oldest employee?
SQL: SELECT name, age FROM employees ORDER BY age DESC LIMIT 1;
"""
return f"""
You are an AI assistant that converts natural language queries into SQL.
Given the following SQL database schema:
<schema>
{schema}
</schema>
Here are some examples of natural language queries and their corresponding SQL:
<examples>
{examples}
</examples>
Now, convert the following natural language query into SQL:
<query>
{query}
</query>
Provide only the SQL query in your response, enclosed within <sql> tags.
"""
# Test the new prompt
user_query = "What are the names and salaries of employees in the Marketing department?"
prompt = generate_prompt_with_examples(schema, user_query)
print(prompt)
You are an AI assistant that converts natural language queries into SQL.
        Given the following SQL database schema:

        <schema>
        Table: departments
  - id (INTEGER)
  - name (TEXT)
  - location (TEXT)

Table: employees
  - id (INTEGER)
  - name (TEXT)
  - age (INTEGER)
  - department_id (INTEGER)
  - salary (REAL)
  - hire_date (DATE)
        </schema>

        Here are some examples of natural language queries and their corresponding SQL:

        <examples>
        
        Example 1:
        <query>List all employees in the HR department.</<query>
        <output>SELECT e.name FROM employees e JOIN departments d ON e.department_id = d.id WHERE d.name = 'HR';</output>

        Example 2:
        User: What is the average salary of employees in the Engineering department?
        SQL: SELECT AVG(e.salary) FROM employees e JOIN departments d ON e.department_id = d.id WHERE d.name = 'Engineering';

        Example 3:
        User: Who is the oldest employee?
        SQL: SELECT name, age FROM employees ORDER BY age DESC LIMIT 1;
    
        </examples>

        Now, convert the following natural language query into SQL:
        <query>
        What are the names and salaries of employees in the Marketing department?
        </query>

        Provide only the SQL query in your response, enclosed within <sql> tags.

Now let's use this improved prompt to generate SQL:

# Generate SQL using the improved prompt
result = generate_sql(prompt)
sql = result.split("<sql>")[1].split("</sql>")[0].strip()
print("Generated SQL:")
print(sql)
# Run the generated SQL
result = run_sql(sql)
print("\nQuery result:")
display(result)
Generated SQL:
SELECT e.name, e.salary 
FROM employees e 
JOIN departments d ON e.department_id = d.id 
WHERE d.name = 'Marketing';

Query result:

                name     salary
0          Zoe Jones  123511.58
1         Jane Smith  120291.41
2         John Young  179126.29
3       Charlie King   43323.02
4         Jane White   65134.81
5         Bob Harris   44083.34
6      Tina Robinson  131015.71
7       Steve Thomas  191563.64
8         Laura Hall  118691.73
9        Fiona Young  167114.79
10     Bob Rodriguez   64961.43
11       Diana Young  123255.78
12       John Harris  118778.51
13     Edward Taylor  112959.56
14  Michael Thompson  136840.04
15    William Taylor   49565.18
16        Diana King  154917.02
17        John Davis   46914.45
18      Julia Garcia   46486.44
19       Nora Wilson  153063.56

By including examples in our prompt, we've given the model a better understanding of how to structure its responses. This can lead to more accurate and consistent SQL generation, especially for more complex queries.

Note: Another prompting technique that may be worth exploring is to include a few rows of real data within the prompt itself, in addition to the database's schema. This may give Claude more context about the data structure and content.

In the next section, we'll explore how to handle more complex queries and improve the model's reasoning process using chain-of-thought prompting.

Using Chain-of-Thought Prompting

Chain-of-thought prompting encourages the model to break down complex problems into steps. For Text to SQL tasks, this can help with more complex queries that require multiple operations or careful consideration of the database schema.

Let's modify our prompt to incorporate chain-of-thought reasoning using XML tags:

def generate_prompt_with_cot(schema, query):
examples = """
<example>
<query>List all employees in the HR department.</query>
<thought_process>
1. We need to join the employees and departments tables.
2. We'll match employees.department_id with departments.id.
3. We'll filter for the HR department.
4. We only need to return the employee names.
</thought_process>
<sql>SELECT e.name FROM employees e JOIN departments d ON e.department_id = d.id WHERE d.name = 'HR';</sql>
</example>
<example>
<query>What is the average salary of employees hired in 2022?</query>
<thought_process>
1. We need to work with the employees table.
2. We need to filter for employees hired in 2022.
3. We'll use the YEAR function to extract the year from the hire_date.
4. We'll calculate the average of the salary column for the filtered rows.
</thought_process>
<sql>SELECT AVG(salary) FROM employees WHERE YEAR(hire_date) = 2022;</sql>
</example>
"""
return f"""You are an AI assistant that converts natural language queries into SQL.
Given the following SQL database schema:
<schema>
{schema}
</schema>
Here are some examples of natural language queries, thought processes, and their corresponding SQL:
<examples>
{examples}
</examples>
Now, convert the following natural language query into SQL:
<query>
{query}
</query>
Within <thought_process> tags, explain your thought process for creating the SQL query.
Then, within <sql> tags, provide your output SQL query.
"""
# Test the new prompt
user_query = "What are the names and hire dates of employees in the Engineering department, ordered by their salary?"
prompt = generate_prompt_with_cot(schema, user_query)
print(prompt)
You are an AI assistant that converts natural language queries into SQL.
    Given the following SQL database schema:

    <schema>
    Table: departments
  - id (INTEGER)
  - name (TEXT)
  - location (TEXT)

Table: employees
  - id (INTEGER)
  - name (TEXT)
  - age (INTEGER)
  - department_id (INTEGER)
  - salary (REAL)
  - hire_date (DATE)
    </schema>

    Here are some examples of natural language queries, thought processes, and their corresponding SQL:

    <examples>
    
    <example>
    <query>List all employees in the HR department.</query>
    <thought_process>
    1. We need to join the employees and departments tables.
    2. We'll match employees.department_id with departments.id.
    3. We'll filter for the HR department.
    4. We only need to return the employee names.
    </thought_process>
    <sql>SELECT e.name FROM employees e JOIN departments d ON e.department_id = d.id WHERE d.name = 'HR';</sql>
    </example>

    <example>
    <query>What is the average salary of employees hired in 2022?</query>
    <thought_process>
    1. We need to work with the employees table.
    2. We need to filter for employees hired in 2022.
    3. We'll use the YEAR function to extract the year from the hire_date.
    4. We'll calculate the average of the salary column for the filtered rows.
    </thought_process>
    <sql>SELECT AVG(salary) FROM employees WHERE YEAR(hire_date) = 2022;</sql>
    </example>
    
    </examples>

    Now, convert the following natural language query into SQL:
    <query>
    What are the names and hire dates of employees in the Engineering department, ordered by their salary?
    </query>

    Within <thought_process> tags, explain your thought process for creating the SQL query.
    Then, within <sql> tags, provide your output SQL query.

Now let's use this chain-of-thought prompt with XML tags to generate SQL:

# Generate SQL using the chain-of-thought prompt
result = generate_sql(prompt)
print("Raw response from Claude:")
print(result)
# Extract thought process and SQL query
thought_process = result.split("<thought_process>")[1].split("</thought_process>")[0].strip()
sql = result.split("<sql>")[1].split("</sql>")[0].strip()
print("\nThought Process:")
print(thought_process)
print("\nGenerated SQL:")
print(sql)
# Run the generated SQL
query_result = run_sql(sql)
print("\nQuery result:")
display(query_result)
Raw response from Claude:
<thought_process>
1. We need to get information about employees in the Engineering department, so we'll need to join employees and departments tables
2. We'll match employees.department_id with departments.id
3. We'll filter for the Engineering department using departments.name
4. We need to select:
   - employee names (from employees table)
   - hire dates (from employees table)
5. The results should be ordered by salary
6. We'll use ORDER BY for the salary sorting
</thought_process>

<sql>
SELECT e.name, e.hire_date 
FROM employees e 
JOIN departments d ON e.department_id = d.id 
WHERE d.name = 'Engineering' 
ORDER BY e.salary;
</sql>

Thought Process:
1. We need to get information about employees in the Engineering department, so we'll need to join employees and departments tables
2. We'll match employees.department_id with departments.id
3. We'll filter for the Engineering department using departments.name
4. We need to select:
   - employee names (from employees table)
   - hire dates (from employees table)
5. The results should be ordered by salary
6. We'll use ORDER BY for the salary sorting

Generated SQL:
SELECT e.name, e.hire_date 
FROM employees e 
JOIN departments d ON e.department_id = d.id 
WHERE d.name = 'Engineering' 
ORDER BY e.salary;

Query result:

                name   hire_date
0     Tina Rodriguez  2019-09-16
1     Yannick Harris  2020-12-17
2        Nora Taylor  2016-08-24
3   Quentin Anderson  2024-02-12
4    Charlie Johnson  2019-01-16
5      Oliver Martin  2016-07-14
6        Julia Clark  2015-09-24
7       Diana Taylor  2023-07-16
8        Xena Garcia  2016-08-03
9      Jane Thompson  2016-06-27
10    Tina Rodriguez  2020-05-04
11     William Clark  2016-07-01
12       Diana White  2018-03-24
13      Oliver White  2017-03-27
14        Nora Lewis  2016-03-01
15      Julia Miller  2019-03-09
16       Diana Brown  2022-09-12
17      Ulysses Hall  2015-05-22
18     Michael Clark  2022-05-11
19      Steve Taylor  2020-01-26

Implementing RAG for Complex Database Schemas

As databases grow larger and more complex, providing the entire schema in each prompt becomes impractical. Retrieval Augmented Generation (RAG) can helps manage this complexity by dynamically retrieving the most relevant schema information based on the user's query.

First, lets build a simple VectorDB class that leverages the embedding models created by VoyageAI:

import json
import os
import pickle
import sqlite3
import numpy as np
import voyageai
class VectorDB:
def __init__(self, db_path="./data/vector_db.pkl"):
self.client = voyageai.Client(api_key=os.getenv("VOYAGE_API_KEY"))
self.db_path = db_path
self.load_db()
def load_db(self):
if os.path.exists(self.db_path):
with open(self.db_path, "rb") as file:
data = pickle.load(file)
self.embeddings, self.metadata, self.query_cache = (
data["embeddings"],
data["metadata"],
json.loads(data["query_cache"]),
)
else:
self.embeddings, self.metadata, self.query_cache = [], [], {}
def load_data(self, data):
if not self.embeddings:
texts = [item["text"] for item in data]
self.embeddings = [
emb
for batch in range(0, len(texts), 128)
for emb in self.client.embed(
texts[batch : batch + 128], model="voyage-2"
).embeddings
]
self.metadata = [item["metadata"] for item in data] # Store only the inner metadata
self.save_db()
def search(self, query, k=5, similarity_threshold=0.3):
if query not in self.query_cache:
self.query_cache[query] = self.client.embed([query], model="voyage-2").embeddings[0]
self.save_db()
similarities = np.dot(self.embeddings, self.query_cache[query])
top_indices = np.argsort(similarities)[::-1]
return [
{"metadata": self.metadata[i], "similarity": similarities[i]}
for i in top_indices
if similarities[i] >= similarity_threshold
][:k]
def save_db(self):
with open(self.db_path, "wb") as file:
pickle.dump(
{
"embeddings": self.embeddings,
"metadata": self.metadata,
"query_cache": json.dumps(self.query_cache),
},
file,
)
# Initialize and load schema data
vectordb = VectorDB()
if not vectordb.embeddings:
with sqlite3.connect(DATABASE_PATH) as conn:
cursor = conn.cursor()
cursor.execute("SELECT name FROM sqlite_master WHERE type='table';")
schema_data = [
{
"text": f"Table: {table[0]}, Column: {col[1]}, Type: {col[2]}",
"metadata": {"table": table[0], "column": col[1], "type": col[2]},
}
for table in cursor.fetchall()
for col in cursor.execute(f"PRAGMA table_info({table[0]})").fetchall()
]
vectordb.load_data(schema_data)
# Test the search functionality
test_query = "What is the average salary of employees in each department?"
results = vectordb.search(test_query)
print("Search results:")
for result in results:
print(f"Similarity: {result['similarity']}, Metadata: {result['metadata']}")
Search results:
Similarity: 0.7318002364429477, Metadata: {'table': 'employees', 'column': 'salary', 'type': 'REAL'}
Similarity: 0.7284569547956667, Metadata: {'table': 'employees', 'column': 'department_id', 'type': 'INTEGER'}
Similarity: 0.6810496067975434, Metadata: {'table': 'departments', 'column': 'name', 'type': 'TEXT'}
Similarity: 0.6697669330753087, Metadata: {'table': 'employees', 'column': 'name', 'type': 'TEXT'}
Similarity: 0.6666317064533499, Metadata: {'table': 'departments', 'column': 'location', 'type': 'TEXT'}

Now, let's update our prompt generation function to use RAG:

def generate_prompt_with_rag(query):
relevant_schema = vectordb.search(query, k=10, similarity_threshold=0.3)
schema_info = "\n".join(
[
f"Table: {item['metadata']['table']}, Column: {item['metadata']['column']}, Type: {item['metadata']['type']}"
for item in relevant_schema
]
)
return generate_prompt_with_cot(schema_info, query)
# Test the RAG-based prompt
user_query = "What is the average salary of employees in each department?"
prompt = generate_prompt_with_rag(user_query)
print("Generated prompt:")
print(prompt)
# Generate and execute SQL
result = generate_sql(prompt)
print("\nGenerated result:")
print(result)
# Extract and run the SQL query
sql = result.split("<sql>")[1].split("</sql>")[0].strip()
print("\nExtracted SQL:")
print(sql)
query_result = run_sql(sql)
print("\nQuery result:")
display(query_result)
Generated prompt:
You are an AI assistant that converts natural language queries into SQL.
    Given the following SQL database schema:

    <schema>
    Table: employees, Column: salary, Type: REAL
Table: employees, Column: department_id, Type: INTEGER
Table: departments, Column: name, Type: TEXT
Table: employees, Column: name, Type: TEXT
Table: departments, Column: location, Type: TEXT
Table: employees, Column: id, Type: INTEGER
Table: departments, Column: id, Type: INTEGER
Table: employees, Column: age, Type: INTEGER
Table: employees, Column: hire_date, Type: DATE
    </schema>

    Here are some examples of natural language queries, thought processes, and their corresponding SQL:

    <examples>
    
    <example>
    <query>List all employees in the HR department.</query>
    <thought_process>
    1. We need to join the employees and departments tables.
    2. We'll match employees.department_id with departments.id.
    3. We'll filter for the HR department.
    4. We only need to return the employee names.
    </thought_process>
    <sql>SELECT e.name FROM employees e JOIN departments d ON e.department_id = d.id WHERE d.name = 'HR';</sql>
    </example>

    <example>
    <query>What is the average salary of employees hired in 2022?</query>
    <thought_process>
    1. We need to work with the employees table.
    2. We need to filter for employees hired in 2022.
    3. We'll use the YEAR function to extract the year from the hire_date.
    4. We'll calculate the average of the salary column for the filtered rows.
    </thought_process>
    <sql>SELECT AVG(salary) FROM employees WHERE YEAR(hire_date) = 2022;</sql>
    </example>
    
    </examples>

    Now, convert the following natural language query into SQL:
    <query>
    What is the average salary of employees in each department?
    </query>

    Within <thought_process> tags, explain your thought process for creating the SQL query.
    Then, within <sql> tags, provide your output SQL query.
    

Generated result:
<thought_process>
1. We need to get salary information from the employees table and department names from the departments table
2. We'll need to JOIN these tables using department_id and id
3. We want to group the results by department since we need averages per department
4. We need to show both the department name and the average salary
5. We'll use AVG() function to calculate the average salary
6. GROUP BY will be used on the department name to get per-department averages
</thought_process>

<sql>
SELECT d.name, AVG(e.salary) as average_salary
FROM employees e
JOIN departments d ON e.department_id = d.id
GROUP BY d.name;
</sql>

Extracted SQL:
SELECT d.name, AVG(e.salary) as average_salary
FROM employees e
JOIN departments d ON e.department_id = d.id
GROUP BY d.name;

Query result:

               name  average_salary
0  Customer Support   140937.064615
1       Engineering   131710.790500
2           Finance   134658.368800
3                HR   106710.123750
4             Legal   127712.166667
5         Marketing   109579.914500
6        Operations   141913.497619
7           Product    99374.619167
8          Research   115082.171667
9             Sales   136531.167826

Implementing Query Self-Improvement

Here, we'll build a self-improvement loop with Claude. This lets Claude execute the SQL it generates, analyze the results or errors, and improve the query if necessary.

This technique helps with:

  1. Error Handling: It can catch and respond to SQL syntax errors or other execution issues.
  2. Iterative Refinement: The model can learn from its mistakes and thought processes, and improve its output.
  3. Performance: It increases the likelihood of generating a valid and executable SQL query.

In practice, you might want to adjust the max_attempts value based on your specific use case and performance requirements.

Let's start by creating a function that tries to execute the SQL and provides feedback:

def execute_sql_with_feedback(sql):
try:
result = run_sql(sql)
return True, result, "Query executed successfully."
except Exception as e:
return False, None, str(e)
def generate_prompt_with_self_improvement(query, max_attempts=3):
feedback = None
sql = None
for attempt in range(max_attempts):
if attempt == 0:
prompt = generate_prompt_with_rag(query)
else:
prompt = f"""
The previous SQL query resulted in this error: {feedback}
Analyze the error and provide an improved SQL query.
Original query: {sql}
Explain your changes in <thought_process> tags and provide the corrected SQL in <sql> tags.
"""
response = generate_sql(prompt)
sql = response.split("<sql>")[1].split("</sql>")[0].strip()
print(f"\nAttempt {attempt + 1}:")
success, result, feedback = execute_sql_with_feedback(sql)
if success:
print("SQL executed successfully!")
return sql, result
else:
print("SQL failed to execute")
print("Maximum attempts reached. Could not generate a valid SQL query.")
return None, None
# Test the self-improving SQL generation
user_query = "For each department, show the ratio of the highest paid employee's salary to the lowest paid employee's salary, but only for departments where this ratio is greater than 3"
final_sql, result = generate_prompt_with_self_improvement(user_query)
if final_sql:
print("\nFinal SQL query:")
print(final_sql)
print("\nQuery result:")
display(result)
else:
print("Failed to generate a valid SQL query.")
Attempt 1:
SQL executed successfully!

Final SQL query:
SELECT 
    d.name,
    MAX(e.salary) / MIN(e.salary) as salary_ratio
FROM 
    departments d
    JOIN employees e ON d.id = e.department_id
GROUP BY 
    d.id, d.name
HAVING 
    MAX(e.salary) / MIN(e.salary) > 3;

Query result:

               name  salary_ratio
0                HR      4.542060
1       Engineering      3.106824
2         Marketing      4.421752
3             Sales      4.750024
4           Finance      4.474439
5  Customer Support      4.520068
6          Research      3.420039
7             Legal      4.888909
8           Product      3.687899
9        Operations      4.357528

This self-improvement loop makes our Text to SQL system far more reliable for real-world applications.

Evaluations

Evaluating Text to SQL systems isn't always straightforward. A SQL query might be written correctly but not give the right answer, or it might work but not be the best way to get the result. Some queries are simple and easy to generate, while others are very complex.

Here, we'll explore building an evaluation framework using Promptfoo, an open source LLM evaluation toolkit. To get started,check out ./evaluation/README.md.

The tests in our framework vary in difficulty and evaluate the system across several dimensions:

  1. Model Type: We evaluate both a Haiku model and a Sonnet model (see evaluation/promptfooconfig.yaml).
  2. Syntax: We check if the generated SQL is syntactically valid and can be executed without errors. This is a basic requirement for any Text-to-SQL system.
  3. Query Semantics: We verify if the generated SQL correctly captures the intent of the natural language query -- for example, correct table selections, proper joins, and appropriate use of aggregations and groupings.
  4. Result Correctness: We execute the generated SQL against a test database and compare the results with expected outcomes. This ensures that the query not only looks correct but also produces the right data.
  5. Handling Complex Queries: We test the system's ability to handle increasingly complex queries, including multi-table joins, subqueries, window functions, and complex aggregations.

Results

We'll use the code below to visualize the results of a recorded run that compared Claude 3 Haiku ("3H") with Claude 3.5 Sonnet ("3.5S"). The pass rates, latencies, token counts, and costs are hardcoded from that run, so re-run the promptfoo eval to get numbers for current models. In that run, Claude 3.5 Sonnet more consistently passed our assertions using the techniques we covered, but incurred higher latency, cost, and token usage than Claude 3 Haiku.

You can create and use evaluations like this one to make the appropriate tradeoffs based on your use case.

import matplotlib.pyplot as plt
import numpy as np
# Data from the recorded promptfoo run (Claude 3 Haiku = "3H", Claude 3.5 Sonnet = "3.5S").
# Replace with your own numbers after re-running the eval on current models.
models = [
"3H Basic",
"3H Few-Shot",
"3H CoT+Few-Shot",
"3H RAG+Few-Shot+CoT",
"3.5S Basic",
"3.5S Few-Shot",
"3.5S CoT+Few-Shot",
"3.5S RAG+Few-Shot+CoT",
]
pass_rates = [83.3, 77.8, 88.9, 88.9, 88.9, 94.4, 100, 100]
avg_latencies = [1561, 1758, 2187, 2564, 1887, 2297, 3900, 4614]
avg_tokens = [383, 572, 765, 1001, 309, 496, 765, 984]
costs = [0.0023, 0.0027, 0.0034, 0.0044, 0.020, 0.024, 0.041, 0.050]
# Normalize the data
max_latency = max(avg_latencies)
max_tokens = max(avg_tokens)
max_cost = max(costs)
norm_latencies = [latency / max_latency * 100 for latency in avg_latencies]
norm_tokens = [t / max_tokens * 100 for t in avg_tokens]
norm_costs = [c / max_cost * 100 for c in costs]
# Set up the plot
x = np.arange(len(models))
width = 0.2
fig, ax = plt.subplots(figsize=(15, 8))
# Create the bars
ax.bar(x - 1.5 * width, pass_rates, width, label="Pass Rate (%)", color="green")
ax.bar(x - 0.5 * width, norm_latencies, width, label="Avg. Latency (normalized)", color="blue")
ax.bar(x + 0.5 * width, norm_tokens, width, label="Avg. Tokens (normalized)", color="orange")
ax.bar(x + 1.5 * width, norm_costs, width, label="Cost (normalized)", color="red")
# Customize the plot
ax.set_ylabel("Percentage / Normalized Value")
ax.set_title("Comparison of Model Performance")
ax.set_xticks(x)
ax.set_xticklabels(models, rotation=45, ha="right")
ax.legend()
# Add value labels on the bars
def add_labels(rects):
for rect in rects:
height = rect.get_height()
ax.annotate(
f"{height:.1f}",
xy=(rect.get_x() + rect.get_width() / 2, height),
xytext=(0, 3), # 3 points vertical offset
textcoords="offset points",
ha="center",
va="bottom",
rotation=90,
)
add_labels(ax.containers[0]) # Only add labels for pass rates
plt.tight_layout()
plt.show()

Output image

Running Promptfoo

You can run an evaluation with the command promptfoo eval. You can render the eval results via the command promptfoo view. Here's a preview of what the results look like:

image-2.png image-5.png image.png

Further Exploration & Next Steps

This guide covers the basics of building a Text-to-SQL system with Claude. Here are some directions to explore that can help improve your solution:

Refining Retrieval Performance

As databases grow, it's important to make sure your RAG system finds the most relevant and current information:

  1. Recent usage filter: Focus on actively-maintained and fresh data by only including tables in the RAG lookup that have been queried a certain number of times in a set timeframe.

  2. Query frequency ranking: Prioritize more commonly-used data by ranking RAG results based on how often tables are queried in production.

  3. Regular updates: Set up a system to update your vector database when schemas change, keeping it current with your database.

  4. Context-aware embeddings: Try embedding table relationships and usage patterns, along with their names, to improve search relevance.

Adding More Context to Prompts

Giving Claude more information about your data structure and content in prompts, in addition to database schemas, can help it generate better queries:

  1. Data samples: Include a few rows of actual data for each relevant table in your prompts. For example:
<data_sample>
Sample data for employees table:
id | name | age | department_id | salary | hire_date
1 | John Doe | 35 | 2 | 75000.0 | 2020-01-15
2 | Jane Smith | 28 | 3 | 65000.0 | 2021-03-01
</data_sample>
  1. Column statistics: Add useful facts about each column, such as:

    • Percentage of empty values
    • Lowest and highest values for number columns
    • Most common values for category columns
  2. Data quality notes: Mention any known issues or special cases with specific columns or tables.

  3. Data catalog information: If you use tools like dbt to manage your data, include relevant details from your data catalog:

    • Table overviews from dbt .yml files
    • Column explanations, including calculations or business rules
    • Table relationships and data lineage
    • Data quality checks and expectations
    • Update frequency for time-sensitive queries
  4. Business context: Add information about how the data is used in your organization, common types of analyses performed, or important business metrics derived from the data.

Was this page helpful?