Claude Cookbook

The one-liner research agent

Build a research agent using Claude Code SDK with WebSearch for autonomous research.

Rodrigo Olivares
Rodrigo Olivares
@rodrigo-olivares
Jiri De Jonghe
Jiri De Jonghe
@JiriDeJonghe
Published on September 12, 2025
Was this page helpful?

Building a One-Liner Research Agent

Research tasks consume hours of expert time: market analysts manually gathering competitive intelligence, legal teams tracking regulatory changes, engineers investigating bug reports across documentation. The core challenge isn't finding information but knowing what to search for next based on what you just discovered.

The Claude Agent SDK makes it possible to build agents that autonomously explore external systems without a predefined workflow. Unlike traditional workflow automations that follow fixed steps, research agents adapt their strategy based on what they find--following promising leads, synthesizing conflicting sources, and knowing when they have enough information to answer the question.

By the end of this cookbook, you'll be able to:

  • Build a research agent that autonomously searches and synthesizes information with a few lines of code

This foundation applies to any task where the information needed isn't available upfront: competitive analysis, technical troubleshooting, investment research, or literature reviews.

Why Research Agents?

Research is an ideal agentic use case for two reasons:

  1. Information isn't self-contained. The input question alone doesn't contain the answer. The agent must interact with external systems (search engines, databases, APIs) to gather what it needs.
  2. The path emerges during exploration. You can't predetermine the workflow. Whether an agent should search for company financials or regulatory filings depends on what it discovers about the business model. The optimal strategy reveals itself through investigation.

In its simplest form, a research agent searches the web and synthesizes findings. Below, we'll build exactly that with the Claude Agent SDK's built-in web search tool in just a few lines of code.

Note: You can also view the full list of Claude Code's built-in tools

Prerequisites

Before following this guide, ensure you have:

Required Knowledge

  • Python fundamentals - comfortable with async/await, functions, and basic data structures
  • Basic understanding of agentic patterns - we recommend reading Building effective agents first if you're new to agents

Required Tools

Recommended:

  • Familiarity with the Claude Agent SDK concepts
  • Understanding of tool use patterns in LLMs

Setup

First, install the required dependencies:

%%capture
%pip install -U claude-agent-sdk python-dotenv

Note: Ensure your .env file contains:

ANTHROPIC_API_KEY=your_key_here

Load your environment variables and configure the client:

from dotenv import load_dotenv
load_dotenv()
MODEL = "claude-opus-5-5"

Building Your First Research Agent

Let's start with the simplest possible implementation: a research agent that can search the web and synthesize findings. With the Claude Agent SDK, this takes just a few lines of code.

The key is the query() function, which creates a stateless agent interaction. We'll provide Claude with a single tool, WebSearch, and let it autonomously decide when and how to use it based on our research question.

from utils.agent_visualizer import (
display_agent_response,
print_activity,
)
from claude_agent_sdk import ClaudeAgentOptions, query
messages = []
async for msg in query(
prompt="Research the latest trends in AI agents and give me a brief summary and relevant citiations links.",
options=ClaudeAgentOptions(model=MODEL, allowed_tools=["WebSearch"], setting_sources=[]),
):
print_activity(msg)
messages.append(msg)
🤖 Using: WebSearch()
🤖 Using: WebSearch()
🤖 Using: WebSearch()
✓ Tool completed
✓ Tool completed
✓ Tool completed
🤖 Thinking...
display_agent_response(messages)
<IPython.core.display.HTML object>

What's happening here:

  • query() creates a single-turn agent interaction (no conversation memory)
  • allowed_tools=["WebSearch"] gives Claude permission to search the web without asking for approval
  • setting_sources=[] keeps the run self-contained: since claude-agent-sdk 0.2 the SDK otherwise loads your user and project Claude Code settings (CLAUDE.md, MCP servers, hooks), just like the interactive CLI
  • The agent autonomously decides when to search, what queries to run, and how to synthesize results

Visualization utilities from utils.agent_visualizer:

  • print_activity() - Shows the agent's actions in real-time (tool calls, thinking)
  • display_agent_response() - Renders the final response as a styled HTML card
  • visualize_conversation() - Creates a timeline view of the full conversation

That's it! A functional research agent in just a few lines of code. The agent will search for relevant information, follow up on promising leads, and provide a synthesized summary with citations.

The query() function creates a stateless agent interaction. Each call is independent—no conversation memory, no context from previous queries. This makes it perfect for one-off research tasks where you need a quick answer without maintaining state.

How tool permissions work:

The allowed_tools=["WebSearch"] parameter gives Claude permission to search without asking for approval. This is critical for autonomous operation:

  • Allowed tools - Claude can use these freely (in this case, WebSearch)
  • Other tools - Available but require approval before use
  • Read-only tools - Tools like Read are always allowed by default
  • Disallowed tools - Add tools to disallowed_tools to remove them entirely from Claude's context

When to use stateless queries:

  • One-off research questions where context doesn't matter
  • Parallel processing of independent research tasks
  • Scenarios where you want fresh context for each query

When not to use stateless queries:

  • Multi-turn investigations that build on previous findings
  • Iterative refinement of research based on initial results
  • Complex analysis requiring sustained context

Let's inspect what the agent actually did using the visualize_conversation helper:

from utils.agent_visualizer import visualize_conversation
visualize_conversation(messages)
<IPython.core.display.HTML object>

From Prototype to Production: Three Key Improvements

Our one-line research agent works, but it's limited. Single queries without memory can't handle iterative research ("find X, then analyze Y based on what you found"). Let's explore three ways we can further improve our implementation.

1. Conversation Memory with ClaudeSDKClient: Stateless queries can't build on previous findings. If you ask "What are the top AI startups?" then "How are they funded?", the second query has no context about which startups you mean. We can use ClaudeSDKClient to maintain conversation history across multiple queries.

2. System Prompts for Specialized Behavior: Research domains often have specific requirements. Financial analysis needs different rigor than tech news summaries. Use the system prompt to encode your research standards, preferred sources, citation format, or output structure. See our agent prompting guide for research-specific examples.

3. Multimodal Research with the Read Tool: Real research isn't just text. Market reports have charts, technical docs have diagrams, competitive analysis requires screenshot comparison. Enable the Read tool so Claude can analyze images, PDFs, and other visual content.

Let's implement these three changes for our research agent.

from claude_agent_sdk import ClaudeSDKClient
# System prompt with citation requirements for research quality
RESEARCH_SYSTEM_PROMPT = """You are a research agent specialized in AI.
When providing research findings:
- Always include source URLs as citations
- Format citations as markdown links: [Source Title](URL)
- Group sources in a "Sources:" section at the end of your response"""
messages = []
async with ClaudeSDKClient(
options=ClaudeAgentOptions(
model=MODEL,
cwd="research_agent",
system_prompt=RESEARCH_SYSTEM_PROMPT,
allowed_tools=["WebSearch", "Read"],
max_buffer_size=10 * 1024 * 1024, # Increase to 10MB for image handling
setting_sources=[],
)
) as research_agent:
# First query: Analyze the chart image
await research_agent.query("Analyze the chart in research_agent/projects_claude.png")
async for msg in research_agent.receive_response():
print_activity(msg)
messages.append(msg)
# Second query: Use web search to validate/contextualize the chart findings
await research_agent.query(
"Based on the chart analysis, search for recent news or data that validates or provides context for these findings. Include source URLs."
)
async for msg in research_agent.receive_response():
print_activity(msg)
messages.append(msg)
🤖 Using: Read()
✓ Tool completed
🤖 Thinking...
🤖 Using: Glob()
✓ Tool completed
🤖 Thinking...
🤖 Using: Read()
✓ Tool completed
🤖 Thinking...
🤖 Using: WebSearch()
🤖 Using: WebSearch()
🤖 Using: WebSearch()
🤖 Using: WebSearch()
✓ Tool completed
✓ Tool completed
✓ Tool completed
✓ Tool completed
🤖 Thinking...

🔧 Handling Large Responses and Buffer Limits

When working with images or large data, you may encounter buffer overflow errors:

Fatal error in message reader: Failed to decode JSON: JSON message exceeded maximum buffer size of 1048576 bytes

Why this happens:

  • The default max_buffer_size is 1MB (1,048,576 bytes)
  • Images are base64-encoded in messages, significantly increasing size
  • The chart image (~200KB on disk) becomes ~270KB+ when base64-encoded, plus message overhead

Solution: Set max_buffer_size in ClaudeAgentOptions to a higher value (e.g., 10MB) when working with images or large tool outputs.

Best practices:

  • Set buffer size based on your use case: 10MB for typical multimodal work, higher for large document processing
  • Consider if you really need to pass full images - sometimes descriptions or smaller thumbnails suffice
  • Monitor for buffer errors and adjust accordingly
  • Include citation requirements in your system prompt to ensure verifiable research outputs

What's happening here:

This example combines all three improvements: conversation memory, citation-aware system prompt, and multimodal analysis.

Key components:

ComponentPurpose
ClaudeSDKClientMaintains conversation state across multiple queries
RESEARCH_SYSTEM_PROMPTEnforces citation formatting and source URLs
allowed_tools=["WebSearch", "Read"]Enables web search and image/document analysis
max_buffer_size=10MBHandles base64-encoded images without overflow

Execution flow:

  1. First query - Analyzes the chart image using the Read tool
  2. First response loop - Collects all messages until the agent completes
  3. Second query - Searches the web to validate/contextualize the chart findings
  4. Context inheritance - The second query remembers the chart analysis from the first

Why ClaudeSDKClient vs query():

The async with ClaudeSDKClient() context manager maintains conversation state. Each receive_response() call builds on previous context. This differs from query() which creates independent, stateless sessions.

visualize_conversation(messages)
<IPython.core.display.HTML object>

Building for Production

Jupyter notebooks are great for learning, but production systems need reusable modules. We've packaged the research agent into research_agent/agent.py with a clean interface:

Core functions:

  • print_activity() - Shows what the agent is doing in real-time (imported from shared utilities)
  • get_activity_text() - Extract activity text for custom handlers, such as logging or monitoring
  • send_query() - Main entry point for research queries with built-in activity display

Built-in best practices:

The module includes the RESEARCH_SYSTEM_PROMPT which ensures:

  • Source URLs are always included as citations
  • Citations are formatted as markdown links for clean rendering
  • A "Sources:" section groups all references

Display control:

The send_query() function has a display_result parameter (default: True):

  • display_result=True - Renders a styled HTML card in Jupyter notebooks
  • display_result=False - Returns only the text result for programmatic use

This agent can now be used in any Python script!

For independent questions where conversation context doesn't matter.

The module automatically handles:

  • Activity display during execution
  • Context reset for new conversations
  • Styled HTML rendering of the final response
from research_agent.agent import send_query
# The module handles activity display, context reset, and result visualization internally
result = await send_query("What is the Claude Code SDK? Only do one websearch and be concise")
🤖 Using: WebSearch()
✓ Tool completed
🤖 Thinking...

<IPython.core.display.HTML object>

Now we test out a multi-turn conversation that reuses the same conversation.

Multi-turn conversations work seamlessly—just pass continue_conversation=True:

result1 = await send_query("What is Anthropic? Only do one websearch and be concise")
🤖 Using: WebSearch()
✓ Tool completed
🤖 Thinking...

<IPython.core.display.HTML object>
# Continue the conversation to dig deeper by setting continue_conversation=True
result2 = await send_query(
"What are some of their products?",
continue_conversation=True,
)
🤖 Thinking...

<IPython.core.display.HTML object>

Conclusion

What You Built

In this cookbook, you built three progressively sophisticated research agents:

  • Stateless research agent - One-line queries for independent research tasks
  • Stateful agent with memory - Multi-turn investigations that build on previous findings
  • Production module - Reusable research functions for integration into applications

Key Takeaways

When to use stateless queries (query()):

  • Independent research questions
  • Parallel processing of unrelated tasks
  • Scenarios requiring fresh context each time

When to use stateful agents (ClaudeSDKClient):

  • Multi-turn investigations building on previous findings
  • Iterative refinement of research
  • Complex analysis requiring sustained context

Research agents excel when information isn't self-contained and the optimal workflow emerges during exploration—competitive analysis, technical troubleshooting, literature reviews, and investigative journalism all fit this pattern.

Next Steps

This foundation in autonomous research prepares you for enterprise-grade multi-agent systems. In the next notebook, you'll learn to:

Orchestrate specialized subagents under a coordinating agent Implement governance through hooks and custom commands Adapt output styles for different stakeholders (executives vs. technical teams)

Next: 01_The_chief_of_staff_agent.ipynb - From single agents to multi-agent orchestration.

Was this page helpful?