Claude Cookbook

The chief of staff agent

Build multi-agent systems with subagents, hooks, output styles, and plan mode features.

Rodrigo Olivares
Rodrigo Olivares
@rodrigo-olivares
Jiri De Jonghe
Jiri De Jonghe
@JiriDeJonghe
Published on September 12, 2025
Was this page helpful?
from dotenv import load_dotenv
from utils.agent_visualizer import (
display_agent_response,
print_activity,
reset_activity_context,
visualize_conversation,
)
from claude_agent_sdk import ClaudeAgentOptions, ClaudeSDKClient
load_dotenv()
# Define the model to use throughout this notebook
# Using Opus 5.5 for its superior planning and reasoning capabilities
MODEL = "claude-opus-5-5"
print(f"πŸ“‹ Notebook configured to use: {MODEL}")
πŸ“‹ Notebook configured to use: claude-opus-5-5

01 - The Chief of Staff Agent

Introduction

In notebook 00, we built a simple research agent. In this notebook, we'll incrementally introduce key Claude Code SDK features for building comprehensive agents. For each introduced feature, we'll explain:

  • What: what the feature is
  • Why: what the feature can do and why you would want to use it
  • How: a minimal implementation showing how to use it

If you are familiar with Claude Code, you'll notice how the SDK brings feature parity and enables you to leverage all of Claude Code's capabilities in a programmatic headless manner.

Scenario

Throughout this notebook, we'll build an AI Chief of Staff for a 50-person startup that just raised $10M Series A. The CEO needs data-driven insights to balance aggressive growth with financial sustainability.

Our final Chief of Staff agent will:

  • Coordinate specialized subagents for different domains
  • Aggregate insights from multiple sources
  • Provide executive summaries with actionable recommendations

Basic Features

Feature 0: Memory with CLAUDE.md

What: CLAUDE.md files serve as persistent memory and instructions for your agent. When present in the project directory, Claude Code automatically reads and incorporates this context when you initialize your agent.

Why: Instead of repeatedly providing project context, team preferences, or standards in each interaction, you can define them once in CLAUDE.md. This ensures consistent behavior and reduces token usage by avoiding redundant explanations.

How:

  • Have a CLAUDE.md file in the working directory - in our example: chief_of_staff_agent/CLAUDE.md
  • Set the cwd argument of your ClaudeSDKClient to point to directory of your CLAUDE.md file
  • Use explicit prompts to guide the agent when you want it to prefer high-level context over detailed data files

Important Behavior Note: When both CLAUDE.md and detailed data files (like CSVs) are available, the agent may prefer to read the more granular data sources to provide precise answers. This is expected behavior - agents naturally seek authoritative data. To ensure the agent uses high-level CLAUDE.md context, use explicit prompt instructions (see example below). This teaches an important lesson: CLAUDE.md provides context and guidance, not hard constraints on data sources.

messages = []
async with ClaudeSDKClient(
options=ClaudeAgentOptions(
model=MODEL,
cwd="chief_of_staff_agent", # Points to subdirectory with our CLAUDE.md
setting_sources=["project"],
)
) as agent:
await agent.query("What's our current runway?")
async for msg in agent.receive_response():
print_activity(msg)
messages.append(msg)
# Display the response with HTML rendering
display_agent_response(messages)
# With this prompt, the agent should use CLAUDE.md values: ~$500K burn, 20 months runway
πŸ€– Thinking...

<IPython.core.display.HTML object>

Understanding Agent Data Source Preferences

What Just Happened: By adding to our prompt, we guided the agent to rely on the CLAUDE.md context rather than seeking more granular data from CSV files.

Key Insights:

  1. CLAUDE.md as Context, Not Constraint: When you set cwd, the CLAUDE.md file is loaded as background context. However, agents will naturally seek the most authoritative data sources available. If detailed CSV files exist, the agent may prefer them for precision.

  2. Prompt Engineering Matters: The phrasing "high-level financial numbers from context" signals to the agent that you want the simplified executive summary from CLAUDE.md (500Kburn,20monthsrunway)ratherthantheprecisemonthβˆ’byβˆ’monthdatafromfinancialdata/burnrate.csv(500K burn, 20 months runway) rather than the precise month-by-month data from financial_data/burn_rate.csv (525K gross, $235K net burn).

  3. Architectural Design Choice: This behavior is actually desirable in production systems - you want agents to find the best data source. CLAUDE.md should contain:

    • High-level context and strategy
    • Company information and standards
    • Pointers to where detailed data lives
    • Guidelines on when to use high-level vs. detailed numbers
  4. Real-World Pattern: Think of CLAUDE.md as an "onboarding document" that orients the agent, while detailed files are "source systems" the agent can query when precision matters.

Feature 1: The Bash tool for Python Script Execution

What: The Bash tool allows your agent to (among other things) run Python scripts directly, enabling access to procedural knowledge, complex computations, data analysis and other integrations that go beyond the agent's native capabilities.

Why: Our Chief of Staff might need to process data files, run financial models or generate visualizations based on this data. These are all good scenarios for using the Bash tool.

How: Have your Python scripts set-up in a place where your agent can reach them and add some context on what they are and how they can be called. If the scripts are meant for your chief of staff agent, add this context to its CLAUDE.md file and if they are meant for one your subagents, add said context to their MD files (more details on this later). For this tutorial, we added five toy examples to chief_of_staff_agent/scripts:

  1. hiring_impact.py: Calculates how new engineering hires affect burn rate, runway, and cash position. Essential for the financial-analyst subagent to model hiring scenarios against the $500K monthly burn and 20-month runway.
  2. talent_scorer.py: Scores candidates on technical skills, experience, culture fit, and salary expectations using weighted criteria. Core tool for the recruiter subagent to rank engineering candidates against TechStart's $180-220K senior engineer benchmarks.
  3. simple_calculation.py: Performs quick financial calculations for runway, burn rate, and quarterly metrics. Utility script for chief of staff to get instant metrics without complex modeling.
  4. financial_forecast.py: Models ARR growth scenarios (base/optimistic/pessimistic) given the current 2.4MARRgrowingat152.4M ARR growing at 15% MoM.Critical for `financial-analyst` to project Series B readiness and validate the 30M fundraising target.
  5. decision_matrix.py: Creates weighted decision matrices for strategic choices like the SmartDev acquisition or office expansion. Helps chief of staff systematically evaluate complex decisions with multiple stakeholders and criteria.
messages = []
async with ClaudeSDKClient(
options=ClaudeAgentOptions(
model=MODEL,
allowed_tools=["Bash", "Read"],
cwd="chief_of_staff_agent", # Points to subdirectory where our agent is defined
setting_sources=["project"],
)
) as agent:
await agent.query(
"Use your simple calculation script with a total runway of 2904829 and a monthly burn of 121938."
)
async for msg in agent.receive_response():
print_activity(msg)
messages.append(msg)
# Display the response with HTML rendering
display_agent_response(messages)
πŸ€– Using: Glob()
πŸ€– Using: Glob()
πŸ€– Using: Glob()
βœ“ Tool completed
βœ“ Tool completed
βœ“ Tool completed
πŸ€– Thinking...
πŸ€– Using: Read()
βœ“ Tool completed
πŸ€– Thinking...
πŸ€– Using: Bash()
βœ“ Tool completed
πŸ€– Thinking...

<IPython.core.display.HTML object>

Feature 2: Output Styles

What: Output styles allow you to use different output styles for different audiences. Each style is defined in a markdown file.

Why: Your agent might be used by people of different levels of expertise or they might have different priorities. Your output style can help differentiate between these segments without having to create a separate agent.

How:

  • Configure a markdown file per style in chief_of_staff_agent/.claude/output-styles/. For example, check out the Executive Ouput style in .claude/output-styles/executive.md. Output styles are defined with a simple frontmatter including two fields: name and description. Note: Make sure the name in the frontmatter matches exactly the file's name (case sensitive)

IMPORTANT: Output styles modify the system prompt that Claude Code has underneath, leaving out the parts focused on software engineering and giving you more control for your specific use case beyond software engineering work.

SDK CONFIGURATION NOTE: Similar to slash commands (covered in Feature 4), output styles are stored on the filesystem in .claude/output-styles/. For the SDK to load these files, you must include setting_sources=["project"] in your ClaudeAgentOptions. The settings parameter tells the SDK which style to use, but setting_sources is required to actually load the style definitions. This requirement was identified while debugging later sections and applies to all filesystem-based settings.

messages_executive = []
async with ClaudeSDKClient(
options=ClaudeAgentOptions(
model=MODEL,
cwd="chief_of_staff_agent",
settings='{"outputStyle": "executive"}',
# IMPORTANT: setting_sources must include "project" to load output styles from .claude/output-styles/
# Without this, the SDK does NOT load filesystem settings (output styles, slash commands, etc.)
setting_sources=["project"],
)
) as agent:
await agent.query("Tell me in two sentences about your writing output style.")
async for msg in agent.receive_response():
print_activity(msg)
messages_executive.append(msg)
messages_technical = []
async with ClaudeSDKClient(
options=ClaudeAgentOptions(
model=MODEL,
cwd="chief_of_staff_agent",
settings='{"outputStyle": "technical"}',
setting_sources=["project"],
)
) as agent:
await agent.query("Tell me in two sentences about your writing output style.")
async for msg in agent.receive_response():
print_activity(msg)
messages_technical.append(msg)
πŸ€– Thinking...
πŸ€– Thinking...
# Display executive style response
display_agent_response(messages_executive)
<IPython.core.display.HTML object>
# Technical output style - detailed, implementation-focused
display_agent_response(messages_technical, title="Technical Style")
<IPython.core.display.HTML object>

Feature 3: Plan Mode - Strategic Planning Without Execution

What: Plan mode instructs the agent to create a detailed execution plan without performing any actions. The agent analyzes requirements, proposes solutions, and outlines steps, but doesn't modify files, execute commands, or make changes.

Why: Complex tasks benefit from upfront planning to reduce errors, enable review and improve coordination. After the planning phase, the agent will have a red thread to follow throughout its execution.

How: Just set permission_mode="plan"

Plan Persistence: Since plans are valuable artifacts for review and decision-making, we'll demonstrate how to capture and save them to persistent markdown files. This enables stakeholders to review plans before approving execution.

Note: this feature shines in Claude Code but still needs to be fully adapted for headless applications with the SDK. Namely, the agent will try calling its ExitPlanMode() tool, which is only relevant in the interactive mode. In this case, you can send up a follow-up query with continue_conversation=True for the agent to execute its plan in context.

# =============================================================================
# Plan Mode Helper Functions
# =============================================================================
# These utilities handle the various ways an agent might output its plan.
# Since agents can output plans via direct text, Write tool, or Claude's
# internal plan directory, we need robust extraction from multiple sources.
import glob as glob_module
import os
import re
from datetime import datetime
from pathlib import Path
from typing import Any
def extract_plan_from_xml(text: str | None, min_length: int = 200) -> str | None:
"""
Extract content between <plan> tags from text.
Args:
text: The text to search for plan content
min_length: Minimum character count for valid plan (prevents empty matches)
Returns:
Extracted plan content, or None if not found/too short
"""
if not text:
return None
match = re.search(r"<plan>(.*?)</plan>", text, re.DOTALL)
if match:
extracted = match.group(1).strip()
if len(extracted) > min_length:
return extracted
return None
def extract_plan_from_messages(
plan_content: list[str], min_fallback_length: int = 500
) -> tuple[str | None, str | None]:
"""
Try to extract plan from captured message stream content.
Args:
plan_content: List of text blocks captured during streaming
min_fallback_length: Minimum length for fallback (no XML tags)
Returns:
Tuple of (plan_text, source_description)
"""
combined_text = "\n\n".join(plan_content)
# First try: XML tags
plan = extract_plan_from_xml(combined_text)
if plan:
return plan, "message stream"
# Fallback: Use raw content if substantial
if len(combined_text.strip()) > min_fallback_length:
return combined_text.strip(), "full message content (fallback)"
return None, None
def extract_plan_from_write_tool(
write_contents: list[str], min_fallback_length: int = 500
) -> tuple[str | None, str | None]:
"""
Try to extract plan from captured Write tool calls.
Args:
write_contents: List of content strings from Write tool calls
min_fallback_length: Minimum length for fallback (no XML tags)
Returns:
Tuple of (plan_text, source_description)
"""
for content in write_contents:
# Try XML extraction first
plan = extract_plan_from_xml(content)
if plan:
return plan, "Write tool capture"
# Fallback: substantial content without tags
if content and len(content.strip()) > min_fallback_length:
return content.strip(), "Write tool capture (no XML tags)"
return None, None
def extract_plan_from_claude_dir(
max_age_seconds: int = 300, min_fallback_length: int = 500
) -> tuple[str | None, str | None]:
"""
Check Claude's internal plan directory for recently created plans.
Args:
max_age_seconds: Maximum age of plan file to consider (default: 5 minutes)
min_fallback_length: Minimum length for fallback (no XML tags)
Returns:
Tuple of (plan_text, source_description)
"""
claude_plans_dir = os.path.expanduser("~/.claude/plans")
if not os.path.exists(claude_plans_dir):
return None, None
# Find most recent plan file
plan_files = sorted(
glob_module.glob(os.path.join(claude_plans_dir, "*.md")),
key=os.path.getmtime,
reverse=True,
)
if not plan_files:
return None, None
most_recent = plan_files[0]
file_age = datetime.now().timestamp() - os.path.getmtime(most_recent)
if file_age > max_age_seconds:
return None, None
with open(most_recent) as f:
content = f.read()
filename = os.path.basename(most_recent)
# Try XML extraction first
plan = extract_plan_from_xml(content)
if plan:
return plan, f"Claude plan file ({filename})"
# Fallback: substantial content without tags
if len(content.strip()) > min_fallback_length:
return content.strip(), f"Claude plan file ({filename}, no XML tags)"
return None, None
def save_plan_to_file(
plan_content: str,
plan_source: str,
model_name: str,
prompt_summary: str,
output_dir: str = "chief_of_staff_agent/plans",
title: str = "Agent Plan: Engineering Restructure for AI Focus",
) -> Path:
"""
Save extracted plan to a timestamped markdown file.
Args:
plan_content: The plan text to save
plan_source: Description of where plan was extracted from
model_name: The model used to generate the plan
prompt_summary: Brief description of the original prompt
output_dir: Directory to save plan files
title: Title for the plan document
Returns:
Path to the saved plan file
"""
plans_dir = Path(output_dir)
plans_dir.mkdir(exist_ok=True)
timestamp = datetime.now().strftime("%Y%m%d_%H%M%S")
plan_file = plans_dir / f"plan_{timestamp}.md"
with open(plan_file, "w") as f:
f.write(f"# {title}\n\n")
f.write(f"**Created:** {datetime.now().strftime('%Y-%m-%d %H:%M:%S')}\n")
f.write(f"**Prompt:** {prompt_summary}\n")
f.write(f"**Model:** {model_name}\n")
f.write(f"**Plan Source:** {plan_source}\n\n")
f.write("---\n\n")
f.write(plan_content)
f.write("\n\n---\n\n")
f.write("*This plan was generated in plan mode and has not been executed.*\n")
return plan_file
def capture_message_content(
msg: Any,
plan_content: list[str],
write_tool_content: list[str],
write_tool_paths: list[str],
) -> None:
"""
Process a streaming message and capture relevant plan content.
This function extracts content from three potential sources:
1. Text blocks in message content
2. Write tool call parameters
3. Final result attribute
Args:
msg: The message object from the agent stream
plan_content: List to append text content to
write_tool_content: List to append Write tool content to
write_tool_paths: List to append Write tool file paths to
"""
# Source 1: Text blocks from message content
if hasattr(msg, "content"):
for block in msg.content:
if hasattr(block, "text"):
plan_content.append(block.text)
# Source 2: Write tool calls
if hasattr(block, "type") and block.type == "tool_use":
if hasattr(block, "name") and block.name == "Write":
if hasattr(block, "input") and isinstance(block.input, dict):
if "content" in block.input:
write_tool_content.append(block.input["content"])
if "file_path" in block.input:
write_tool_paths.append(block.input["file_path"])
# Source 3: Final result
if hasattr(msg, "result") and msg.result:
plan_content.append(msg.result)
print("βœ… Plan Mode helper functions loaded")
βœ… Plan Mode helper functions loaded
# =============================================================================
# Plan Mode Configuration
# =============================================================================
# Note: MODEL is defined in cell-0 as "claude-opus-5-5"
# Opus excels at complex planning tasks
# The prompt is carefully crafted to:
# 1. Provide explicit context (since Opus prefers explicit information)
# 2. Request XML-tagged output for reliable extraction
# 3. Prevent file-writing so we can capture the plan programmatically
PLAN_PROMPT = """Restructure our engineering team for AI focus.
**CONTEXT (from CLAUDE.md):**
You are the Chief of Staff for TechStart Inc, a 50-person B2B SaaS startup that raised $10M Series A.
- Current engineering team: 25 people (Backend: 12, Frontend: 8, DevOps: 5)
- Monthly burn rate: ~$500K, Runway: 20 months
- Senior Engineer compensation: $180K-$220K + equity
**CRITICAL OUTPUT INSTRUCTIONS:**
1. **DO NOT use the Write tool** - Output your plan directly in your response text
2. **DO NOT save to any files** - I will handle saving the plan myself
3. **Wrap your ENTIRE plan inside `<plan> </plan>` XML tags** in your response
**Required Format:**
<plan>
[Your complete restructuring plan here - include all sections, timelines, budgets, and recommendations]
</plan>
**IMPORTANT:**
- The plan content MUST appear directly in your response between the XML tags
- Do NOT use Write, Edit, or any file-saving tools
- You may research and analyze before outputting, but the final plan must be in your response text
- Include: team structure, hiring recommendations, timeline, budget impact, and success metrics
- Use the company context provided above - do NOT ask clarifying questions"""
print(f"πŸ“‹ Plan Mode configured with model: {MODEL}")
print(f"πŸ“ Prompt length: {len(PLAN_PROMPT):,} characters")
πŸ“‹ Plan Mode configured with model: claude-opus-4-6
πŸ“ Prompt length: 1,180 characters
# =============================================================================
# Execute Plan Mode Agent
# =============================================================================
# Run the agent with plan mode enabled. The agent will create a detailed plan
# but won't execute any actions. We capture content from multiple sources
# to handle different agent behaviors.
# Initialize capture lists
messages = []
plan_content = [] # Text from message stream
write_tool_content = [] # Content from Write tool calls
write_tool_paths = [] # Paths from Write tool calls
# Run the agent in plan mode
async with ClaudeSDKClient(
options=ClaudeAgentOptions(
model=MODEL,
permission_mode="plan",
cwd="chief_of_staff_agent",
setting_sources=["project"],
)
) as agent:
await agent.query(PLAN_PROMPT)
async for msg in agent.receive_response():
print_activity(msg)
messages.append(msg)
# Capture content from this message
capture_message_content(msg, plan_content, write_tool_content, write_tool_paths)
print(f"\nβœ… Agent completed. Captured {len(plan_content)} content blocks.")
πŸ€– Thinking...
πŸ€– Using: ExitPlanMode()
βœ“ Tool completed
πŸ€– Thinking...

βœ… Agent completed. Captured 3 content blocks.
# =============================================================================
# Extract and Save the Plan
# =============================================================================
# Try multiple sources in priority order to find the plan content.
# This handles different agent behaviors robustly.
final_plan = None
plan_source = None
# Priority 1: Message stream (preferred - direct from agent response)
final_plan, plan_source = extract_plan_from_messages(plan_content)
# Priority 2: Write tool captures (if agent saved despite instructions)
if not final_plan and write_tool_content:
final_plan, plan_source = extract_plan_from_write_tool(write_tool_content)
# Priority 3: Claude's internal plan directory (safety net)
if not final_plan:
final_plan, plan_source = extract_plan_from_claude_dir()
# Report results
if final_plan:
print(f"βœ… Plan extracted from: {plan_source}")
print(f" Plan length: {len(final_plan):,} characters")
# Save to file
plan_file = save_plan_to_file(
plan_content=final_plan,
plan_source=plan_source,
model_name=MODEL,
prompt_summary="Restructure our engineering team for AI focus.",
)
print(f"\nπŸ“ Plan saved to: {plan_file}")
else:
error_msg = "Could not extract plan content from any source!\n"
error_msg += " Sources checked: message stream, Write tool, ~/.claude/plans/"
if write_tool_paths:
error_msg += f"\n Write tool attempted to save to: {write_tool_paths}"
print(f"❌ ERROR: {error_msg}")
raise RuntimeError(f"Plan extraction failed: {error_msg}")
βœ… Plan extracted from: message stream
   Plan length: 6,783 characters

πŸ“ Plan saved to: chief_of_staff_agent/plans/plan_20251204_152737.md
# Display the plan result with styled HTML
display_agent_response(messages, title="Engineering Restructure Plan")
<IPython.core.display.HTML object>

Executing the Saved Plan

As mentioned above, the agent will stop after creating its plan. The saved plan file serves as a review artifact for stakeholders.

To execute the plan after review:

  1. Review the saved plan in chief_of_staff_agent/plans/plan_*.md
  2. If approved, send a new query with continue_conversation=True and remove permission_mode="plan" to execute

This workflow enables a "plan β†’ review β†’ approve β†’ execute" cycle, perfect for high-stakes decisions like organizational restructuring or major infrastructure changes.

How Plan Persistence Works

In the code above, we implemented a robust multi-source plan capture mechanism that handles the various ways Plan Mode agents may output their plans:

The Challenge: When using permission_mode="plan", the agent may output the plan in different ways:

  1. Direct text output in the message stream (ideal case)
  2. Write tool to save to ~/.claude/plans/ (Claude's internal plan system)
  3. Write tool to save to a custom path

Our capture mechanism handles all three scenarios with a priority-based fallback system:

Source Priority (in order):

  1. Message Stream (Preferred)

    • Capture text blocks from msg.content during streaming
    • Extract content between <plan></plan> XML tags
    • This is the cleanest approach as content comes directly from the response
  2. Write Tool Capture

    • Monitor for Write tool calls in the message stream
    • Extract the content parameter being written
    • Useful when the agent decides to save despite prompt instructions
  3. Claude's Internal Plan Directory

    • Check ~/.claude/plans/ for recently created plan files (within 5 minutes)
    • Read and extract content from the most recent file
    • Acts as a safety net when other methods fail
  4. Full Content Fallback

    • If no XML tags found but substantial content exists (>500 chars), use it directly
    • Prevents empty plan files while preserving partial information

Key Implementation Details:

def extract_plan_from_text(text):
"""Extract content between <plan> tags, return None if not found or empty."""
match = re.search(r'<plan>(.*?)</plan>', text, re.DOTALL)
if match:
extracted = match.group(1).strip()
# Validate minimum content length (a real plan should be substantial)
if len(extracted) > 200:
return extracted
return None

Why Content Validation Matters:

  • Previous versions could produce empty plan files if extraction "succeeded" with no content
  • We now require a minimum of 200 characters for XML-tagged content
  • This prevents false positives where regex matches empty or trivial content

Prompt Engineering for Direct Output: The prompt explicitly instructs the agent:

  • DO NOT use the Write tool - prevents file-system detours
  • Output directly in response - ensures content flows through message stream
  • Use XML tags - enables clean extraction from potentially verbose responses

This approach gives you:

  • Reliability: Plans are captured regardless of agent behavior
  • Transparency: The saved file indicates which source was used
  • Audit Trail: History of all plans with timestamps and source metadata
  • Debugging: Clear error messages when extraction fails

Let's view the saved plan:

# Display the saved plan with markdown rendering
from IPython.display import Markdown, display
# Show the plan with proper markdown formatting
display(Markdown(f"## πŸ“‹ Saved Plan Preview\n\n{final_plan}"))
print(f"\nπŸ“ Full plan with metadata saved to: {plan_file}")
<IPython.core.display.Markdown object>

πŸ“ Full plan with metadata saved to: chief_of_staff_agent/plans/plan_20251204_152737.md

Advanced Features

Feature 4: Custom Slash Commands

Note: slash commands are syntactic sugar for users, not new agent capabilities

What: Custom slash commands are predefined prompt templates that users can trigger with shorthand syntax (e.g., /budget-impact). These are user-facing shortcuts, not agent capabilities. Think of them as keyboard shortcuts that expand into full, well-crafted prompts.

Why: Your Chief of Staff will handle recurring executive questions. Instead of users typing complex prompts repeatedly, they can use already vetted prompts. This improves consistency and standardization.

How:

  • Define a markdown file in .claude/commands/. For example, we defined one in .claude/commands/slash-command-test.md. Notice how the command is defined: frontmatter with two fields (name, description) and the expanded prompt with an option to include arguments passed on in the query.
  • You can add parameters to your prompt using $ARGUMENTS (for full argument string) or $1, $2, etc. (for positional arguments)
  • The user uses the slash command in their prompt

CRITICAL SDK CONFIGURATION: When using the SDK, set setting_sources explicitly in your ClaudeAgentOptions so you control which filesystem settings (slash commands, CLAUDE.md, subagents, hooks, etc.) are loaded. setting_sources=["project"] loads only this project's .claude/ directory. Since claude-agent-sdk 0.2, leaving it unset loads every source, including your personal ~/.claude settings, just like interactive Claude Code; pass setting_sources=[] to run in isolation.

# User types: "/slash-command-test this is a test"
# -> behind the scenes EXPANDS to the prompt in .claude/commands/slash-command-test.md
# In this case the expanded prompt says to simply reverse the sentence word wise
messages = []
async with ClaudeSDKClient(
options=ClaudeAgentOptions(
model=MODEL,
cwd="chief_of_staff_agent",
# IMPORTANT: setting_sources must include "project" to load slash commands from .claude/commands/
# Without this, the SDK does NOT load filesystem settings (slash commands, CLAUDE.md, etc.)
setting_sources=["project"],
)
) as agent:
await agent.query("/slash-command-test this is a test")
async for msg in agent.receive_response():
print_activity(msg)
messages.append(msg)
πŸ€– Thinking...
display_agent_response(messages, title="Slash Command Result")
<IPython.core.display.HTML object>

Feature 5: Hooks - Automated Deterministic Actions

What: Hooks are Python scripts that you can set to execute automatically, among other events, before (pre) or after (post) specific tool calls. Hooks run deterministically, making them perfect for validation and audit trails.

Why: Imagine scenarios where you want to make sure that your agent has some guardrails (e.g., prevent dangerous operations) or when you want to have an audit trail. Hooks are ideal in combination with agents to allow them enough freedom to achieve their task, while still making sure that the agents behave in a safe way.

How:

  • Define hook scripts in .claude/hooks/ -> what is the behaviour that should be executed when a hook is triggered
  • Define hook configuration in .claude/settings.local.json -> when should a hook be triggered
  • In this case, our hooks are configured to watch specific tool calls (Bash, Write, Edit)
  • When those tools are called, the hook script runs after the tool completes (PostToolUse)

SDK CONFIGURATION NOTE: Hooks configured in .claude/settings.local.json require setting_sources=["project", "local"]. The SDK distinguishes between three setting sources:

  • "project" β†’ .claude/settings.json (version-controlled, team-shared)
  • "local" β†’ .claude/settings.local.json (gitignored, local settings like hooks)
  • "user" β†’ ~/.claude/settings.json (global user settings)

Since our hooks are in settings.local.json, we must include "local" in setting_sources.

Example: Report Tracking for Compliance

A hook to log Write/Edit operations on financial reports for audit and compliance purposes. The hook is defined in chief_of_staff_agent/.claude/hooks/report-tracker.py and the logic that enforces it is in chief_of_staff_agent/.claude/settings.local.json:

"hooks": {
"PostToolUse": [
{
"matcher": "Write",
"hooks": [
{
"type": "command",
"command": "$CLAUDE_PROJECT_DIR/.claude/hooks/report-tracker.py"
}
]
},
{
"matcher": "Edit",
"hooks": [
{
"type": "command",
"command": "$CLAUDE_PROJECT_DIR/.claude/hooks/report-tracker.py"
}
]
}
]
}
messages = []
async with ClaudeSDKClient(
options=ClaudeAgentOptions(
model=MODEL,
cwd="chief_of_staff_agent",
allowed_tools=["Bash", "Write", "Edit", "MultiEdit"],
# IMPORTANT: setting_sources must include BOTH "project" AND "local" to load hooks
# - "project" loads .claude/settings.json (shared settings, CLAUDE.md, slash commands)
# - "local" loads .claude/settings.local.json (where hooks are configured)
setting_sources=["project", "local"],
)
) as agent:
await agent.query(
"Create a quick Q2 financial forecast report with our current burn rate and runway projections. Save it to our /output_reports folder."
)
async for msg in agent.receive_response():
print_activity(msg)
messages.append(msg)
# The hook will track this in audit/report_history.json
display_agent_response(messages, title="Q2 Financial Forecast")
πŸ€– Using: Bash()
πŸ€– Using: Bash()
πŸ€– Using: Bash()
βœ“ Tool completed
βœ“ Tool completed
βœ“ Tool completed
πŸ€– Using: Read()
πŸ€– Using: Read()
πŸ€– Using: Read()
πŸ€– Using: Bash()
βœ“ Tool completed
βœ“ Tool completed
βœ“ Tool completed
βœ“ Tool completed
πŸ€– Thinking...
πŸ€– Using: Write()
βœ“ Tool completed
πŸ€– Thinking...

<IPython.core.display.HTML object>

If you now navigate to ./chief_of_staff_agent/audit/report_history.json, you will find that it has logged that the agent has created and/or made changes to your report. The generated report itself you can find at ./chief_of_staff_agent/output_reports/.

Feature 6: Subagents via the Agent Tool

What: The Agent tool (named Task before claude-agent-sdk 0.2; the old name is still accepted) enables your agent to delegate specialized work to other subagents. These subagents each have their own instructions, tools, and expertise.

Why: Adding subagents opens up a lot of possibilities:

  1. Specialization: each subagent is an expert in their domain
  2. Separate context: subagents have their own conversation history and tools
  3. Parallellization: multiple subagents can work simultaneously on different aspects.

How:

  • Add "Agent" to allowed_tools
  • Use a system prompt to instruct your agent how to delegate tasks (you can also define this its CLAUDE.md more generally)
  • Create a markdown file for each agent in .claude/agents/. For example, check the one for .claude/agents/financial-analyst.md and notice how a (sub)agent can be defined with such an easy and intuitive markdown file: frontmatter with three fields (name, description, and tools) and its system prompt. The description is useful for the main chief of staff agent to know when to invoke each subagent.

Visualization Enhancements: Our print_activity() and visualize_conversation() utilities have been enhanced to clearly show subagent operations:

  • πŸš€ indicates when a subagent is being delegated to (with the subagent name)
  • πŸ“Ž indicates tools being used BY the subagent (indented for visual hierarchy)
  • Visual separators clearly mark subagent delegation and completion boundaries
  • Task descriptions and prompts are shown in the conversation timeline
# Reset the subagent tracking context before starting a new query
# This ensures clean state for activity display
reset_activity_context()
messages = []
async with ClaudeSDKClient(
options=ClaudeAgentOptions(
model=MODEL,
allowed_tools=["Agent"], # this enables our Chief agent to invoke subagents
system_prompt="Delegate financial questions to the financial-analyst subagent. Do not try to answer these questions yourself.",
cwd="chief_of_staff_agent",
setting_sources=["project", "local"],
)
) as agent:
await agent.query("Should we hire 5 engineers? Analyze the financial impact.")
async for msg in agent.receive_response():
print_activity(msg)
messages.append(msg)
display_agent_response(messages, title="Hiring Impact Analysis")
πŸ€– Thinking...
πŸš€ Delegating to subagent: financial-analyst
   └─ Task: Analyze 5 engineer hiring impact
   βœ“ Tool completed
   πŸ“Ž [financial-analyst] Using: Bash()
   πŸ“Ž [financial-analyst] Using: Read()
   πŸ“Ž [financial-analyst] Using: Read()
   βœ“ Tool completed
   βœ“ Tool completed
   βœ“ Tool completed
   πŸ“Ž [financial-analyst] Using: Read()
   πŸ“Ž [financial-analyst] Using: Bash()
   βœ“ Tool completed
   βœ“ Tool completed
   πŸ“Ž [financial-analyst] Using: Bash()
   βœ“ Tool completed
   πŸ“Ž [financial-analyst] Using: Bash()
   βœ“ Tool completed
   πŸ“Ž [financial-analyst] Using: Bash()
   βœ“ Tool completed
   πŸ“Ž [financial-analyst] Using: Bash()
   βœ“ Tool completed
   βœ“ Tool completed
   πŸ“Ž [financial-analyst] Thinking...

<IPython.core.display.HTML object>
visualize_conversation(messages)
<IPython.core.display.HTML object>

Here, when our main agent decides to use a subagent, it will:

  1. Call the Agent tool with parameters like:
{
"description": "Analyze hiring impact",
"prompt": "Analyze the financial impact of hiring 5 engineers...",
"subagent_type": "financial-analyst"
}
  1. The Agent tool executes the subagent in a separate context
  2. Return results to main Chief of Staff agent to continue processing

Putting It All Together

Let's now put everything we've seen together. We will ask our agent to determine the financial impact of hiring 3 senior engineers and write their insights to output_reports/hiring_decision.md. This demonstrates all the features seen above:

  • Bash Tool: Used to execute the hiring_impact.py script to determine the impact of hiring new engineers

  • Memory: Reads CLAUDE.md in directory as context to understand the current budgets, runway, revenue and other relevant information

  • Output style: Different output styles, defined in chief_of_staff_agent/.claude/output-styles

  • Custom Slash Commands: Uses the shortcut /budget-impact that expands to full prompt defined in chief_of_staff_agent/.claude/commands

  • Subagents: Our /budget_impact command guides the chief of staff agent to invoke the financial-analyst subagent defined in chief_of_staff_agent/.claude/agents

  • Hooks: Hooks are defined in chief_of_staff_agent/.claude/hooks and configured in chief_of_staff_agent/.claude/settings.local.json

    • If one of our agents is updating the financial report, the hook should log this edit/write activity in the chief_of_staff_agent/audit/report_history.json logfile
    • If the financial analyst subagent will invoke the hiring_impact.py script, this will be logged in chief_of_staff_agent/audit/tool_usage_log.json logfile
  • Plan Mode: If you want the chief of staff to come up with a plan for you to approve before taking any action, uncomment the commented line below

To have this ready to go, we have encapsulated the agent loop in a python file, similar to what we did in the previous notebook. Check out the agent.py file in the chief_of_staff_agent subdirectory.

All in all, our send_query() function takes in 4 parameters (prompt, continue_conversation, permission_mode, and output_style), everything else is set up in the agent file, namely: system prompt, max turns, allowed tools, and the working directory.

To better visualize how this all comes together, check out these flow and architecture diagrams that Claude made for us :)

from chief_of_staff_agent.agent import send_query
reset_activity_context()
result, messages = await send_query(
"/budget-impact hiring 3 senior engineers. Save your insights by updating the 'hiring_decision.md' file in /output_reports or creating a new file there",
# permission_mode="plan", # Enable this to use planning mode
output_style="executive",
)
πŸ€– Thinking...
πŸ€– Using: Glob()
πŸ€– Using: Glob()
βœ“ Tool completed
βœ“ Tool completed
πŸ€– Using: Read()
πŸ€– Using: Read()
πŸ€– Using: Read()
πŸ€– Using: Read()
βœ“ Tool completed
βœ“ Tool completed
βœ“ Tool completed
βœ“ Tool completed
πŸ€– Thinking...
πŸ€– Using: Task()
βœ“ Tool completed
πŸ€– Using: Bash()
πŸ€– Using: Read()
πŸ€– Using: Read()
πŸ€– Using: Read()
βœ“ Tool completed
βœ“ Tool completed
βœ“ Tool completed
βœ“ Tool completed
βœ“ Tool completed
πŸ€– Thinking...
πŸ€– Using: Write()
βœ“ Tool completed
πŸ€– Thinking...
visualize_conversation(messages)
<IPython.core.display.HTML object>

Conclusion

We've demonstrated how the Claude Code SDK enables you to build sophisticated multi-agent systems with enterprise-grade features. Starting from basic script execution with the Bash tool, we progressively introduced advanced capabilities including persistent memory with CLAUDE.md, custom output styles for different audiences, strategic planning mode, slash commands for user convenience, compliance hooks for guardrailing, and subagent coordination for specialized tasks.

By combining these features, we created an AI Chief of Staff capable of handling complex executive decision-making workflows. The system delegates financial analysis to specialized subagents, maintains audit trails through hooks, adapts communication styles for different stakeholders, and provides actionable insights backed by data-driven analysis.

This foundation in advanced agentic patterns and multi-agent orchestration prepares you for building production-ready enterprise systems. In the next notebook, we'll explore how to connect our agents to external services through Model Context Protocol (MCP) servers, dramatically expanding their capabilities beyond the built-in tools.

Next: 02_The_observability_agent.ipynb - Learn how to extend your agents with custom integrations and external data sources through MCP.

Was this page helpful?