Claude Cookbook

The observability agent

Connect agents to external systems via MCP servers for GitHub monitoring and CI workflows.

Rodrigo Olivares
Rodrigo Olivares
@rodrigo-olivares
Jiri De Jonghe
Jiri De Jonghe
@JiriDeJonghe
Published on September 12, 2025
Was this page helpful?
import os
import shutil
import subprocess
from typing import Any
from dotenv import load_dotenv
from IPython.display import Markdown, display
from utils.agent_visualizer import (
display_agent_response,
print_activity,
reset_activity_context,
visualize_conversation,
)
from claude_agent_sdk import ClaudeAgentOptions, ClaudeSDKClient

02 - The Observability Agent

In the previous notebooks we have built a basic research agent and a Chief of Staff multi-agent framework. While the agents we have built are already powerful, they were still limited in what they could do: the web search agent is limited to searching the internet and our Chief of Staff agent was limited to interacting with its own filesystem.

This is a serious constraint: real-world agents often need to interact with other systems like databases, APIs, file systems, and other specialized services. MCP (Model Context Protocol) is an open-source standard for AI-tool integrations that allows for an easy connection between our agents and these external systems. In this notebook, we will explore how to connect MCP servers to our agent.

Need more details on MCP? For comprehensive setup instructions, configuration best practices, and troubleshooting tips, see the Claude Code MCP documentation.

Introduction to the MCP Server

1. The Git MCP server

Let's first give our agent the ability to understand and work with Git repositories. By adding the Git MCP server to our agent, it gains access to 13 Git-specific tools that let it examine commit history, check file changes, create branches, and even make commits. This transforms our agent from a passive observer into an active participant in your development workflow. In this example, we'll configure the agent to explore a repository's history using only Git tools. This is pretty simple, but knowing this, it is not difficult to imagine agents that can automatically create pull requests, analyze code evolution patterns, or help manage complex Git workflows across multiple repositories.

# Get the git repository root (mcp_server_git requires a valid git repo path)
# os.getcwd() may return a subdirectory, so we find the actual repo root
git_executable = shutil.which("git")
if git_executable is None:
raise RuntimeError("Git executable not found in PATH")
git_repo_root = subprocess.run( # noqa: S603
[git_executable, "rev-parse", "--show-toplevel"],
capture_output=True,
text=True,
check=True,
).stdout.strip()
# Define our git MCP server (installed via uv sync from pyproject.toml)
git_mcp: dict[str, Any] = {
"git": {
"command": "uv",
"args": ["run", "python", "-m", "mcp_server_git", "--repository", git_repo_root],
}
}
messages = []
async with ClaudeSDKClient(
options=ClaudeAgentOptions(
model="claude-opus-5-5",
mcp_servers=git_mcp,
allowed_tools=["mcp__git"],
# disallowed_tools ensures the agent ONLY uses MCP tools, not Bash with git commands.
# "Agent" is the subagent tool (named "Task" before claude-agent-sdk 0.2).
disallowed_tools=["Bash", "Agent", "WebSearch", "WebFetch"],
permission_mode="acceptEdits",
setting_sources=[], # only the MCP servers configured here; no user/project settings
)
) as agent:
await agent.query(
"Explore this repo's git history and provide a brief summary of recent activity."
)
async for msg in agent.receive_response():
print_activity(msg)
messages.append(msg)
🤖 Using: mcp__git__git_log()
🤖 Using: mcp__git__git_status()
🤖 Using: mcp__git__git_branch()
✓ Tool completed
✓ Tool completed
✓ Tool completed
🤖 Thinking...
🤖 Using: mcp__git__git_log()
🤖 Using: mcp__git__git_status()
🤖 Using: mcp__git__git_branch()
✓ Tool completed
✓ Tool completed
✓ Tool completed
🤖 Thinking...
display(Markdown(f"\nResult:\n{messages[-1].result}"))
<IPython.core.display.Markdown object>

2. The GitHub MCP server

Now let's level up from local Git operations to full GitHub platform integration. By switching to the official GitHub MCP server, our agent gains access to over 100 tools that interact with GitHub's entire ecosystem – from managing issues and pull requests to monitoring CI/CD workflows and analyzing code security alerts. This server can work with both public and private repositories, giving your agent the ability to automate complex GitHub workflows that would typically require multiple manual steps.

Step 1: Set up your GitHub Token

You need a GitHub Personal Access Token. Get one here and put in the .env file as GITHUB_TOKEN="<token>"

Note: When getting your token, select "Fine-grained" token with the default options (i.e., public repos, no account permissions), that'll be the easiest way to get this demo working.

Also, for this example you will have to have Docker running on your machine. Docker is required because the GitHub MCP server runs in a containerized environment for security and isolation.

Docker Quick Setup:

  • Install Docker Desktop from docker.com
  • Ensure Docker is running (you'll see the Docker icon in your system tray)
  • Verify with docker --version in your terminal
  • Troubleshooting: If Docker won't start, check that virtualization is enabled in your BIOS. For detailed setup instructions, see the Docker documentation

Step 2: Define the mcp server and start the agent loop!

# define our github mcp server
load_dotenv(override=True)
github_mcp: dict[str, Any] = {
"github": {
"command": "docker",
"args": [
"run",
"-i",
"--rm",
"-e",
"GITHUB_PERSONAL_ACCESS_TOKEN",
"ghcr.io/github/github-mcp-server",
],
"env": {"GITHUB_PERSONAL_ACCESS_TOKEN": os.environ.get("GITHUB_TOKEN")},
}
}
# run our agent
messages = []
async with ClaudeSDKClient(
options=ClaudeAgentOptions(
model="claude-opus-5-5",
mcp_servers=github_mcp,
allowed_tools=["mcp__github"],
# disallowed_tools ensures the agent ONLY uses MCP tools, not Bash with gh CLI
disallowed_tools=["Bash", "Agent", "WebSearch", "WebFetch"],
permission_mode="acceptEdits",
setting_sources=[],
)
) as agent:
await agent.query(
"Search for the anthropics/claude-agent-sdk-python repository and give me a few key facts about it."
)
async for msg in agent.receive_response():
print_activity(msg)
messages.append(msg)
🤖 Using: mcp__github__search_repositories()
✓ Tool completed
🤖 Thinking...
display(Markdown(f"\nResult:\n{messages[-1].result}"))
<IPython.core.display.Markdown object>

Real use case: An observability agent

Now, with such simple setup we can already have an agent acting as self-healing software system!

load_dotenv(override=True)
prompt = """Analyze the CI health for facebook/react repository.
Examine the most recent runs of the 'CI' workflow and provide:
1. Current status and what triggered the run (push, PR, schedule, etc.)
2. If failing: identify the specific failing jobs/tests and assess severity
3. If passing: note any concerning patterns (long duration, flaky history)
4. Recommended actions with priority (critical/high/medium/low)
Provide a concise operational summary suitable for an on-call engineer.
Do not create issues or PRs - this is a read-only analysis."""
github_mcp: dict[str, Any] = {
"github": {
"command": "docker",
"args": [
"run",
"-i",
"--rm",
"-e",
"GITHUB_PERSONAL_ACCESS_TOKEN",
"ghcr.io/github/github-mcp-server",
],
"env": {"GITHUB_PERSONAL_ACCESS_TOKEN": os.environ.get("GITHUB_TOKEN")},
}
}
messages = []
async with ClaudeSDKClient(
options=ClaudeAgentOptions(
model="claude-opus-5-5",
mcp_servers=github_mcp,
allowed_tools=["mcp__github"],
# IMPORTANT: disallowed_tools is required to actually RESTRICT tool usage.
# Without this, allowed_tools only controls permission prompting, not availability.
# The agent would still have access to Bash (and could use `gh` CLI instead of MCP).
disallowed_tools=["Bash", "Agent", "WebSearch", "WebFetch"],
permission_mode="acceptEdits",
setting_sources=[],
)
) as agent:
await agent.query(prompt)
async for msg in agent.receive_response():
print_activity(msg)
messages.append(msg)
🤖 Using: mcp__github__get_file_contents()
🤖 Using: mcp__github__list_commits()
✓ Tool completed
✓ Tool completed
🤖 Thinking...
🤖 Using: mcp__github__get_file_contents()
🤖 Using: mcp__github__get_file_contents()
🤖 Using: mcp__github__list_pull_requests()
✓ Tool completed
✓ Tool completed
✓ Tool completed
🤖 Thinking...
🤖 Using: mcp__github__get_commit()
🤖 Using: mcp__github__get_commit()
🤖 Using: mcp__github__get_commit()
🤖 Using: mcp__github__pull_request_read()
🤖 Using: mcp__github__pull_request_read()
🤖 Using: mcp__github__pull_request_read()
✓ Tool completed
✓ Tool completed
✓ Tool completed
✓ Tool completed
✓ Tool completed
✓ Tool completed
🤖 Thinking...
🤖 Using: mcp__github__pull_request_read()
🤖 Using: mcp__github__pull_request_read()
🤖 Using: mcp__github__pull_request_read()
🤖 Using: mcp__github__pull_request_read()
🤖 Using: mcp__github__pull_request_read()
✓ Tool completed
✓ Tool completed
✓ Tool completed
✓ Tool completed
✓ Tool completed
🤖 Thinking...
🤖 Using: mcp__github__search_issues()
🤖 Using: mcp__github__search_issues()
✓ Tool completed
✓ Tool completed
🤖 Thinking...
display(Markdown(f"\nResult:\n{messages[-1].result}"))
<IPython.core.display.Markdown object>
reset_activity_context()
visualize_conversation(messages)
<IPython.core.display.HTML object>
reset_activity_context()
display_agent_response(messages)
<IPython.core.display.HTML object>

Observability Agent as Module

The observability_agent/agent.py module wraps the observability pattern into a reusable send_query function. It imports and uses the shared visualization utilities from utils.agent_visualizer internally:

  • reset_activity_context(): Called automatically at the start of each query
  • print_activity(): Provides real-time feedback during execution
  • display_agent_response(): Renders the final result (controlled by display_result parameter)

This means you can use the module with minimal code:

# Reload the module to pick up any changes (useful during development)
from observability_agent.agent import send_query
# The module handles activity display, context reset, and result visualization internally
result = await send_query(
"Check the CI status for the last 2 runs in anthropics/claude-agent-sdk-python. Just do 3 tool calls, be efficient."
)
🤖 Using: mcp__github__list_commits()
✓ Tool completed
🤖 Using: mcp__github__get_commit()
🤖 Using: mcp__github__get_commit()
✓ Tool completed
✓ Tool completed
🤖 Thinking...

<IPython.core.display.HTML object>

Multi-turn conversations work seamlessly - just pass continue_conversation=True:

# Example 2: Multi-turn conversation for deeper monitoring
result1 = await send_query("What's the current CI status for facebook/react?")
🤖 Using: mcp__github__list_pull_requests()
🤖 Using: mcp__github__list_commits()
✓ Tool completed
✓ Tool completed
🤖 Thinking...
🤖 Using: mcp__github__pull_request_read()
🤖 Using: mcp__github__pull_request_read()
🤖 Using: mcp__github__pull_request_read()
🤖 Using: mcp__github__get_commit()
✓ Tool completed
✓ Tool completed
✓ Tool completed
✓ Tool completed
🤖 Thinking...

<IPython.core.display.HTML object>
# Continue the conversation to dig deeper
result2 = await send_query(
"Are there any flaky tests in the recent failures? You can only make one tool call.",
continue_conversation=True,
)
🤖 Using: mcp__github__search_issues()
✓ Tool completed
🤖 Thinking...

<IPython.core.display.HTML object>

Conclusion

We've demonstrated how the Claude Code SDK enables seamless integration with external systems through the Model Context Protocol (MCP). Starting with local Git operations through the Git MCP server, we progressively expanded to full GitHub platform integration with access to over 100 GitHub-specific tools. This transformed our agent from a local assistant into a powerful observability system capable of monitoring workflows, analyzing CI/CD failures, and providing actionable insights for production systems.

By connecting MCP servers to our agent, we created an autonomous observability system that monitors GitHub Actions workflows, distinguishes between real failures and security restrictions, and provides detailed analysis of test failures. The system demonstrates how agents can actively participate in your DevOps workflow, moving from passive monitoring to intelligent incident response.

This concludes, for now, our journey through the Claude Code SDK tutorial series. We've progressed from simple research agents to sophisticated multi-agent orchestration, and finally to external system integration through MCP. Together, these patterns provide the foundation for building production-ready agentic systems that can handle real-world complexity while maintaining governance, compliance, and observability.

What You've Learned Across All Notebooks

From Notebook 00 (Research Agent)

  • Core SDK fundamentals with query() and ClaudeSDKClient
  • Basic tool usage with WebSearch and Read
  • Simple agent loops and conversation management

From Notebook 01 (Chief of Staff)

  • Advanced features: memory, output styles, planning mode
  • Multi-agent coordination through subagents
  • Governance through hooks and custom commands
  • Enterprise-ready agent architectures

From Notebook 02 (Observability Agent)

  • External system integration via MCP servers
  • Real-time monitoring and incident response
  • Production workflow automation
  • Scalable agent deployment patterns

The complete implementations for all three agents are available in their respective directories (research_agent/, chief_of_staff_agent/, observability_agent/), ready to serve as inspiration for integrations into your production systems.

Was this page helpful?