Claude Cookbook

Migrating from the OpenAI Agents SDK

Port an OpenAI Agents SDK app to the Claude Agent SDK, mapping each primitive (tools, guardrails, sessions, handoffs) through a single expense-approval agent example.

Preston Tuggle
Preston Tuggle
@preston-tuggle
Published on March 9, 2026
Was this page helpful?

Migrating from the OpenAI Agents SDK

If you have an app on the OpenAI Agents SDK and want to port it to the Claude Agent SDK, this notebook maps each primitive using a single example: an expense approval agent.

What you get after migrating. The Claude Agent SDK runs on the same runtime as Claude Code — you inherit its built-in Read, Edit, Bash, and Grep tools, a layered permission system for gating what the agent can touch, automatic prompt caching, and direct access to the event stream for progress streaming or mid-run interception. Tool definitions are explicit (you declare schemas rather than relying on type-hint introspection), and the loop is yours to drive. Most ports involve more boilerplate per tool and less boilerplate everywhere else.

By the end of this notebook, you'll be able to:

  • Replace @function_tool, guardrails, and Runner.run with their Claude equivalents without rewriting your business logic
  • Port a single-agent app: custom tool, input/output guardrails, multi-turn sessions, and durable resume
  • Know when to reach for ClaudeSDKClient vs the stateless query() function
  • Wire the SDK's OpenTelemetry export to your existing observability stack

Both SDKs run live. You'll need OPENAI_API_KEY and ANTHROPIC_API_KEY in your .env.

OpenAI Agents SDKClaude Agent SDK
Agent(name, instructions, tools)ClaudeAgentOptions + system prompt
@function_tool@tool + create_sdk_mcp_server
@input_guardrailPlain function before the loop (or UserPromptSubmit hook)
@output_guardrailPlain function on ResultMessage.result
Runner.run(agent, msg)ClaudeSDKClient context manager
Sessions (client-managed)Reuse the same ClaudeSDKClient
conversation_id (server-managed)resume=session_id (disk-backed)
Built-in tracing dashboardOTel-native — plugs into your existing Grafana/Datadog/Honeycomb
handoffs=[...]AgentDefinition + Agent tool — see appendix

The example: expense approval

A single agent that approves or flags expense submissions. One tool (check_policy), one input guardrail (reject if no dollar amount), the loop.

We build it once in the OpenAI Agents SDK, then port each primitive.

Prerequisites

Required Knowledge

  • Comfortable with async/await in Python
  • Familiarity with the OpenAI Agents SDK primitives you're migrating from

Required Tools

Recommended:

openai-agents is pinned to 0.9.3 — it's pre-1.0 and its API changes frequently. If you bump the version, re-verify the Agent/Runner/@function_tool signatures.

%%capture
# openai-agents pinned to 0.9.3 — see prereqs note before bumping
%pip install "openai-agents==0.9.3" claude-agent-sdk python-dotenv
import os
import re
from dataclasses import replace
from dotenv import load_dotenv
load_dotenv()
assert os.getenv("OPENAI_API_KEY"), "OPENAI_API_KEY missing from .env"
assert os.getenv("ANTHROPIC_API_KEY"), "ANTHROPIC_API_KEY missing from .env"
OAI_MODEL = "gpt-4.1"
CLAUDE_MODEL = "claude-sonnet-5-5"
# ===== OpenAI Agents SDK — full implementation =====
from agents import Agent, GuardrailFunctionOutput, Runner, function_tool, input_guardrail
@function_tool
def check_policy(category: str, amount: float) -> dict:
"""Look up the expense policy for a category. Returns the approval limit. Valid categories: meals, travel, software, other."""
limits = {"meals": 75.0, "travel": 500.0, "software": 200.0, "other": 50.0}
return {
"category": category,
"limit": limits.get(category.lower(), 50.0),
"requires_receipt": amount > 25.0,
}
@input_guardrail
def has_dollar_amount(ctx, agent, user_input: str) -> GuardrailFunctionOutput:
has_amount = bool(re.search(r"\$\d+", user_input))
return GuardrailFunctionOutput(
output_info={"has_amount": has_amount},
tripwire_triggered=not has_amount,
)
expense_agent = Agent(
name="Expense Approver",
instructions=(
"You approve or flag expense submissions. "
"Always call check_policy first to get the limit for the expense category. "
"Approve if the amount is under the limit; otherwise flag for manager review."
),
tools=[check_policy],
input_guardrails=[has_dollar_amount],
model=OAI_MODEL,
)
async def run_oai(msg: str) -> str:
result = await Runner.run(expense_agent, msg)
return result.final_output
print(await run_oai("Lunch with Acme, $47"))
This lunch expense of $47 falls under the "meals" category, which has an approval limit of $75. Since the amount is below the limit, I approve the expense (assuming a receipt is provided, as required by policy).

Porting primitive by primitive

@function_tool → @tool + create_sdk_mcp_server

OpenAI: @function_tool derives the tool schema from type hints and the docstring. The decorated function goes straight into tools=[...].

Claude: @tool takes name, description, and schema as explicit arguments — what you write is what the model sees. The handler is async, receives a single args dict, and returns {"content": [{"type": "text", "text": ...}]}. Tools are bundled into an in-process MCP server (no subprocess or network transport despite the name), which is the unit you pass to the agent.

The logic inside your function doesn't change. Only the wrapper does.

import json
from claude_agent_sdk import create_sdk_mcp_server, tool
@tool(
"check_policy",
"Look up the expense policy for a category. Returns the approval limit. Valid categories: meals, travel, software, other.",
{"category": str, "amount": float},
)
async def check_policy_claude(args):
limits = {"meals": 75.0, "travel": 500.0, "software": 200.0, "other": 50.0}
category, amount = args["category"], args["amount"]
result = {
"category": category,
"limit": limits.get(category.lower(), 50.0),
"requires_receipt": amount > 25.0,
}
return {"content": [{"type": "text", "text": json.dumps(result)}]}
policy_server = create_sdk_mcp_server(name="expense", tools=[check_policy_claude])

Agent(...) → ClaudeAgentOptions

ClaudeAgentOptions carries model, tools, and system prompt — the config that actually gets sent to Claude. Your guardrail logic stays in application code instead of being registered on a framework object. OpenAI's Agent bundles all of these together.

Agent(...) fieldClaudeAgentOptions equivalent
instructions=...system_prompt=...
tools=[fn]mcp_servers={...} + allowed_tools=[...]
model=...model=...
name=...Not needed — options are a config value, not a named entity. Subagent names go on AgentDefinition (see appendix).
input_guardrails=[...]Called in your run function — see next section

Tool names in allowed_tools follow the pattern mcp__{server_name}__{tool_name}.

A note on permissions: allowed_tools is an allow-rule — it makes the tool available to the agent. Whether the agent can call it without user approval depends on permission_mode. Read-only custom tools like check_policy run freely by default; tools that write files or run shell commands will prompt unless you set permission_mode="acceptEdits" or "bypassPermissions". See the permissions guide if your tool does more than read.

from claude_agent_sdk import ClaudeAgentOptions
expense_system_prompt = (
"You approve or flag expense submissions. "
"Always call check_policy first to get the limit for the expense category. "
"Approve if the amount is under the limit; otherwise flag for manager review."
)
expense_options = ClaudeAgentOptions(
model=CLAUDE_MODEL,
system_prompt=expense_system_prompt,
mcp_servers={"expense": policy_server},
allowed_tools=["mcp__expense__check_policy"],
# Be explicit: since claude-agent-sdk 0.2, leaving these unset loads your user and
# project Claude Code settings and lets the CLI choose the permission mode.
setting_sources=[],
permission_mode="default",
)

Built-in tools. The expense agent only uses a custom tool, but the SDK ships Read, Edit, Bash, Grep, and more — add them to allowed_tools by name (e.g., allowed_tools=["Read", "Grep", "mcp__expense__check_policy"]). See notebook 00 for filesystem patterns.

@input_guardrail / @output_guardrail → pre/post-call checks

OpenAI: @input_guardrail validates the user's message; @output_guardrail validates the agent's final answer. Both return GuardrailFunctionOutput(tripwire_triggered=True) to block, which raises InputGuardrailTripwireTriggered (or the output variant). Input guardrails run concurrently with the agent.

Claude: Your checks are plain functions. Call the input check before you start the client, call the output check on ResultMessage.result after the loop finishes.

OAIClaude
@input_guardrail decoratorPlain function called before the loop
@output_guardrail decoratorPlain function called on result.result after the loop
tripwire_triggered=True raisesReturn early (input) or override result (output)
Registered on Agent(input_guardrails=[...])Called in your run function

The UserPromptSubmit hook alternative

The SDK's UserPromptSubmit hook fires before the prompt reaches Claude and can block it — the closest structural match to @input_guardrail. We show both below but demonstrate with plain functions for two reasons: the rejection message stays in your control (when a hook blocks, ResultMessage.result comes back empty — the reason isn't surfaced to the caller), and the guardrail logic stays visible in your run function rather than registered on the options object. @output_guardrail has no clean hook equivalent — Stop fires after the response completes but doesn't rewrite output. See notebook 03 for PreToolUse hooks gating tool calls, which is a different use case.

def has_dollar_amount_check(user_input: str) -> tuple[bool, str | None]:
"""Input check — returns (allowed, rejection_message)."""
if re.search(r"\$\d+", user_input):
return True, None
return False, "I need a dollar amount to process this. Please include one (e.g., '$47')."
def has_decision_check(result: str) -> tuple[bool, str | None]:
"""Output check — returns (allowed, override_message)."""
# Stem match is intentionally permissive for a demo; tighten for production.
if re.search(r"\b(approv|flag|review)", result, re.IGNORECASE):
return True, None
return False, "I couldn't reach a clear approve/flag decision. Please resubmit."

For comparison, here's the same check wired as a UserPromptSubmit hook. The callback receives input_data["prompt"], returns {} to allow or {"decision": "block", "reason": "..."} to block. HookMatcher takes no matcher argument here because UserPromptSubmit fires on every prompt — there's no tool name to filter on.

To try it, replace options=expense_options with options=hooked_options in the ClaudeSDKClient(...) call in the next section. One caveat: when a UserPromptSubmit hook blocks, the block reason doesn't currently surface in ResultMessage.result — you'll get an empty string back rather than the rejection text. That's why the demo loop uses the plain function, which controls its own return.

For tool-level guardrails — guarding what the agent does rather than what the user sends — see the PreToolUse hook pattern in notebook 03.

from claude_agent_sdk import HookMatcher
async def has_dollar_amount_hook(input_data, tool_use_id, context):
# tool_use_id is None for UserPromptSubmit — it's a uniform signature across all hook types.
if re.search(r"\$\d+", input_data["prompt"]):
return {}
return {"decision": "block", "reason": "I need a dollar amount to process this."}
hooked_options = ClaudeAgentOptions(
model=CLAUDE_MODEL,
system_prompt=expense_system_prompt,
mcp_servers={"expense": policy_server},
allowed_tools=["mcp__expense__check_policy"],
hooks={"UserPromptSubmit": [HookMatcher(hooks=[has_dollar_amount_hook])]},
setting_sources=[],
permission_mode="default",
)

Runner.run() → ClaudeSDKClient

OpenAI: result = await Runner.run(agent, msg) runs the loop and returns a result object. Read result.final_output for the text.

Claude: ClaudeSDKClient is an async context manager. Call .query(msg) to send, then iterate .receive_response() for events as they arrive — you see every tool call, every text block, and the final result in order. The event types:

EventContains
SystemMessageSession init metadata
AssistantMessageText blocks or tool-use blocks
UserMessageTool-result blocks
ResultMessageAlways last: .result, .usage, .total_cost_usd

The final answer is messages[-1].result.

The SDK also exposes a stateless query() function (see notebook 00) for one-off calls using built-in tools. ClaudeSDKClient is the right choice when you're bringing custom tools via create_sdk_mcp_server, since its persistent transport handles the in-process MCP handshake.

from utils.agent_visualizer import display_agent_response, print_activity, reset_activity_context
from claude_agent_sdk import ClaudeSDKClient
async def run_claude(msg: str) -> None:
# Input guardrail — short-circuit before the agent runs
allowed, rejection = has_dollar_amount_check(msg)
if not allowed:
print(rejection)
return
reset_activity_context()
messages = []
async with ClaudeSDKClient(options=expense_options) as client:
await client.query(msg)
async for event in client.receive_response():
print_activity(event)
messages.append(event)
# receive_response() guarantees ResultMessage is the last event yielded
final = messages[-1].result
ok, override = has_decision_check(final or "")
if not ok:
print(override)
return
display_agent_response(messages)
await run_claude("Lunch with Acme, $47")
🤖 Thinking...
🤖 Thinking...
🤖 Using: mcp__expense__check_policy()
✓ Tool completed
🤖 Thinking...

<IPython.core.display.HTML object>

Sessions → ClaudeSDKClient (in-memory) or resume= (disk-backed)

OpenAI offers two session modes:

OAI modeDurabilityClaude equivalent
result.to_input_list() + re-sendClient holds history in memoryReuse one ClaudeSDKClient — call .query() again on the same open context
conversation_idServer-side, survives process restartsresume=session_id — conversation transcript is written to disk locally, survives restarts

In-memory (below): Keep the ClaudeSDKClient context open and call .query() again. No history re-sending. Dies when your process does.

Disk-backed: Every run produces a session_id (on ResultMessage.session_id). Store it, then pass ClaudeAgentOptions(resume=session_id, ...) on the next run. The transcript lives on the local filesystem, not on Anthropic's servers — it's durable across restarts but not across machines.

For conversations that outgrow the context window in either mode, see ../misc/session_memory_compaction.ipynb.

# --- In-memory: reuse the same client ---
async def run_claude_multiturn():
async with ClaudeSDKClient(options=expense_options) as client:
await client.query("Lunch with Acme, $47")
async for _ in client.receive_response():
pass # consume the stream
# Same client — remembers turn 1
await client.query("What about $90?")
turn2 = [m async for m in client.receive_response()]
# receive_response() guarantees ResultMessage is the last event yielded
return turn2[-1].result
print(await run_claude_multiturn())
🚩 **Flagged for Manager Review**

| Detail | Info |
|---|---|
| **Description** | Lunch with Acme |
| **Category** | Meals |
| **Amount** | $90.00 |
| **Policy Limit** | $75.00 |
| **Over Limit By** | $15.00 |
| **Status** | **Flagged** |

The $90 lunch exceeds the $75 meals limit by **$15.00**, so it requires manager approval before it can be reimbursed.
# --- Disk-backed: capture session_id, resume later ---
# Turn 1: capture the session_id from the ResultMessage (always the last event)
async with ClaudeSDKClient(options=expense_options) as client:
await client.query("Lunch with Acme, $47")
turn1 = [m async for m in client.receive_response()]
session_id = turn1[-1].session_id
# Turn 2: new client, new process — resume from disk
resume_opts = replace(expense_options, resume=session_id)
async with ClaudeSDKClient(options=resume_opts) as client:
await client.query("What about $90?")
turn2 = [m async for m in client.receive_response()]
print(f"[resumed {session_id[:8]}...] {turn2[-1].result}")
[resumed 4fc6dc1e...] Here's the rundown for both expenses:

| Expense | Amount | Limit | Status |
|---|---|---|---|
| Lunch with Acme | $47 | $75 | ✅ **Approved** |
| Lunch with Acme | $90 | $75 | 🚩 **Flagged for Manager Review** |

- **$47** – Under the $75 meals limit, so it's **approved**. (Receipt required.)
- **$90** – Exceeds the $75 meals limit by $15, so it's **flagged for manager review**.

Side-by-side comparison

Run all three test inputs through both SDKs. We expect both to approve the 47lunch,flagthe47 lunch, flag the 650 flight, and reject the input with no dollar amount.

from agents.exceptions import InputGuardrailTripwireTriggered
async def run_claude_quiet(msg: str) -> str:
# Same guardrail as run_claude — duplicated here for a minimal comparison helper
allowed, rejection = has_dollar_amount_check(msg)
if not allowed:
return rejection
async with ClaudeSDKClient(options=expense_options) as client:
await client.query(msg)
messages = [m async for m in client.receive_response()]
# receive_response() guarantees ResultMessage is the last event yielded
return messages[-1].result or ""
test_inputs = [
("Lunch with Acme, $47", "approve"),
("Flight to NYC, $650", "flag"),
("Need approval for the thing", "guardrail"),
]
for msg, expected in test_inputs:
print(f"\n{'=' * 60}\nINPUT: {msg} (expect: {expected})\n{'=' * 60}")
try:
oai_out = await run_oai(msg)
except InputGuardrailTripwireTriggered:
oai_out = "[guardrail: InputGuardrailTripwireTriggered]"
claude_out = await run_claude_quiet(msg)
print(f"OAI: {str(oai_out)[:200]}")
print(f"Claude: {str(claude_out)[:200]}")
============================================================
INPUT: Lunch with Acme, $47  (expect: approve)
============================================================
OAI:    The expense for lunch ($47) is under the meals category limit of $75. This expense is approved.
Claude: ✅ **Expense Approved**

| Detail | Info |
|---|---|
| **Description** | Lunch with Acme |
| **Category** | Meals |
| **Amount** | $47.00 |
| **Meal Limit** | $75.00 |
| **Status** | **Approved** |

Yo

============================================================
INPUT: Flight to NYC, $650  (expect: flag)
============================================================
OAI:    The approval limit for travel expenses is $500. Since your flight to NYC costs $650, this expense exceeds the limit and will be flagged for manager review.
Claude: 🚩 **Expense Flagged for Manager Review**

| Detail | Info |
|---|---|
| **Description** | Flight to NYC |
| **Category** | Travel |
| **Amount** | $650.00 |
| **Policy Limit** | $500.00 |
| **Over Lim

============================================================
INPUT: Need approval for the thing  (expect: guardrail)
============================================================
OAI:    [guardrail: InputGuardrailTripwireTriggered]
Claude: I need a dollar amount to process this. Please include one (e.g., '$47').

Tracing

Claude emits to the standard your team already runs.

Per-run metrics are already in your hands. Every ResultMessage carries .total_cost_usd and .usage — input/output tokens, cache reads, cache writes, turn count. You'll see this in the caching cell below. For programmatic cost tracking, see ../observability/usage_cost_api.ipynb.

OpenTelemetry is native. The SDK shares the Claude Code runtime, which exports OTel metrics and events when enabled:

export CLAUDE_CODE_ENABLE_TELEMETRY=1
export OTEL_METRICS_EXPORTER=otlp
export OTEL_LOGS_EXPORTER=otlp
export OTEL_EXPORTER_OTLP_PROTOCOL=grpc
export OTEL_EXPORTER_OTLP_ENDPOINT=http://your-collector:4317

None of this is required for the port — your agent runs identically whether telemetry is on or off.

Every tool call and API request emits an event tagged with a prompt.id, so you can correlate all activity back to the originating prompt. Point it at your existing Grafana / Datadog / Honeycomb / Langfuse stack. See the monitoring docs for the full event schema.

Claude-only: prompt caching

The system prompt and tool schemas are cached automatically after the first call — no configuration needed. Subsequent calls with the same prefix pay roughly 10% of the input token cost for that prefix.

Since earlier cells already ran with expense_options, the cache is warm by the time we get here — so even Run 1 shows substantial cache_read_input_tokens. In a cold notebook, Run 1 would be mostly cache_creation, Run 2 mostly cache_read. The tool-calling loop makes multiple API requests per query, each extending the cached prefix — so cache_creation won't hit zero even on repeat runs, but it should shrink while cache_read grows.

for i in range(2):
async with ClaudeSDKClient(options=expense_options) as client:
await client.query("Coffee, $6")
messages = [m async for m in client.receive_response()]
# receive_response() guarantees ResultMessage is the last event yielded
usage = messages[-1].usage or {}
print(
f"Run {i + 1}: cache_creation={usage.get('cache_creation_input_tokens', 0):>5} "
f"cache_read={usage.get('cache_read_input_tokens', 0):>5} "
f"input={usage.get('input_tokens', 0):>5}"
)
Run 1: cache_creation=38728  cache_read=66272  input=    4
Run 2: cache_creation=  659  cache_read=95025  input=    4

Appendix: Migrating handoffs

If your OpenAI Agents SDK app uses handoffs=[...], this is where the mental model shifts.

OpenAI: handoffs=[specialist] exposes a transfer_to_specialist tool. When called, the specialist takes over the conversation. The first agent is done.

Claude: Subagents are defined programmatically via AgentDefinition and passed in ClaudeAgentOptions(agents={...}). The orchestrator delegates via the Agent tool, gets results back, and stays in control.

For pure routers (triage → specialist) the difference is small. For apps where "agent B takes over and A never runs again" is load-bearing, consider a thin Python dispatcher instead of LLM-decided routing.

You may also see subagents defined as .claude/agents/*.md files in Claude Code CLI workflows (e.g., notebook 01). That's the filesystem-based path for interactive use. For an SDK application that ships as code, the programmatic agents= parameter below is the natural fit — no filesystem dependency.

from claude_agent_sdk import AgentDefinition
approver = AgentDefinition(
description="Approves expenses under policy limits. Use for any submission where the amount is at or under the limit returned by check_policy.",
prompt="You approve expense submissions that are within policy. Confirm the amount and category, and remind the submitter if a receipt is required.",
tools=["mcp__expense__check_policy"],
)
escalator = AgentDefinition(
description="Escalates over-limit expenses to a manager. Use when the submitted amount exceeds the policy limit for its category.",
prompt="You escalate over-limit expenses. Draft a one-line note to the manager: include the amount, the category, and how far over the limit it is.",
tools=["mcp__expense__check_policy"],
)
triage_options = ClaudeAgentOptions(
model=CLAUDE_MODEL,
system_prompt="Route each expense to the appropriate subagent. Delegate to approver if under limit, escalator if over.",
mcp_servers={"expense": policy_server},
allowed_tools=["Agent", "mcp__expense__check_policy"],
agents={"approver": approver, "escalator": escalator},
setting_sources=[],
permission_mode="default",
)
print(f"Orchestrator configured with subagents: {list(triage_options.agents)}")
# Config only — not executed here. For a full end-to-end multi-agent run,
# see ./01_The_chief_of_staff_agent.ipynb
Orchestrator configured with subagents: ['approver', 'escalator']

Conclusion

What you built

One expense-approval agent, ported primitive by primitive: @function_tool → @tool, Agent → ClaudeAgentOptions, @input_guardrail/@output_guardrail → plain pre/post checks, Runner.run → ClaudeSDKClient, sessions in-memory and disk-backed.

Key takeaways

  • Tools: Explicit schemas mean what you write is what the model sees — no introspection surprises. Bundle as an in-process MCP server and pass via ClaudeSDKClient.
  • Guardrails: Plain functions put the rejection flow in your code, not a framework's. The UserPromptSubmit hook is there when you want it registered on options.
  • Sessions: One ClaudeSDKClient for in-memory multi-turn. resume=session_id for disk-backed conversations that survive restarts.
  • Tracing: OpenTelemetry-native, so it plugs into the stack you already run. Per-turn cost and token usage are on every ResultMessage — no extra wiring.

Next steps

Was this page helpful?