Claude Cookbook

Building a session browser

List, read, rename, tag, and fork Agent SDK sessions on disk to build a conversation history sidebar without writing a transcript parser.

Qing Wang
Qing Wang
@qing-ant
Published on March 30, 2026
Was this page helpful?

Building a Session Browser

When you ship an agent as a product (a desktop app, an IDE extension, an internal chatbot), the first thing users ask for is the sidebar. They want to see the conversation from last Tuesday, jump back into it, and maybe branch off in a new direction without losing the original. The agent loop is half the product; the other half is session management.

The Claude Agent SDK writes every conversation to a JSONL transcript on disk. It also ships a set of functions that read those transcripts back and organize them, so you can build that sidebar without writing a file parser or walking ~/.claude/projects/ by hand.

By the end of this cookbook, you'll be able to:

  • List and render past sessions for a project, with pagination and metadata like branch, title, and last-modified time
  • Read a stored session's messages back into your UI without spawning the agent
  • Rename, tag, and filter sessions so users can organize their history
  • Fork a session at any point and resume the fork as a live query() call

This is the pattern behind the session sidebar in Claude Code Desktop and the VS Code extension. The same primitives work for any UI you want to put on top of the Agent SDK.

Prerequisites

Before following this guide, ensure you have:

Required Knowledge

  • Python fundamentals, including async/await
  • Basic familiarity with the Agent SDK's query() function (see Notebook 00 for an introduction)

Required Tools

Setup

Install the required dependencies. Session management functions landed in claude-agent-sdk v0.1.51.

%%capture
%pip install -U "claude-agent-sdk>=0.1.51" python-dotenv pandas

Load your API key from .env and configure the model. We use Haiku here because the demo sessions are short and we want them cheap and fast; in a real product you'd pick whatever model fits your agent.

import os
from pathlib import Path
from dotenv import load_dotenv
load_dotenv()
MODEL = "claude-haiku-5-5"
# All demo sessions live under this project directory. Using a dedicated
# cwd keeps the demo isolated from your real Claude Code sessions.
# Note: this path resolves relative to the kernel's working directory
# (claude_agent_sdk/ when launched per the README).
DEMO_DIR = str(Path("session_browser_demo").resolve())
os.makedirs(DEMO_DIR, exist_ok=True)
print(f"Demo project dir: {DEMO_DIR}")
Demo project dir: /path/to/claude-cookbooks/claude_agent_sdk/session_browser_demo

Part 1: Create some sessions to manage

Session management functions read transcripts that query() (or the Claude Code CLI) has already written. To have something to browse, we first run three short conversations and capture their session IDs.

The cwd option tells the SDK which project directory this conversation belongs to. Transcripts are filed under ~/.claude/projects/<encoded-cwd>/<session-id>.jsonl, so every call with the same cwd ends up in the same bucket. That bucket is what list_sessions(directory=...) reads later.

We disable tools and cap each run at one turn to keep token usage minimal.

from claude_agent_sdk import ClaudeAgentOptions, ResultMessage, query
async def run_one_turn(prompt: str) -> str:
"""Run a single-turn conversation and return its session_id."""
opts = ClaudeAgentOptions(
model=MODEL,
cwd=DEMO_DIR,
max_turns=1,
allowed_tools=[], # text-only, no tool loop
setting_sources=[], # self-contained: don't load user/project settings
permission_mode="default",
)
session_id = None
async for msg in query(prompt=prompt, options=opts):
if isinstance(msg, ResultMessage):
session_id = msg.session_id
preview = (msg.result or "")[:80]
print(f"[{session_id[:8]}] {preview}...")
if session_id is None:
raise RuntimeError("No ResultMessage received; check API key and SDK version.")
return session_id

Three prompts, three sessions. In a real product these would be whatever your users asked the agent.

prompts = [
"Give me three name ideas for a CLI tool that manages git worktrees.",
"Explain the difference between a mutex and a semaphore in one paragraph.",
"Write a haiku about merge conflicts.",
]
demo_session_ids = []
for p in prompts:
sid = await run_one_turn(p)
demo_session_ids.append(sid)
print(f"\nCreated {len(demo_session_ids)} sessions.")
[54b0d2d8] Here are three name ideas for a git worktree management CLI tool:

1. **Roots** ...

[9bc70b72] A **mutex** (mutual exclusion lock) is a synchronization primitive that allows o...

[7146a49b] Merge conflicts arise
Both versions now fight for truth
Rebase fixes all...

Created 3 sessions.

Part 2: List and inspect sessions

Build the session list

list_sessions() scans the project's transcript directory and returns metadata for each session, sorted newest first. It reads file stats plus the head and tail of each transcript, so it stays fast even when the directory has hundreds of files. No subprocess is spawned and no API call is made.

Each SDKSessionInfo carries what you need to render a row in a picker: a display summary, last-modified timestamp, git branch, working directory, and any custom title or tag you've set.

from datetime import datetime
import pandas as pd
from claude_agent_sdk import SDKSessionInfo, list_sessions
sessions = list_sessions(directory=DEMO_DIR)
# Render as a table. In a real UI this would be your sidebar component.
rows = []
for s in sessions:
rows.append(
{
"id": s.session_id[:8],
"summary": (s.summary[:50] + "...") if len(s.summary) > 50 else s.summary,
"modified": datetime.fromtimestamp(s.last_modified / 1000).strftime("%H:%M:%S"),
"branch": s.git_branch or "-",
"tag": s.tag or "-",
}
)
pd.DataFrame(rows)
id                                            summary  modified  \
0  7146a49b               Write a haiku about merge conflicts.  16:50:58   
1  9bc70b72  Explain the difference between a mutex and a s...  16:50:54   
2  54b0d2d8  Give me three name ideas for a CLI tool that m...  16:50:52   

  branch tag  
0   main   -  
1   main   -  
2   main   -

For long histories, pass limit and offset to page through results. A session picker typically loads the first page, then fetches more as the user scrolls:

page_2 = list_sessions(directory=DEMO_DIR, limit=20, offset=20)

If your app already stored a session ID (say, in your own database alongside a user record) and you just need that one row, get_session_info() is cheaper than listing everything.

from claude_agent_sdk import get_session_info
info = get_session_info(demo_session_ids[0], directory=DEMO_DIR)
print(f"Session: {info.session_id}")
print(f"Summary: {info.summary}")
print(f"First prompt: {info.first_prompt}")
print(f"Created: {datetime.fromtimestamp(info.created_at / 1000)}")
print(f"Size: {info.file_size:,} bytes")
Session:      54b0d2d8-2cdc-45f6-9888-8951545c93c2
Summary:      Give me three name ideas for a CLI tool that manages git worktrees.
First prompt: Give me three name ideas for a CLI tool that manages git worktrees.
Created:      2026-10-21 16:50:47.943000
Size:         166,035 bytes

Read a session's messages

Once a user clicks a session in the sidebar, you load its conversation into the main view. get_session_messages() reconstructs the message chain from the transcript and returns user and assistant turns in order. Like the listing function, it's a pure file read: the agent doesn't need to be running.

Each SessionMessage has a type ("user" or "assistant"), a uuid, and a message dict in the same shape as the Anthropic Messages API (role, content).

from claude_agent_sdk import get_session_messages
messages = get_session_messages(demo_session_ids[0], directory=DEMO_DIR)
for m in messages:
role = m.type
# content is a list of blocks; pull out the text ones
text_parts = [
b.get("text", "")
for b in m.message.get("content", [])
if isinstance(b, dict) and b.get("type") == "text"
]
text = " ".join(text_parts).strip()
print(f"[{role:>9}] {text[:100]}")
[     user] 
[assistant] 
[assistant] Here are three name ideas for a git worktree management CLI tool:

1. **Roots** — Simple, memorable,

For long sessions, limit and offset let you load a window at a time. A chat view might load the last 50 messages on open, then fetch older pages as the user scrolls up. Offsets are applied in chronological order (oldest first), so page 0 is the start of the conversation.

Part 3: Organize with titles and tags

Rename a session

Auto-generated summaries are fine for a quick glance, but users often want to give a session a real name. rename_session() appends a title entry to the transcript; list_sessions() picks it up as custom_title on the next read.

Appends are cheap and idempotent: calling rename twice just means the newer title wins. No file rewrite happens.

from claude_agent_sdk import rename_session
rename_session(demo_session_ids[0], "Worktree CLI naming brainstorm", directory=DEMO_DIR)
rename_session(demo_session_ids[2], "Haiku corner", directory=DEMO_DIR)
# Verify the titles stuck
for s in list_sessions(directory=DEMO_DIR):
label = s.custom_title or "(auto)"
print(f"{s.session_id[:8]} custom_title={label!r} summary={s.summary[:40]!r}")
54b0d2d8  custom_title='Worktree CLI naming brainstorm'  summary='Worktree CLI naming brainstorm'
7146a49b  custom_title='Haiku corner'  summary='Haiku corner'
9bc70b72  custom_title='(auto)'  summary='Explain the difference between a mutex a'

Tag and filter

Tags are a single string attached to a session. Use them for whatever categorization your product needs: "archived", "needs-review", "favorite". Pass None to clear a tag.

A common pattern is soft-delete: instead of removing the transcript file, tag it "__hidden" and filter that out in your list view. The data stays recoverable.

from claude_agent_sdk import tag_session
# Mark two sessions as favorites, hide the other
tag_session(demo_session_ids[0], "favorite", directory=DEMO_DIR)
tag_session(demo_session_ids[2], "favorite", directory=DEMO_DIR)
tag_session(demo_session_ids[1], "__hidden", directory=DEMO_DIR)
def visible_sessions(directory: str, tag_filter: str | None = None) -> list[SDKSessionInfo]:
"""List sessions, hiding soft-deletes and optionally filtering by tag."""
results = []
for s in list_sessions(directory=directory):
if s.tag == "__hidden":
continue
if tag_filter is not None and s.tag != tag_filter:
continue
results.append(s)
return results
favorites = visible_sessions(DEMO_DIR, tag_filter="favorite")
print(f"Visible favorites: {len(favorites)}")
for s in favorites:
print(f" {s.session_id[:8]} [{s.tag}] {s.custom_title or s.summary}")
Visible favorites: 2
  54b0d2d8  [favorite]  Worktree CLI naming brainstorm
  7146a49b  [favorite]  Haiku corner

Tags are single values, not lists. If you need multiple axes (say, a status plus a category), encode them into one string like "review:urgent" and parse on read, or store richer state in your own database keyed on session_id.

Part 4: Fork and resume

Branch from an existing conversation

Forking copies a session's transcript into a new file with freshly remapped message IDs. The original stays untouched. This is the primitive behind "try a different approach" features: the user keeps their original thread and gets a new one to experiment in.

fork_session() writes the new file and returns its ID. It doesn't run the agent, so the fork sits on disk until you resume it with query().

from claude_agent_sdk import fork_session
source = demo_session_ids[0]
fork = fork_session(
source,
directory=DEMO_DIR,
title="Worktree CLI names (round 2)",
)
print(f"Source: {source}")
print(f"Fork: {fork.session_id}")
# The fork starts with the same message history as the source
source_msgs = get_session_messages(source, directory=DEMO_DIR)
fork_msgs = get_session_messages(fork.session_id, directory=DEMO_DIR)
print(f"Source has {len(source_msgs)} messages, fork has {len(fork_msgs)}")
Source: 54b0d2d8-2cdc-45f6-9888-8951545c93c2
Fork:   21100fd5-9fad-4f9f-bd06-7c430084e1b3
Source has 3 messages, fork has 3

To branch from a specific point rather than the full history, pass up_to_message_id. The fork will contain the source transcript up to and including that message. You can get message UUIDs from get_session_messages()[i].uuid.

Resume the fork into a live query

The fork is just a transcript file. To turn it back into a running conversation, hand its ID to ClaudeAgentOptions.resume. The agent loads the forked history and continues from there.

resume_opts = ClaudeAgentOptions(
model=MODEL,
cwd=DEMO_DIR,
max_turns=1,
allowed_tools=[],
setting_sources=[],
permission_mode="default",
resume=fork.session_id,
)
async for msg in query(
prompt="Those were okay. Give me three more names, but punnier.",
options=resume_opts,
):
if isinstance(msg, ResultMessage):
print(f"[fork {fork.session_id[:8]} resumed]")
print(msg.result)
[fork 21100fd5 resumed]
Here are three punnier names for a git worktree management CLI tool:

1. **Root Beer** — A play on the beverage and managing multiple "roots" of worktrees. Catchy and memorable: `root-beer checkout`, `root-beer list`.

2. **Rebase-ment** — A pun combining "rebase" (a git operation) with "basement" (a foundation/lower level). Perfect for a dev-audience that appreciates git puns: `rebase-ment add`, `rebase-ment clean`.

3. **Leaf It** — A wordplay on "leave it" and "leaf" (tree part). Lighthearted and punny: `leaf-it create`, `leaf-it switch`. Bonus: the repo could have a leaf emoji in the docs.

**My pick:** **Rebase-ment** — it's the cleverest for a developer audience, and it actually describes the tool's function (managing the base/foundation of your worktrees).

The original session is still sitting there unchanged. List again and you'll see both the source and the fork as separate rows with independent histories.

for s in list_sessions(directory=DEMO_DIR):
marker = "(fork)" if s.session_id == fork.session_id else " "
print(f"{marker} {s.session_id[:8]} {s.custom_title or s.summary[:50]}")
(fork) 21100fd5  Worktree CLI names (round 2)
       54b0d2d8  Worktree CLI naming brainstorm
       9bc70b72  Explain the difference between a mutex and a semap
       7146a49b  Haiku corner

Cleanup

delete_session() removes a transcript file. It's a hard delete, which is why the soft-delete tag pattern from Part 3 is usually the safer default for user-facing UIs.

Here we use it to tidy up everything the demo created.

from claude_agent_sdk import delete_session
# Clean up every session in the demo dir, including the fork
for s in list_sessions(directory=DEMO_DIR):
delete_session(s.session_id, directory=DEMO_DIR)
print(f"Deleted {s.session_id[:8]}")
remaining = list_sessions(directory=DEMO_DIR)
print(f"\n{len(remaining)} session(s) remaining.")
Deleted 21100fd5
Deleted 54b0d2d8
Deleted 9bc70b72
Deleted 7146a49b

0 session(s) remaining.

Recap

We built the core of a session browser against the Agent SDK's local transcript store:

  • Listing with list_sessions() gives you everything needed to render a sidebar, and it scales because it reads file stats and head/tail slices rather than parsing whole transcripts.
  • Reading with get_session_messages() loads a conversation back for display without spawning the agent.
  • Organizing with rename_session() and tag_session() appends metadata entries, so it's cheap and the most recent call wins.
  • Forking with fork_session() plus options.resume lets users branch a conversation and keep going without touching the original.

All of these are pure file operations on ~/.claude/projects/. They work whether or not the agent subprocess is running, and they see the same transcripts the Claude Code CLI writes.

Where to go next

  • Wire it to a UI. These functions are UI-agnostic; drop them behind a FastAPI route or an Electron IPC handler and you have the backend for a session sidebar.
  • Cross-host sessions. Transcripts live on the local disk. To share sessions across machines, sync the files or index session IDs and messages into your own store. See Manage sessions on disk for patterns.
  • TypeScript. The same API exists in @anthropic-ai/claude-agent-sdk with camelCase names (listSessions, forkSession, and so on). See the TypeScript SDK reference.
  • The bigger picture. Notebooks 00 through 03 cover building the agent itself. This notebook covers managing what it leaves behind.
Was this page helpful?