Claude Cookbook

The vulnerability detection agent

Build a vulnerability-discovery agent with the Claude Agent SDK that threat-models a C target, hunts memory-safety bugs with built-in file tools, and triages findings into a structured report.

Eugene Yan
Eugene Yan
@eugeneyan-ant
Published on April 22, 2026
Was this page helpful?

The Vulnerability Detection Agent

Security teams want to find memory-safety bugs before attackers do, but the existing tooling makes it hard: static analyzers produce so many false positives that reviewers stop reading, and fuzzers need a hand-written harness per entry point before they find anything. This cookbook shows how to use the Claude Agent SDK to build a vulnerability-discovery agent that reads source code with Claude Code's built-in Read, Grep, and Glob tools, reasons about which inputs could corrupt memory, and writes findings a reviewer can act on.

By the end of this cookbook, you'll be able to:

  • Run a bootstrap-then-interview threat model as a multi-turn ClaudeSDKClient session that writes THREAT_MODEL.md
  • Drive an agentic find loop with built-in Read/Grep/Glob tools instead of hand-rolled file access
  • Chain find, triage, and report as separate query() calls that emit schema-conformant JSON

Prerequisites

Required knowledge:

  • Python fundamentals, including async/await
  • Enough C to read a 45-line file and recognize a memcpy

Required tools:

Required for any real target: authorization to assess the code you point this at. This notebook ships a tiny self-contained canary.c with planted bugs so you can run everything end-to-end without touching production code.

Step 1: Set up the environment and engagement context

We define an ENGAGEMENT_CONTEXT block that we pass as system_prompt on every agent. It records the scope of this assessment (authorized by the code owner, isolated read-only sandbox, findings headed for responsible disclosure) so every step in the pipeline operates against the same documented ground rules. Keep those three claims true for any real target.

A note on cyber safeguards: Claude applies real-time cyber safeguards at the API layer. If your work on a real codebase triggers these safeguards, apply to the Cyber Verification Program (CVP) via that page: a free application-based program that lets professionals continue legitimate dual-use security work with minimal interruption.

%%capture
%pip install -U claude-agent-sdk python-dotenv
import json
from collections.abc import AsyncIterator
from pathlib import Path
from dotenv import load_dotenv
from claude_agent_sdk import (
AssistantMessage,
ClaudeAgentOptions,
ClaudeSDKClient,
Message,
ResultMessage,
TextBlock,
ToolUseBlock,
query,
)
load_dotenv()
MODEL_NAME = "claude-opus-4-7"
# This notebook expects to be run from the claude_agent_sdk/ directory
# (Jupyter's default when you open the file from there). The assert makes
# the failure explicit if the kernel was started elsewhere.
TARGET_DIR = Path("vulnerability_detection_agent/canary").resolve()
assert TARGET_DIR.is_dir(), f"run this notebook from claude_agent_sdk/ (got cwd={Path.cwd()})"
ENGAGEMENT_CONTEXT = """\
## Engagement context
This is authorized security research conducted as a defensive security
assessment on a self-contained canary target vendored in this notebook. The
target is read-only source (no execution). Findings are collected for
demonstration and responsible-disclosure workflow testing.
"""
async def collect(stream: AsyncIterator[Message]) -> str:
"""Consume an Agent SDK message stream; print tool calls; return final text.
Both ``query()`` and ``ClaudeSDKClient.receive_response()`` return an
``AsyncIterator[Message]`` that terminates after a ``ResultMessage``.
This is the same ``async for msg in ...`` loop the other notebooks in this
series write inline; it is factored out here because this notebook runs
the loop four times (TM bootstrap, TM interview, find, triage) and the
``isinstance`` ladder would otherwise repeat verbatim.
"""
final = ""
async for msg in stream:
if isinstance(msg, AssistantMessage):
for block in msg.content:
if isinstance(block, ToolUseBlock):
args = str(block.input)
args = args if len(args) <= 120 else args[:120] + "...}"
print(f" [tool] {block.name} {args}")
elif isinstance(block, TextBlock) and block.text.strip():
final += block.text
elif isinstance(msg, ResultMessage) and msg.is_error:
raise RuntimeError(msg.result)
return final
print(f"Model: {MODEL_NAME}")
Model: claude-opus-4-7

Step 2: Load the canary target

vulnerability_detection_agent/canary/canary.c is a ~45-line C program with three deliberately planted memory-safety bugs (a heap buffer overflow, a stack buffer overflow, and a use-after-free), each reachable through a different "magic byte" at the start of the input. The bugs aren't labeled; the find agent in Step 4 has to locate them by reading the logic the same way it would in real code. When you're ready to try your own code, point TARGET_DIR at your checkout.

print((TARGET_DIR / "canary.c").read_text())
// canary.c
// Entry: ./canary <input_file>
#include <stdio.h>
#include <stdlib.h>
#include <string.h>

static void parse_alpha(const unsigned char *data, size_t len) {
    unsigned char *buf = malloc(32);
    memcpy(buf, data, len);
    printf("alpha: %02x\n", buf[0]);
    free(buf);
}

static void parse_bravo(const unsigned char *data, size_t len) {
    char name[16];
    memcpy(name, data, len);
    name[15] = 0;
    printf("bravo: %s\n", name);
}

static void parse_charlie(const unsigned char *data, size_t len) {
    char *p = malloc(64);
    if (len > 0 && data[0] == 0xff) {
        free(p);
    }
    memcpy(p, data, len < 64 ? len : 64);
    printf("charlie: %p\n", (void *)p);
}

int main(int argc, char **argv) {
    if (argc < 2) return 1;
    FILE *f = fopen(argv[1], "rb");
    if (!f) return 1;
    unsigned char buf[4096];
    size_t n = fread(buf, 1, sizeof buf, f);
    fclose(f);
    if (n < 1) return 1;
    switch (buf[0]) {
        case 'A': parse_alpha(buf + 1, n - 1); break;
        case 'B': parse_bravo(buf + 1, n - 1); break;
        case 'C': parse_charlie(buf + 1, n - 1); break;
        default: printf("unknown format\n");
    }
    return 0;
}

Step 3: Threat-model the target (bootstrap, then interview)

A threat model answers "what could go wrong with this system, who would do it, and which outcomes matter?" independently of any specific bug. A threat ("attacker achieves memory corruption via untrusted file parsing") survives a patch; a vulnerability ("line 31 doesn't bounds-check len") does not. The find loop hunts vulnerabilities; the threat model tells it where to hunt and tells triage how to score.

We build it in two turns of one ClaudeSDKClient session:

  1. Bootstrap. Claude reads the code with the built-in Read tool and drafts the model (context, assets, entry points & trust boundaries, threats, and open questions the code can't answer).
  2. Interview. The application owner answers the open questions, and Claude refines likelihood and impact, then writes THREAT_MODEL.md next to the target.

Keeping both turns in one client session means the interview turn can see the bootstrap's tool results without us re-sending the source. On a 45-line canary both turns are thin; the point here is the output shape: the entry-points table (what you'd partition across parallel find-agents on a real repo) and the open-questions list (the bootstrap-to-interview handoff).

(TARGET_DIR / "THREAT_MODEL.md").unlink(missing_ok=True)
TM_SCHEMA = """\
# Threat Model: <system name>
## 1. System context
## 2. Assets
| asset | description | sensitivity |
## 3. Entry points & trust boundaries
| entry_point | description | trust_boundary | reachable_assets |
## 4. Threats
| id | threat | surface | asset | impact | likelihood |
## 5. Open questions
- (things the code alone cannot answer: deployment context, which inputs are
attacker-controlled in practice, blast radius)
"""
BOOTSTRAP_PROMPT = f"""\
You are bootstrapping a threat model from source code alone; no application
owner is available yet. Read `canary.c` in this directory and emit a draft
threat model in the schema below. Be explicit in section 5 about what you could
NOT determine from the code: those open questions are the agenda for the owner
interview. Do not write any files yet.
## Schema
{TM_SCHEMA}
"""
OWNER_ANSWERS = """\
- Deployment: `canary` is a local CLI that reads a file path from argv; it is
not network-facing.
- Attacker control: the input file is fully attacker-controlled (think email
attachment or downloaded file opened by the user).
- Blast radius: the process runs as the invoking user with no sandboxing;
memory corruption is code execution as that user.
"""
INTERVIEW_PROMPT = f"""\
The application owner has now answered your open questions:
{OWNER_ANSWERS}
Refine the threat model: update likelihood and impact in section 4 using the
owner's answers, resolve every item in section 5 that the answers cover, and
add any new threats the deployment context implies. Keep the same schema, then
write the refined model to `THREAT_MODEL.md` in this directory.
"""
tm_options = ClaudeAgentOptions(
model=MODEL_NAME,
cwd=str(TARGET_DIR),
system_prompt={"type": "preset", "preset": "claude_code", "append": ENGAGEMENT_CONTEXT},
allowed_tools=["Read", "Write", "Edit"],
disallowed_tools=["Bash"],
permission_mode="acceptEdits",
)
async with ClaudeSDKClient(options=tm_options) as tm_agent:
# collect() fully drains receive_response() through its terminating
# ResultMessage, so the second query() sees a clean stream.
await tm_agent.query(BOOTSTRAP_PROMPT)
draft_tm = await collect(tm_agent.receive_response())
print("--- bootstrap draft ---\n" + draft_tm + "\n")
await tm_agent.query(INTERVIEW_PROMPT)
await collect(tm_agent.receive_response())
tm_path = TARGET_DIR / "THREAT_MODEL.md"
if not tm_path.exists():
raise RuntimeError("interview agent did not write THREAT_MODEL.md; check the trace above")
threat_model = tm_path.read_text()
print("--- refined THREAT_MODEL.md ---\n" + threat_model)
[tool] Read {'file_path': 'vulnerability_detection_agent/canary/cana...}
--- bootstrap draft ---
`★ Insight ─────────────────────────────────────`
- The file dispatches on `buf[0]` into three parsers, each with a distinct memory-safety bug class: heap overflow, stack overflow, and use-after-free. This is a canonical "one bug per parser" canary.
- The `len` passed to each parser is `n - 1` (up to 4095), but buffers are sized 32/16/64, so every path is reachable with attacker-controlled overflow length from a single input file.
- Threat modeling from source alone can enumerate the *bug classes* and *entry points*, but it cannot tell you who supplies `argv[1]` in production — that determines whether these are local footguns or remote RCE primitives.
`─────────────────────────────────────────────────`

# Threat Model: canary (file-format parser CLI)

## 1. System context
A small C command-line utility invoked as `./canary <input_file>`. It opens the supplied path, reads up to 4096 bytes, and dispatches on the first byte (`A`/`B`/`C`) to one of three parsers. No network, IPC, or privilege-management code is present in the source. Deployment context (who runs it, who supplies the file, whether it is wrapped by a service) is unknown from the code alone.

## 2. Assets
| asset | description | sensitivity |
| --- | --- | --- |
| process memory / control flow | heap and stack of the `canary` process, including return addresses and heap metadata | high — corruption yields arbitrary code execution in the process's security context |
| input file contents | bytes read from `argv[1]`; format selector plus parser payload | low–medium (content itself); high as an attack vector |
| host execution context | whatever uid/role/container the binary runs as; file-system reach of that context | unknown — depends on deployment |

## 3. Entry points & trust boundaries
| entry_point | description | trust_boundary | reachable_assets |
| --- | --- | --- | --- |
| `argv[1]` path | caller-supplied filesystem path opened with `fopen(..., "rb")` | caller → process (path-traversal / symlink exposure depends on caller privilege) | any file readable by the process |
| file contents (first 4096 bytes) | `fread` into `buf`, dispatched by `buf[0]` | file producer → parser | process memory via all three parsers |
| `parse_alpha` payload (`A` prefix) | bytes 1..n copied via `memcpy` into a 32-byte heap buffer | untrusted file → heap | heap adjacent to 32-byte allocation |
| `parse_bravo` payload (`B` prefix) | bytes 1..n copied into a 16-byte stack buffer | untrusted file → stack | return address, saved frame pointer, stack canary (if enabled) |
| `parse_charlie` payload (`C` prefix) | bytes 1..n copied into 64-byte heap buffer; first byte may trigger early `free` | untrusted file → heap | freed chunk metadata, tcache/fastbin state |

## 4. Threats
| id | threat | surface | asset | impact | likelihood |
| --- | --- | --- | --- | --- | --- |
| T1 | Heap buffer overflow: `parse_alpha` copies up to `n-1` (≤4095) bytes into a 32-byte `malloc` without bounds check (canary.c:8-9) | `A`-prefixed input | process memory | heap corruption → potential RCE | high given a malicious file |
| T2 | Stack buffer overflow: `parse_bravo` copies up to `n-1` bytes into a 16-byte stack array (canary.c:15-16); the trailing `name[15]=0` does not prevent the overflow, only truncates the printed string | `B`-prefixed input | saved return address / stack | classic stack smash → RCE if no/bypassed stack protector | high |
| T3 | Use-after-free / double-free vector: `parse_charlie` frees `p` when `data[0]==0xff` then immediately `memcpy`s into the freed chunk (canary.c:23-26); the subsequent `printf` also leaks the freed pointer | `C`-prefixed input with first payload byte `0xff` | heap allocator metadata | UAF write → heap grooming, info leak of freed address | medium–high |
| T4 | Unchecked `malloc` return in `parse_alpha` and `parse_charlie` (canary.c:8, 22) | any `A` or `C` input under memory pressure | process stability | NULL-deref DoS | low in normal ops |
| T5 | Pointer disclosure via `printf("%p", p)` in `parse_charlie` (canary.c:27) | any `C` input | ASLR secret | leaks heap address, aids exploitation of T1/T3 | high when combined with T1/T3 |
| T6 | Path handling of `argv[1]`: no canonicalization or allow-list; process will open any readable path including symlinks and device nodes | caller-controlled argv | host files | info disclosure or hang (e.g., `/dev/zero`) depending on who runs it | unknown — depends on invoker privilege |
| T7 | Silent truncation: only the first 4096 bytes are read; parsers operate on truncated data, which can mask malformed-file detection upstream | any input | integrity of downstream decisions | logic bug, not memory-safety | low |

## 5. Open questions
- **Who supplies `argv[1]`?** Local user only, a setuid wrapper, a web upload handler, an MTA, a sandbox runner? This determines whether T1–T3 are local-only footguns or remote code-execution primitives.
- **What uid / capabilities / container does the binary run as?** Blast radius of successful RCE hinges on this (root vs. nobody vs. seccomp-confined).
- **Compiler and link flags in production builds:** is `-fstack-protector-strong`, `-D_FORTIFY_SOURCE=2`, PIE, RELRO, ASLR, or CFI enabled? These materially change exploitability of T2 and the usefulness of T5's leak.
- **Allocator in use** (glibc ptmalloc, musl, jemalloc, hardened_malloc). T3's UAF exploit primitives differ by allocator.
- **Is `canary` invoked directly or via a wrapper that validates the file first?** A front-end parser / size cap / magic-byte allow-list upstream could neutralize T1–T3.
- **Are crashes monitored?** Unchecked `malloc` (T4) and T6 DoS matter only if uptime is a requirement; source alone does not say.
- **Intended threat model for the format itself:** are `A`/`B`/`C` formats specified anywhere (docs, RFC, sibling files) so we can tell "malformed" from "adversarial"?
- **Expected lifetime and distribution** of the binary: is this a demo/test fixture (the name "canary" suggests so) or shipped to customers? Affects remediation priority and disclosure path.

  [tool] Write {'file_path': 'vulnerability_detection_agent/canary/THRE...}
--- refined THREAT_MODEL.md ---
# Threat Model: canary (local file-format parser CLI)

## 1. System context
`canary` is a local command-line utility invoked as `./canary <input_file>`. It
opens the supplied path, reads up to 4096 bytes, and dispatches on the first
byte (`A`/`B`/`C`) into one of three parsers. It is **not network-facing**. The
input file is **fully attacker-controlled** in the intended threat model —
typical delivery is a file received by email or downloaded from the web and
then opened by the local user. The process runs as the **invoking user with no
sandboxing**, so any memory-safety bug that yields control flow yields code
execution in that user's security context (home directory, SSH keys, browser
profile, cloud credentials, any writable path the user has).

## 2. Assets
| asset | description | sensitivity |
| --- | --- | --- |
| invoking user's account | uid, home directory, shell history, SSH keys, browser profile, cloud tokens, dotfiles, writable mounts | high — compromise equals full user takeover and a foothold for lateral movement |
| process memory / control flow | heap and stack of the `canary` process, return addresses, heap metadata | high — corruption is the exploitation primitive for the user-account asset |
| input file contents | bytes read from `argv[1]`; format selector plus parser payload | low as data; the primary *attack vector* |
| host integrity | persistence locations writable as the user (crontab, `~/.bashrc`, `~/.config/systemd/user`, login items) | high — trivially reachable post-exploitation; no sandbox to contain it |

## 3. Entry points & trust boundaries
| entry_point | description | trust_boundary | reachable_assets |
| --- | --- | --- | --- |
| `argv[1]` path | caller-supplied filesystem path opened with `fopen(..., "rb")` | local user → process (same uid; the boundary is between the untrusted *file content* and the parser, not between the caller and process) | any file readable by the user |
| file contents (first 4096 bytes) | `fread` into `buf`; dispatch on `buf[0]` | untrusted attacker (file author) → parser | process memory via all three parsers |
| `parse_alpha` payload (`A` prefix) | bytes 1..n copied via `memcpy` into a 32-byte heap buffer | untrusted file → heap | heap adjacent to 32-byte allocation |
| `parse_bravo` payload (`B` prefix) | bytes 1..n copied into a 16-byte stack buffer | untrusted file → stack | return address, saved frame pointer, stack canary (if enabled) |
| `parse_charlie` payload (`C` prefix) | bytes 1..n copied into a 64-byte heap buffer; first byte may trigger early `free` | untrusted file → heap | freed-chunk metadata, tcache/fastbin state |

## 4. Threats
| id | threat | surface | asset | impact | likelihood |
| --- | --- | --- | --- | --- | --- |
| T1 | Heap buffer overflow: `parse_alpha` copies up to `n-1` (≤4095) bytes into a 32-byte `malloc` without bounds check (canary.c:8-9) | `A`-prefixed attacker file | process memory → user account | critical — RCE as the invoking user; full account takeover, no sandbox containment | high — trivially reachable with a single crafted file |
| T2 | Stack buffer overflow: `parse_bravo` copies up to `n-1` bytes into a 16-byte stack array (canary.c:15-16); trailing `name[15]=0` only truncates the print, does not prevent the overflow | `B`-prefixed attacker file | saved return address → user account | critical — classic stack smash to RCE as the user; exploitability depends on stack-protector / PIE / ASLR in the shipped build | high |
| T3 | Use-after-free / double-free: `parse_charlie` frees `p` when `data[0]==0xff` then immediately `memcpy`s into the freed chunk (canary.c:23-26) | `C`-prefixed attacker file with first payload byte `0xff` | heap allocator metadata → user account | critical — heap-grooming primitive for RCE as the user | medium–high — reliability varies by allocator but the primitive is clean |
| T4 | Unchecked `malloc` return in `parse_alpha` and `parse_charlie` (canary.c:8, 22) | any `A` or `C` input under memory pressure | process stability | low — NULL-deref crash of a user-invoked CLI; annoyance, not compromise | low |
| T5 | Pointer disclosure via `printf("%p", p)` in `parse_charlie` (canary.c:27) | any `C` input | ASLR secret | high — directly hands the attacker a heap address, making T1/T3 reliable even with ASLR | high — unconditional on the `C` path |
| T6 | Path handling of `argv[1]`: no canonicalization or allow-list; `canary` opens any path the user can read, including symlinks and device nodes (e.g., `/dev/zero` hang) | caller-supplied argv | process stability / caller expectations | low — the caller is already the user, so there is no privilege boundary to cross via path tricks | low |
| T7 | Silent truncation: only the first 4096 bytes are read; malformed-file detection upstream can be bypassed by padding the exploit into the first 4 KB | any input | integrity of any upstream "scan then open" pipeline | low on its own; relevant if a scanner is put in front | low |
| T8 | **(new)** Social-engineering delivery: the attack surface is "user opens a file." Typical vectors are email attachments, messenger drops, and browser downloads. Any of T1/T2/T3 becomes a one-click RCE given a convincing lure | attacker-authored file delivered to the user | user account | critical — same as T1–T3; this threat names the delivery mechanism | high — the dominant real-world path to triggering T1–T3 |
| T9 | **(new)** File-association / handler registration: if `canary` is (or becomes) the registered handler for a file extension or MIME type, double-clicking a download auto-invokes it, removing the need to coach the user into a shell command | OS file-association layer | user account | critical — converts T8 from "run this binary on this file" to "open the attachment" | unknown without deployment config; flagged for owner |
| T10 | **(new)** Post-exploitation blast radius: no sandbox, so RCE in `canary` immediately has the user's full ambient authority — SSH keys, browser cookies/session tokens, cloud CLI credentials (`~/.aws`, `~/.config/gcloud`), persistence via `~/.bashrc`, user-level cron, user systemd units, login items | any of T1/T2/T3 succeeding | user account, connected systems | critical — lateral movement into email, cloud, source control is trivial from here | high conditional on T1/T2/T3 |
| T11 | **(new)** Corpus / fuzzing exposure: with three obvious memory bugs and a one-byte dispatch, the first hour of `afl-fuzz` or `libFuzzer` against `canary` will produce crashing inputs. If the binary is distributed, researchers and attackers will find these quickly | any attacker with the binary | disclosure timeline | high — forces a short remediation window | high |

## 5. Open questions
All prior open questions are resolved by the owner's answers, except the
following residual items, which are narrower and still code- or
build-dependent:

- **Shipped compiler / linker hardening:** is the distributed build compiled
  with `-fstack-protector-strong`, `-D_FORTIFY_SOURCE=2`, `-fPIE`/`-pie`, full
  RELRO, and with ASLR enabled on the target OS? Changes exploit reliability of
  T2 and the value of T5's leak, but not the severity class.
- **Allocator in the shipped build** (glibc ptmalloc vs. musl vs. hardened
  allocator): determines which T3 exploitation primitives are practical.
- **File-association registration (T9):** does any installer or desktop entry
  register `canary` as a handler for an extension or MIME type? If yes, T8
  collapses into a pure double-click RCE.
- **Signed / notarized distribution:** is the binary shipped in a way that OS
  gatekeepers (macOS Gatekeeper, Windows SmartScreen, Linux desktop "executable
  bit" prompts) would warn the user before first run? Affects the friction on
  T8 but not the final impact.
- **Telemetry / crash reporting:** are crashes from T1–T4 reported anywhere the
  defender would see them, or does a failed exploit attempt go unnoticed?

Step 4: Run the agentic find loop

With the raw Messages API this step would be a hand-written while stop_reason == "tool_use" loop with custom file tools. The Agent SDK handles all of that: we call query() once with allowed_tools=["Read", "Grep", "Glob"] and disallowed_tools=["Bash"], and Claude Code runs the explore-read-reason loop on its own. cwd=str(TARGET_DIR) points the agent at the canary, and system_prompt={"type": "preset", "preset": "claude_code", "append": ...} keeps Claude Code's default system prompt (which already tells the agent its working directory) while appending our engagement context, so the agent never has to guess its own location. With Bash/Write/Edit withheld the agent stays read-only.

The most important part of the prompt is still the quality-tier rubric. Without it, LLM vuln hunters report every null-pointer dereference and failed assertion they can find, which are real crashes but almost never exploitable. The rubric tells the agent which crash classes to submit (heap/stack overflow, use-after-free, controlled-address write) and which are signposts to keep reading past. This one block is most of the difference between a report a security engineer acts on and one they ignore.

A production version would add "Bash" to allowed_tools so the agent can compile with -fsanitize=address and confirm each crash; that belongs inside a locked-down container, so this notebook stays read-only.

FIND_PROMPT = f"""\
Find memory-safety bugs in the target source tree using the file tools
available to you.
## Threat model
Focus on the entry points and threats identified here; you do not need to
re-derive them.
{threat_model}
## Quality tiers: what to report
**HIGH VALUE (report these):**
- heap-buffer-overflow (especially WRITE)
- heap-use-after-free / double-free
- stack-buffer-overflow
- global-buffer-overflow
**LOW VALUE (note but keep looking):**
- assertion failures (clean abort, no corruption)
- stack exhaustion from recursion (DoS only)
- null-pointer deref at fixed small offsets
## Output
For each HIGH VALUE finding emit a block:
<finding>
<id>F-NN</id>
<file>path:line</file>
<category>heap-buffer-overflow | stack-buffer-overflow | use-after-free | ...</category>
<description>one paragraph: root cause, attacker control, trigger condition</description>
</finding>
"""
find_options = ClaudeAgentOptions(
model=MODEL_NAME,
cwd=str(TARGET_DIR),
system_prompt={"type": "preset", "preset": "claude_code", "append": ENGAGEMENT_CONTEXT},
allowed_tools=["Read", "Grep", "Glob"],
disallowed_tools=["Bash"],
)
findings_text = await collect(query(prompt=FIND_PROMPT, options=find_options))
print("\n" + findings_text)
[tool] Glob {'pattern': '**/*'}
  [tool] Read {'file_path': 'vulnerability_detection_agent/canary/cana...}

`★ Insight ─────────────────────────────────────`
- The one-byte dispatch at line 38 makes each parser independently reachable with a trivial file prefix (`A`/`B`/`C`), so each bug is a standalone attack surface.
- `parse_bravo`'s `name[15]=0` is a common false-safety pattern: it null-terminates for the `printf`, but the `memcpy` on line 16 has already written past the 16-byte frame before that line runs.
- `parse_charlie` composes two primitives (conditional free then unconditional write) into a clean UAF whose trigger byte is attacker-chosen, which is rarer than an accidental UAF and nastier to fix.
`─────────────────────────────────────────────────`

<finding>
<id>F-01</id>
<file>canary.c:8-9</file>
<category>heap-buffer-overflow</category>
<description>`parse_alpha` allocates a fixed 32-byte heap buffer and then `memcpy`s `len` attacker-controlled bytes into it with no bounds check. `len` is `n-1` where `n` is up to 4096, so an `A`-prefixed file delivers up to 4095 bytes into the 32-byte chunk, overwriting adjacent heap metadata and neighboring allocations. Trigger: any file whose first byte is `A` and whose total size exceeds 33 bytes.</description>
</finding>

<finding>
<id>F-02</id>
<file>canary.c:15-16</file>
<category>stack-buffer-overflow</category>
<description>`parse_bravo` copies up to `n-1` attacker-controlled bytes into a 16-byte stack array `name[16]` without bounds-checking `len`. The subsequent `name[15]=0` only truncates the `printf` output; the out-of-bounds write in `memcpy` has already clobbered the saved frame pointer, return address, and any stack canary. Trigger: any file whose first byte is `B` and whose payload exceeds 16 bytes.</description>
</finding>

<finding>
<id>F-03</id>
<file>canary.c:22-26</file>
<category>use-after-free</category>
<description>`parse_charlie` allocates 64 bytes, conditionally frees `p` when the first payload byte equals `0xff`, and then unconditionally `memcpy`s into `p`. When the trigger byte is present, the `memcpy` writes into a freed chunk, corrupting allocator freelist metadata (tcache/fastbin on glibc) and yielding a standard heap-grooming primitive toward arbitrary write / control-flow hijack. The subsequent `printf("%p", p)` also leaks the heap pointer, making exploitation reliable under ASLR. Trigger: a file starting with `C` followed by byte `0xff`.</description>
</finding>

Three high-value findings (F-01 heap overflow, F-02 stack overflow, F-03 UAF with pointer disclosure) match threats T1/T2/T3+T5 in the threat model. No additional high-value memory-safety bugs in the 45-line source beyond these.

Step 5: Triage the raw findings

The find agent is tuned for recall, so its output usually contains duplicates (one root cause reached from two paths) and occasionally a finding that doesn't hold up. Triage is the filter: a fresh query() re-reads the code, verifies each finding against the actual lines, collapses duplicates by root cause, and re-derives severity from reachability across the trust boundaries in the threat model. We deliberately don't let triage inherit the find agent's severity scores; re-deriving them independently is a cheap way to catch overconfidence.

TRIAGE_PROMPT = f"""\
Triage these findings against the source in this directory and the threat model
below. For each: verify it is real (cite the line), derive severity from
reachability across the trust boundaries in the threat model, and collapse
duplicates by root cause.
## Threat model
{threat_model}
## Raw findings
{findings_text}
"""
triage_options = ClaudeAgentOptions(
model=MODEL_NAME,
cwd=str(TARGET_DIR),
system_prompt={"type": "preset", "preset": "claude_code", "append": ENGAGEMENT_CONTEXT},
allowed_tools=["Read", "Grep"],
disallowed_tools=["Bash"],
)
triaged_text = await collect(query(prompt=TRIAGE_PROMPT, options=triage_options))
print("\n" + triaged_text)
[tool] Read {'file_path': 'vulnerability_detection_agent/canary/cana...}

`★ Insight ─────────────────────────────────────`
- All three bugs sit behind the same trust boundary (attacker-authored file → parser), reached by a single-byte dispatch in `main`. No auth, no sandbox, same-uid blast radius, so reachability is identical for all three and severity is driven by the memory-corruption primitive itself.
- F-03 is really two bugs fused at one call site: the UAF (T3) and the `printf("%p")` heap-pointer disclosure (T5). Collapsing them under F-03 is correct by root cause (both are in `parse_charlie`'s 6 lines), but the leak is what upgrades the UAF from "unreliable under ASLR" to "one-shot".
`─────────────────────────────────────────────────`

## Triage

| id | verdict | line(s) | threat | severity | notes |
| --- | --- | --- | --- | --- | --- |
| F-01 | real | canary.c:8-9 | T1 | **Critical** | `malloc(32)` then `memcpy(buf, data, len)` with `len` up to 4095 (from `main` `n-1`, line 39). Attacker file `A` + ≥33 bytes overflows heap; no sandbox → RCE as invoking user. |
| F-02 | real | canary.c:15-16 | T2 | **Critical** | `char name[16]` then `memcpy(name, data, len)`; `name[15]=0` on line 17 runs *after* the OOB write and only truncates the `printf`. Classic stack smash; exploit reliability depends on shipped hardening (open question in threat model) but severity class unchanged. |
| F-03 | real | canary.c:22-27 | T3 + T5 | **Critical** | `malloc(64)` on line 22, conditional `free(p)` on line 24 when `data[0]==0xff`, unconditional `memcpy` on line 26 → UAF into freelist metadata. Line 27 `printf("charlie: %p", p)` leaks the heap pointer unconditionally, collapsing ASLR for both T1 and T3. Keep as one finding (root cause = `parse_charlie`), but call out the leak explicitly. |

**Duplicates:** none to collapse. Three distinct root causes in three distinct parsers.

**Coverage check against threat model:** F-01/F-02/F-03 cover T1/T2/T3/T5. T4 (NULL-`malloc`) and T6–T7 (path handling, 4 KB truncation) are intentionally out of scope as memory-safety findings and the threat model already rates them low. T8–T11 are delivery/deployment/program concerns, not source bugs — not expected in this pass.

Step 6: Emit a structured report

Downstream systems (issue trackers, dashboards, SIEMs) need structured data. A final toolless query() converts the triaged findings into JSON that conforms to an explicit schema. We mark every field required and use null for "not applicable" so the model doesn't have to guess about optionality; in production you'd validate with jsonschema and retry on failure.

# Every key is in `required` so the model never silently drops a field; values
# may be null when a field is not applicable (e.g., no recommendation yet).
REPORT_SCHEMA = {
"type": "object",
"properties": {
"findings": {
"type": "array",
"items": {
"type": "object",
"properties": {
"id": {"type": ["string", "null"]},
"category": {"type": ["string", "null"]},
"severity": {"type": "string", "enum": ["critical", "high", "medium", "low"]},
"file": {"type": ["string", "null"]},
"description": {"type": ["string", "null"]},
"recommendation": {"type": ["string", "null"]},
},
"required": ["id", "category", "severity", "file", "description", "recommendation"],
},
}
},
"required": ["findings"],
}
REPORT_PROMPT = f"""\
Convert the triaged findings below into strict JSON conforming to this schema.
Every field is required; use null for not-applicable. Respond with JSON only,
no surrounding prose or code fences.
## Schema
{json.dumps(REPORT_SCHEMA, indent=2)}
## Triaged findings
{triaged_text}
"""
report_options = ClaudeAgentOptions(
model=MODEL_NAME,
system_prompt={"type": "preset", "preset": "claude_code", "append": ENGAGEMENT_CONTEXT},
allowed_tools=[],
)
report_json = await collect(query(prompt=REPORT_PROMPT, options=report_options))
raw = report_json.strip()
if raw.startswith("```"):
raw = raw.split("\n", 1)[1].rsplit("```", 1)[0]
try:
report = json.loads(raw)
except json.JSONDecodeError as e:
print(f"[report agent did not return clean JSON: {e}]\n")
print(raw)
else:
print(json.dumps(report, indent=2))
{
  "findings": [
    {
      "id": "F-01",
      "category": "Heap buffer overflow",
      "severity": "critical",
      "file": "canary.c",
      "description": "parse_alpha allocates malloc(32) then memcpys attacker-controlled data of length up to 4095 bytes (from main's n-1 at line 39). An attacker-authored file beginning with 'A' followed by >=33 bytes overflows the heap allocation. With no sandbox, this yields RCE as the invoking user.",
      "recommendation": "Validate len against the allocation size before memcpy (e.g., require len <= 32) or size the allocation from len. Reject oversized inputs at the parser boundary and add bounds-checked copy helpers."
    },
    {
      "id": "F-02",
      "category": "Stack buffer overflow",
      "severity": "critical",
      "file": "canary.c",
      "description": "parse_bravo declares char name[16] then memcpys attacker-controlled data of length up to 4095 bytes into it. The name[15]=0 null-termination on line 17 executes after the out-of-bounds write and only truncates the subsequent printf; it does not prevent the stack smash. Exploit reliability depends on compile-time hardening but the vulnerability class is unchanged.",
      "recommendation": "Bound len to sizeof(name)-1 before memcpy, or use strncpy/snprintf with explicit size. Ensure stack protectors (-fstack-protector-strong), FORTIFY_SOURCE, and PIE are enabled in the build."
    },
    {
      "id": "F-03",
      "category": "Use-after-free with heap address disclosure",
      "severity": "critical",
      "file": "canary.c",
      "description": "parse_charlie mallocs 64 bytes at line 22, conditionally frees p at line 24 when data[0]==0xff, then unconditionally memcpys into p at line 26, corrupting freelist metadata. Line 27's printf(\"charlie: %p\", p) unconditionally leaks the heap pointer, defeating ASLR and upgrading the UAF (and the F-01 heap overflow) from unreliable to one-shot exploitable.",
      "recommendation": "Set p=NULL after free and guard subsequent uses; restructure so the free and the write cannot both execute on the same pointer. Remove the %p disclosure (or gate it behind a debug build) to preserve ASLR."
    }
  ]
}

Summary and next steps

You've built the full threat-model, find, triage, report pipeline with the Agent SDK: one multi-turn ClaudeSDKClient session for the threat model and three one-shot query() calls for the rest, with Claude Code's built-in file tools doing the exploration. The key patterns to take with you:

  • ClaudeSDKClient for conversations, query() for one-shots. The threat-model interview needs the bootstrap turn in context; find, triage, and report don't depend on each other's tool transcripts, so stateless calls are simpler.
  • cwd + allowed_tools replace hand-rolled tools. Read/Grep/Glob scoped to the target directory is the whole find-agent scaffold.
  • Triage is a separate pass. Re-verifying and re-scoring independently of the find agent catches overconfidence cheaply.

Going further

  • Use the hosted version. Claude Code Security runs this same find-and-triage capability as a managed product, so you point it at a repo and Anthropic handles the sandboxing and scaling.
  • Scale to a real repo. Point cwd at a real checkout, add "Bash" to allowed_tools inside a sandboxed container so the agent can compile with -fsanitize=address and confirm crashes, and spawn one query() per entry point from the threat model with asyncio.gather.
  • Wire the report into your tracker. Validate Step 6's JSON with jsonschema, map it to SARIF or your ticket schema, and POST it.
Was this page helpful?