Claude Cookbook

Hosting your agent

Deploy the research agent from notebook 00 through three tiers of operational maturity (Docker, Modal, Kubernetes) with the same container image and HTTP interface at every tier.

Kevin Tang
Kevin Tang
@kevintang513
Anav Sharma
Anav Sharma
@anav-ant
Published on May 22, 2026
Was this page helpful?

Hosting your agent

You've built a research agent in notebook 00. It runs on your laptop. Now someone else needs to use it: a teammate, a cron job, a web app, a customer. That means it has to run somewhere other than your terminal, stay up, keep conversations alive across restarts, and not leak your API key.

This notebook takes the exact same agent and deploys it through three tiers:

TierWhere it runsWhen to use it
1. DockerYour machine / a single VMDev loop, internal tools, single-tenant
2. ModalManaged serverlessYou want a URL and scale-to-zero without managing infra
3. KubernetesYour own clusterMulti-tenant, regulated environments, full control

The agent code, the container image, and the HTTP interface are identical across all three. Only the operational machinery around the container changes. Once the agent is containerized behind a stable interface, choosing a host is a deployment decision rather than a rewrite.

Cost to run this notebook end-to-end: roughly $1–2 in Anthropic API calls plus a few cents in Modal compute. Every tier has a teardown step.

All the deployment code lives in hosting/ next to this notebook.

Before you start: should you be using the Agent SDK?

If you're building a customer-facing chat product, look at Claude Managed Agents first. You get hosting, sessions, and a UI out of the box, and you can skip most of this notebook.

The Agent SDK is the right choice when you need programmatic control: batch and job-shaped agents, internal tools, agents embedded in your own backend, or regulated environments where you have to own the infrastructure. If that's you, read on.

The mental model

Three nouns to keep straight:

  • A process is one running Python interpreter with the SDK loaded. It talks to the Anthropic API.
  • A session is one conversation: the prompt history, tool calls, and results that the SDK writes to disk so you can resume= it later.
  • A container is a packaged process plus its filesystem: your agent code, the SDK, Node, and a place for sessions to live.

Unlike in-process SDKs (OpenAI Agents SDK, Google ADK) where an "agent" is an object you instantiate inside your web server, a Claude Agent SDK agent is a process. That makes isolation trivial (one container = one blast radius) but means hosting is a distributed-systems problem, not a pip install problem.

Every deployment, at any tier, has to do the same four jobs:

┌────────────────────────────────────────────────────────────────────┐
│ caller ──► gateway ──► [ spawn | route ] ──► agent container ──► API
│ │ │
│ └── auth (not the agent's job) └── /data (persist)
│ │
│ orchestrator ──────────────── lifecycle ────────────────────────────┘
└────────────────────────────────────────────────────────────────────┘
  1. Spawn a container when work arrives
  2. Route each request to the container that owns that session
  3. Lifecycle: kill idle containers, restart crashed ones
  4. Persist session transcripts so a restart doesn't lose the conversation

Tier 1 does all four by hand. Tier 2 delegates spawn+lifecycle to Modal. Tier 3 delegates all four to Kubernetes plus a small gateway. The agent container never changes.

The agent we're deploying

We're reusing research_agent/agent.py from notebook 00, the one-liner research agent with WebSearch and Read. If you haven't done notebook 00, do it first; this notebook assumes the agent already works.

The only thing hosting/ adds is a thin HTTP server and a Dockerfile. The system prompt comes straight from research_agent.agent; we import it rather than copy it. One deliberate difference: the hosted server narrows the tool list to WebSearch only. There is no upload path on a server, so the only files Read could reach are other sessions' transcripts and the container's own environment, and a prompt-injected web result could walk the agent into leaking them. The comment in server.py spells out the reasoning.

from research_agent.agent import DEFAULT_MODEL, RESEARCH_SYSTEM_PROMPT
print(f"model: {DEFAULT_MODEL}")
print(RESEARCH_SYSTEM_PROMPT)
model: claude-opus-4-6
You are a research agent specialized in AI.

When providing research findings:
- Always include source URLs as citations
- Format citations as markdown links: [Source Title](URL)
- Group sources in a "Sources:" section at the end of your response

Setup

Create hosting/.env with your API key. This file is gitignored.

%%bash
test -f hosting/.env || cp hosting/.env.example hosting/.env
echo 'Edit hosting/.env and set ANTHROPIC_API_KEY, then re-run this cell.'
grep -q '^ANTHROPIC_API_KEY=sk-ant-' hosting/.env \
&& ! grep -q 'your-key-here' hosting/.env \
&& echo '✅ key looks set'
Edit hosting/.env and set ANTHROPIC_API_KEY, then re-run this cell.

✅ key looks set

Tier 1a — Ephemeral: one prompt, one container, done

The simplest possible deployment: a container that runs the agent once on a prompt from an env var, prints the result, and exits. No server, no sessions, no state.

Model note: the hosting layer defaults to claude-sonnet-4-6 so your test requests stay cheap while you work through this notebook. Set MODEL=claude-opus-4-6 in hosting/.env to match notebook 00's config exactly.

This is enough for a lot of real work: invoice processing, nightly report generation, batch translation, one-off analysis. If your agent's job is "take input, produce output, stop," you don't need anything past this section.

The Dockerfile packages the agent, the SDK, and the Claude Code CLI the SDK drives under the hood. The build context is claude_agent_sdk/ (this directory), not hosting/, because the image needs research_agent/ and utils/ too:

%%bash
docker build -f hosting/Dockerfile -t research-agent . | tail -n 3
#0 building with "orbstack" instance using docker driver

#1 [internal] load build definition from D
ockerfile
#1 transferring dockerfile: 2.30kB done
#1 DONE 0.0s

#2 resolve image config for docker-i
mage://docker.io/docker/dockerfile:1

#2 DONE 0.6s


#3 docker-image://docker.io/docker/dockerfile:1@sha256:87999aa3d42bdc6bea60565083ee17e86d1f3339802f
543c0d03998580f9cb89
#3 CACHED

#4 [internal] load metadata for docker.io/library/python:3.11-slim

#4 DONE 0.5s


#5 [1/9] FROM docker.io/library/python:3.11-slim@sha256:a3ab0b966bc4e91546a033e22093cb840908979487a
9fc0e6e38295747e49ac0
#5 DONE 0.0s

#6 [internal] load build context
#6 transferring context: 814.53
kB 0.0s done
#6 DONE 0.0s

#7 [3/9] WORKDIR /app
#7 CACHED

#8 [6/9] COPY research_agent/ ./research
_agent/
#8 CACHED

#9 [7/9] COPY utils/ ./utils/
#9 CACHED

#10 [2/9] RUN apt-get update  && apt-get
 install -y --no-install-recommends curl ca-certificates  && curl -fsSL https://deb.nodesource.com/s
etup_20.x | bash -  && apt-get install -y --no-install-recommends nodejs  && npm install -g @anthrop
ic-ai/claude-code@2.1.140  && apt-get purge -y curl  && apt-get autoremove -y  && rm -rf /var/lib/ap
t/lists/*
#10 CACHED

#11 [4/9] COPY hosting/requirements.txt ./hosting/requirements.txt
#11 CACHED


#12 [5/9] RUN pip install --no-cache-dir -r hosting/requirements.txt
#12 CACHED

#13 [8/9] COPY hos
ting/server.py hosting/run_once.py hosting/entrypoint.sh ./hosting/
#13 CACHED

#14 [9/9] RUN chmod 
+x hosting/entrypoint.sh  && touch hosting/__init__.py
#14 CACHED

#15 exporting to image
#15 export
ing layers done
#15 writing image sha256:b77b20f557cef5e4b9ef01212f3ba3a0895ee97ff8e31f79d9e1dc0cfb7
414f5 done
#15 naming to docker.io/library/research-agent done
#15 DONE 0.0s
%%bash
docker run --rm --env-file hosting/.env \
-e PROMPT='What is the Claude Agent SDK, in one paragraph?' \
research-agent
🤖 Thinking...

🤖 Using: ToolSearch()

✓ Tool completed

🤖 Thinking...

🤖 Using: WebSearch()

✓ Tool completed

🤖 Using: WebSearch()

✓ Tool completed

🤖 Thinking...

The **Claude Agent SDK** is a developer toolkit from Anthropic — available in Python and TypeScrip
t — that gives developers access to the same tools, agent loop, and context management that power 
Claude Code, enabling them to build fully autonomous AI agents that can read files, run terminal com
mands, search the web, edit code, and interact with external APIs without requiring developers to ma
nually implement a tool execution loop. Unlike the standard Claude API (where the developer must han
dle tool-use loops themselves), the Agent SDK lets Claude manage the agentic loop autonomously, maki
ng it straightforward to build sophisticated agents such as finance assistants, personal assistants,
 customer support bots, and deep research agents that can operate with minimal human intervention.


---

**Sources:**
- [Agent SDK Overview – Claude Code Docs](https://code.claude.com/docs/en/agent-
sdk/overview)
- [Building Agents with the Claude Agent SDK – Anthropic Engineering](https://www.an
thropic.com/engineering/building-agents-with-the-claude-agent-sdk)
- [Agent SDK Overview – Anthrop
ic API Docs](https://docs.anthropic.com/en/docs/claude-code/sdk/sdk-overview)
- [claude-agent-sdk-py
thon – GitHub](https://github.com/anthropics/claude-agent-sdk-python)
- [claude-agent-sdk-typescri
pt – GitHub](https://github.com/anthropics/claude-agent-sdk-typescript)

That's it. entrypoint.sh sees no serve argument, so run_once.py calls research_agent.agent.send_query() with $PROMPT and exits 0.

When this is enough: job-shaped tasks where each invocation is independent. Run it from a cron, a queue worker, a CI step, or anywhere else you'd run a CLI.


Tier 1b — Hybrid: add a server so conversations can continue

Ephemeral mode can't hold a conversation; every docker run starts a fresh session. For a chat-shaped agent you need a long-lived process that accepts follow-ups and resumes the right session each time.

hosting/server.py is a ~100-line FastAPI app that does exactly that and nothing more. The interface is the contract every tier conforms to:

GET /health → 200 {"status": "ok"}
POST /sessions/{session_id}/messages → 200 text/event-stream of SDK messages

Two things worth noticing in server.py:

  • The server has no auth. The docstring says so loudly. Auth is the gateway's job (tier 3 shows where it goes). The server validates session_id format and trusts the caller.
  • It keeps a small map from your session_id to the SDK's internal one. The SDK generates its own session IDs; you can't choose them. The server learns the SDK's ID from the first turn's ResultMessage and passes it to resume= on follow-ups. The map is persisted next to the transcripts under /data.

Start it with docker-compose, which also mounts ./sessions at /data so transcripts survive restarts:

%%bash
cd hosting/docker && docker compose up --build -d
sleep 3
curl -s http://localhost:8000/health
Image research-agent Building 

#1 [internal] load local bake definitions

#1 reading from stdin 579B done
#1 DONE 0.0s


#2 [internal] load build definition from Dockerfile
#2 transferring dockerfile: 2.30kB done

#2 DONE 0.0s

#3 resolve image config for docker-image://docker.io/docker/dockerfile:1

#3 DONE 0.2s


#4 docker-image://docker.io/docker/dockerfile:1@sha256:87999aa3d42bdc6bea60565083ee17e86d1f3339802f
543c0d03998580f9cb89
#4 CACHED


#5 [internal] load metadata for docker.io/library/python:3.11-slim

#5 DONE 0.2s


#6 [1/9] FROM docker.io/library/python:3.11-slim@sha256:a3ab0b966bc4e91546a033e22093cb840908979487a
9fc0e6e38295747e49ac0
#6 DONE 0.0s

#7 [internal] load build context
#7 transferring context: 494B d
one
#7 DONE 0.0s

#8 [2/9] RUN apt-get update  && apt-get install -y --no-install-recommends curl ca
-certificates  && curl -fsSL https://deb.nodesource.com/setup_20.x | bash -  && apt-get install -y -
-no-install-recommends nodejs  && npm install -g @anthropic-ai/claude-code@2.1.140  && apt-get purge
 -y curl  && apt-get autoremove -y  && rm -rf /var/lib/apt/lists/*
#8 CACHED

#9 [3/9] WORKDIR /app

#9 CACHED

#10 [4/9] COPY hosting/requirements.txt ./hosting/requirements.txt
#10 CACHED

#11 [7/9] 
COPY utils/ ./utils/
#11 CACHED

#12 [5/9] RUN pip install --no-cache-dir -r hosting/requirements.tx
t
#12 CACHED

#13 [6/9] COPY research_agent/ ./research_agent/
#13 CACHED

#14 [8/9] COPY hosting/se
rver.py hosting/run_once.py hosting/entrypoint.sh ./hosting/
#14 CACHED

#15 [9/9] RUN chmod +x host
ing/entrypoint.sh  && touch hosting/__init__.py
#15 CACHED


#16 exporting to image
#16 exporting layers done
#16 writing image sha256:feb4e050b95b69f43fa027a2b5
a8c87974fba11cd890ba7c669db4aaa459fca0 done
#16 naming to docker.io/library/research-agent done
#16 
DONE 0.0s

#17 resolving provenance for metadata file

#17 DONE 0.0s

 Image research-agent Built 

 Network docker_default Creating 

 Network docker_default Created 

 Container docker-research-agent-1 Creating 

 Container docker-research-agent-1 Created 

 Container docker-research-agent-1 Starting 

 Container docker-research-agent-1 Started 

{"status":"ok"}

Send a prompt and stream the response (-N disables curl's buffering so you see events as they arrive):

%%bash
curl -N -s -X POST http://localhost:8000/sessions/demo-1/messages \
-H 'Content-Type: application/json' \
-d '{"prompt":"What are the three most interesting AI agent trends right now?"}'
event: message
data: {"subtype": "init", "data": {"type": "system", "subtype": "init", "cwd": "/app", "session_id": "77597263-a169-4236-b3d4-8ec14f90fd2b", "tools": ["Task", "TaskOutput", "Bash", "Glob", "Grep", "ExitPlanMode", "Read", "Edit", "Write", "N … [truncated]

event: message
data: {"content": [{"id": "toolu_01LpCYD1mQgNAmiDYq55RHyC", "name": "WebSearch", "input": {"query": "AI agent trends 2026"}}], "model": "claude-sonnet-4-6", "parent_tool_use_id": null, "error": null, "usage": {"input_tokens": 685, "cache_cr … [truncated]

[... 6 events omitted — thinking blocks, tool loading, and web-search result payloads ...]

event: message
data: {"content": [{"text": "Great question! Based on the latest research and reports, here are the **three most interesting AI agent trends** right now in 2026:\n\n---\n\n## \ud83e\udd1d 1. Multi-Agent Systems & Orchestration\nThe era of the single, all-purpose AI agent is giving way to **coordinat … [truncated]

event: message
data: {"subtype": "success", "duration_ms": 20980, "duration_api_ms": 20812, "is_error": false, "num_turns": 3, "session_id": "77597263-a169-4236-b3d4-8ec14f90fd2b", "stop_reason": "end_turn", "total_cost_usd": 0.0502906, "usage": {"input_t … [truncated]

event: done
data:

Now a follow-up to the same session_id. The agent remembers the first turn because the server resumed the session:

%%bash
curl -N -s -X POST http://localhost:8000/sessions/demo-1/messages \
-H 'Content-Type: application/json' \
-d '{"prompt":"Tell me more about the second one."}'
event: message
data: {"subtype": "init", "data": {"type": "system", "subtype": "init", "cwd": "/app", "session_id": "77597263-a169-4236-b3d4-8ec14f90fd2b", "tools": ["Task", "TaskOutput", "Bash", "Glob", "Grep", "ExitPlanMode", "Read", "Edit", "Write", "N … [truncated]

event: message
data: {"content": [{"id": "toolu_01YU5m6b66Kh6GcSN1Kbv7zq", "name": "WebSearch", "input": {"query": "context engineering AI agents 2026 techniques best practices"}}], "model": "claude-sonnet-4-6", "parent_tool_use_id": null, "error": null, … [truncated]

[... 5 events omitted — thinking blocks, tool loading, and web-search result payloads ...]

event: message
data: {"content": [{"text": "## \ud83e\uddf1 Deep Dive: Context Engineering\n\nContext engineering has quickly become **the defining AI skill of 2026**. Here's a thorough breakdown:\n\n---\n\n### What Is It, Exactly?\n\nContext engineering is the discipline of **designing what information an AI mode … [truncated]

event: message
data: {"subtype": "success", "duration_ms": 26895, "duration_api_ms": 26791, "is_error": false, "num_turns": 3, "session_id": "77597263-a169-4236-b3d4-8ec14f90fd2b", "stop_reason": "end_turn", "total_cost_usd": 0.08444499999999999, "usage": … [truncated]

event: done
data:

Restart the container and send another follow-up. The volume mount kept /data, so the conversation survives:

%%bash
cd hosting/docker && docker compose restart && sleep 3
curl -N -s -X POST http://localhost:8000/sessions/demo-1/messages \
-H 'Content-Type: application/json' \
-d '{"prompt":"Summarize what we have discussed so far."}'
Container docker-research-agent-1 Restarting 

 Container docker-research-agent-1 Started 

event: message
data: {"subtype": "init", "data": {"type": "system", "subtype": "init", "cwd": "/app
", "session_id": "77597263-a169-4236-b3d4-8ec14f90fd2b", "tools": ["Task", "TaskOutput", "Bash", "Gl
ob", "Grep", "ExitPlanMode", "Read", "Edit", "Write", "NotebookEdit", "WebFetch", "TodoWrite", "WebS
earch", "TaskStop", "AskUserQuestion", "Skill", "EnterPlanMode", "EnterWorktree", "ExitWorktree", "C
ronCreate", "CronDelete", "CronList", "RemoteTrigger", "ToolSearch"], "mcp_servers": [], "model": "c
laude-sonnet-4-6", "permissionMode": "default", "slash_commands": ["update-config", "debug", "simpli
fy", "batch", "loop", "schedule", "claude-api", "compact", "context", "cost", "heapdump", "init", "p
r-comments", "release-notes", "review", "security-review", "insights"], "apiKeySource": "ANTHROPIC_A
PI_KEY", "claude_code_version": "2.1.81", "output_style": "default", "agents": ["general-purpose", "
statusline-setup", "Explore", "Plan"], "skills": ["update-config", "debug", "simplify", "batch", "lo
op", "schedule", "claude-api"], "plugins": [], "uuid": "753db5ec-c432-4634-abb4-048eda1e6acd", "fast
_mode_state": "off"}, "type": "SystemMessage"}


event: message
data: {"content": [{"thinking": "The user wants a summary of our conversation so far
. No tools needed for this.", "signature": "EtYBCmcIDRgCIkBg3e+9ruTNyro9yQA8kMewU6BzRzlQR/MAvKWUy2kk
CH0rl6bddOJ1gJBmcF4L3GPf/pgLkImzUqg1JV4RfUNgKAEyEWNsYXVkZS1zb25uZXQtNC02OABCCHRoaW5raW5nEgxfs2ACXCyv
Me8OUvQaDA4MA9sG7f/fI1we2yIwQvNMoFyTGl2/Ps+arqqgLoLYtySrkCOrgNmwcZFIbzQOFWiSJIcsqA7inm8T8n90Kh0wlw1t
FbJw0suOLM6okhU+eNc0gCr59ENLuBeZhBgC"}], "model": "claude-sonnet-4-6", "parent_tool_use_id": null, "
error": null, "usage": {"input_tokens": 7108, "cache_creation_input_tokens": 0, "cache_read_input_to
kens": 0, "cache_creation": {"ephemeral_5m_input_tokens": 0, "ephemeral_1h_input_tokens": 0}, "outpu
t_tokens": 0, "service_tier": "standard", "inference_geo": "global"}, "type": "AssistantMessage"}



event: message
data: {"content": [{"text": "Sure! Here's a summary of our conversation so far:\n\n-
--\n\n### \ud83d\uddc2\ufe0f Conversation Summary\n\n**1. Top 3 AI Agent Trends (May 2026)**\nYou as
ked about the most interesting AI agent trends right now. Based on web research, the three highlight
ed were:\n\n- \ud83e\udd1d **Multi-Agent Systems & Orchestration** \u2014 Specialized agents working
 in coordinated teams, replacing single all-purpose agents. Gartner reported a 1,445% surge in multi
-agent system inquiries.\n- \ud83e\uddf1 **Context Engineering** \u2014 Designing the full informati
on architecture around an agent (memory, retrieval, data sources, token budgets) to ensure reliable,
 high-quality outputs at scale.\n- \ud83d\udee1\ufe0f **Governance & Deterministic Guardrails** \u20
14 Shifting from viewing governance as a compliance burden to an enabler, combining dynamic AI with 
human oversight to safely deploy agents in high-stakes scenarios.\n\n---\n\n**2. Deep Dive into Cont
ext Engineering**\nYou asked for more detail on the second trend. Key takeaways included:\n\n- **Con
text Engineering \u2260 Prompt Engineering** \u2014 It's a broader discipline covering the entire in
formation lifecycle of an agent.\n- **Core techniques** include RAG, memory management, context comp
ression, context offloading, state persistence, and tool output structuring.\n- **Why it matters for
 agents** \u2014 Unlike chatbots, agents accumulate context over many steps, making careful informat
ion design critical to avoid context rot and token blowouts.\n- **RAG alone isn't enough** \u2014 77
% of IT leaders agree RAG is insufficient for production AI on its own.\n- Proper context engineerin
g can improve agent task completion rates dramatically (e.g., **83% \u2192 96%**).\n\n---\n\nWould y
ou like to explore any of these topics further?"}], "model": "claude-sonnet-4-6", "parent_tool_use_i
d": null, "error": null, "usage": {"input_tokens": 7108, "cache_creation_input_tokens": 0, "cache_re
ad_input_tokens": 0, "cache_creation": {"ephemeral_5m_input_tokens": 0, "ephemeral_1h_input_tokens":
 0}, "output_tokens": 0, "service_tier": "standard", "inference_geo": "global"}, "type": "AssistantM
essage"}


event: message
data: {"subtype": "success", "duration_ms": 8163, "duration_api_ms": 8025, "is_error
": false, "num_turns": 1, "session_id": "77597263-a169-4236-b3d4-8ec14f90fd2b", "stop_reason": "end_
turn", "total_cost_usd": 0.028029, "usage": {"input_tokens": 7108, "cache_creation_input_tokens": 0,
 "cache_read_input_tokens": 0, "output_tokens": 447, "server_tool_use": {"web_search_requests": 0, "
web_fetch_requests": 0}, "service_tier": "standard", "cache_creation": {"ephemeral_1h_input_tokens":
 0, "ephemeral_5m_input_tokens": 0}, "inference_geo": "", "iterations": [{"input_tokens": 7108, "out
put_tokens": 447, "cache_read_input_tokens": 0, "cache_creation_input_tokens": 0, "cache_creation": 
{"ephemeral_5m_input_tokens": 0, "ephemeral_1h_input_tokens": 0}, "type": "message"}], "speed": "sta
ndard"}, "result": "Sure! Here's a summary of our conversation so far:\n\n---\n\n### \ud83d\uddc2\uf
e0f Conversation Summary\n\n**1. Top 3 AI Agent Trends (May 2026)**\nYou asked about the most intere
sting AI agent trends right now. Based on web research, the three highlighted were:\n\n- \ud83e\udd1
d **Multi-Agent Systems & Orchestration** \u2014 Specialized agents working in coordinated teams, re
placing single all-purpose agents. Gartner reported a 1,445% surge in multi-agent system inquiries.\
n- \ud83e\uddf1 **Context Engineering** \u2014 Designing the full information architecture around an
 agent (memory, retrieval, data sources, token budgets) to ensure reliable, high-quality outputs at 
scale.\n- \ud83d\udee1\ufe0f **Governance & Deterministic Guardrails** \u2014 Shifting from viewing 
governance as a compliance burden to an enabler, combining dynamic AI with human oversight to safely
 deploy agents in high-stakes scenarios.\n\n---\n\n**2. Deep Dive into Context Engineering**\nYou as
ked for more detail on the second trend. Key takeaways included:\n\n- **Context Engineering \u2260 P
rompt Engineering** \u2014 It's a broader discipline covering the entire information lifecycle of an
 agent.\n- **Core techniques** include RAG, memory management, context compression, context offloadi
ng, state persistence, and tool output structuring.\n- **Why it matters for agents** \u2014 Unlike c
hatbots, agents accumulate context over many steps, making careful information design critical to av
oid context rot and token blowouts.\n- **RAG alone isn't enough** \u2014 77% of IT leaders agree RAG
 is insufficient for production AI on its own.\n- Proper context engineering can improve agent task 
completion rates dramatically (e.g., **83% \u2192 96%**).\n\n---\n\nWould you like to explore any of
 these topics further?", "structured_output": null, "type": "ResultMessage"}


event: done
data:
%%bash
# Teardown tier 1
cd hosting/docker && docker compose down
Container docker-research-agent-1 Stopping 

 Container docker-research-agent-1 Stopped 
 Container docker-research-agent-1 Removing 

 Container docker-research-agent-1 Removed 

 Network docker_default Removing 

 Network docker_default Removed

Tier 2 — Modal: same image, now it's a URL

Tier 1 runs on your machine. Tier 2 runs the same Dockerfile on Modal via modal.Sandbox, which gives you a public HTTPS URL, scale-to-zero, and no servers to manage.

That URL is public: anyone who has it can spend your API budget. Tiers 1 and 3 assume an authenticating gateway in front; tier 2 has no gateway, so modal_app.py generates a per-deploy bearer token and passes it as AGENT_AUTH_TOKEN. server.py only enforces the token when that env var is set, so the other tiers are unaffected.

hosting/modal/modal_app.py is short because nothing about the agent changes:

app = modal.App.lookup("research-agent-hosting", create_if_missing=True)
image = modal.Image.from_dockerfile("hosting/Dockerfile", context_dir=".")
auth_token = secrets.token_urlsafe(32)
sandbox = modal.Sandbox.create(
"serve", # appended to the image's ENTRYPOINT, like compose's `command:`
app=app,
image=image,
secrets=[
modal.Secret.from_name("anthropic"),
modal.Secret.from_dict({"AGENT_AUTH_TOKEN": auth_token}),
],
volumes={"/data": sessions_volume},
encrypted_ports=[8000],
)
print(sandbox.tunnels()[8000].url)

Persistence uses a modal.Volume mounted at /data, the same CLAUDE_CONFIG_DIR trick as tier 1. (If your workload has many sandboxes writing concurrently and you hit Volume commit-semantics issues, swap in a SessionStore; that's also what tier 3 and production deployments use.)

One-time setup, in your terminal (modal setup opens a browser, so it can't run from a notebook cell):

pip install modal
modal setup

Then create the secret Modal will inject as ANTHROPIC_API_KEY:

%%bash
modal secret create anthropic ANTHROPIC_API_KEY="$(grep ANTHROPIC_API_KEY hosting/.env | cut -d= -f2)"
Created a new secret 'anthropic' with the key 'ANTHROPIC_API_KEY'


Use it in your Modal app:


                                                                                

@app.38;2;248;248;242;48;
2;39;40;34mfunction(secret
s=[38;2;248;248;242;4
8;2;39;40;34mmodal.Secret
0m.from_name38;2;248;248;
242;48;2;39;40;34m("anthro
pic")38;2;248;248;24
2;48;2;39;40;34m])                    

def 38;2;166;226;46;48;2
;39;40;34msome_function()
[0m:                                           
                 
    os
0m.getenv38;2;248;248;242
;48;2;39;40;34m("ANTHROPIC
_API_KEY")48;2;39;40
;34m
%%bash
python hosting/modal/modal_app.py | tee /tmp/modal_deploy.out
MODAL_URL=$(awk '/^url:/ {print $2}' /tmp/modal_deploy.out)
MODAL_TOKEN=$(awk '/^token:/ {print $2}' /tmp/modal_deploy.out)
{ echo "MODAL_URL=$MODAL_URL"; echo "MODAL_TOKEN=$MODAL_TOKEN"; } > /tmp/modal_url.env
sandbox: sb-7R7zQ7TtX0h9eKZ8qslvwo
url:     https://ta-01ks91e217n9fymaxjtdc9k5bh-8000-kn9n102ljd7y4
majwav00kwg0.w.modal.host
token:   sb-…redacted…

⚠️  The URL is p
ublic. The token is the only thing gating it — don't share both.

Try it:
  curl -N -X POST https:
//ta-01ks91e217n9fymaxjtdc9k5bh-8000-kn9n102ljd7y4majwav00kwg0.w.modal.host/sessions/demo-1/messages
 \
    -H 'Authorization: Bearer sb-…redacted…' \
    -H 'Content-Type
: application/json' \
    -d '{"prompt":"What are the latest AI agent trends?"}'
%%bash
source /tmp/modal_url.env
curl -N -s -X POST "$MODAL_URL/sessions/demo-1/messages" \
-H "Authorization: Bearer $MODAL_TOKEN" \
-H 'Content-Type: application/json' \
-d '{"prompt":"Give me a one-sentence summary of the Claude Agent SDK."}'
event: message
data: {"subtype": "init", "data": {"type": "system", "subtype": "init", "cwd": "/app", "session_id": "1566ffe4-2b20-4a68-82ff-283984b64451", "tools": ["Task", "TaskOutput", "Bash", "Glob", "Grep", "ExitPlanMode", "Read", "Edit", "Write", "N … [truncated]

event: message
data: {"content": [{"id": "toolu_01PPS8yzMBzMnRhG2Hnpk5VL", "name": "WebSearch", "input": {"query": "Claude Agent SDK Anthropic 2026"}}], "model": "claude-sonnet-4-6", "parent_tool_use_id": null, "error": null, "usage": {"input_tokens": 120 … [truncated]

[... 5 events omitted — thinking blocks, tool loading, and web-search result payloads ...]

event: message
data: {"content": [{"text": "The **Claude Agent SDK** is Anthropic's framework that gives developers programmatic access to the same tools, agent loop, and context management that power Claude Code \u2014 enabling the creation of AI agents that can autonomously read files, run commands, search the w … [truncated]

event: message
data: {"subtype": "success", "duration_ms": 12879, "duration_api_ms": 12871, "is_error": false, "num_turns": 3, "session_id": "1566ffe4-2b20-4a68-82ff-283984b64451", "stop_reason": "end_turn", "total_cost_usd": 0.045893199999999995, "usage" … [truncated]

event: done
data:

Same interface, same image, different host. When nothing's calling it, Modal scales the sandbox to zero and you pay nothing.

Teardown so you aren't billed for idle resources:

%%bash
python hosting/modal/teardown.py
terminating sandbox sb-7R7zQ7TtX0h9eKZ8qslvwo
deleted volume research-agent-sessions

Tier 3 — Kubernetes: when you need to own the infrastructure

Tier 3 is for multi-tenant production, regulated environments, or anywhere you need full control over networking, isolation, and cost. The agent image and interface are still identical; what's new is the machinery around it:

  • A gateway in front that authenticates callers and only forwards session_ids they own. This is where the auth that server.py leaves out finally happens.
  • Pod-per-session routing (gateway → Redis → pod) so each conversation gets its own blast radius.
  • A standby pool of pre-warmed pods so new sessions don't pay cold-start latency.
  • Egress lockdown (NetworkPolicy + an allowlisting proxy) so a prompt-injected agent can reach api.anthropic.com and nothing else.

The full manifests, gateway, and a step-by-step architecture walkthrough live in hosting/kubernetes/. It runs end-to-end on a local kind cluster with no cloud account:

cd hosting/kubernetes
ANTHROPIC_API_KEY=sk-ant-... ./kind-quickstart.sh

The quickstart prints bearer tokens for two demo tenants (alice and bob). The gateway scopes every session to the tenant that created it: the same curl -N POST /sessions/{id}/messages as tiers 1 and 2, now aimed at the gateway on :8080 with an Authorization: Bearer <alice-token> header, works for alice, while the same request with bob's token gets a 403. The README's Deploying to your own cluster section covers the registry/ingress changes for a real cluster.

The Kubernetes tier builds on internal work by Joe Shamon and Ben Lehrburger.


Making it production-ready

Two production concerns you can wire up in a few lines each. The cells below show the code; the hosting docs cover the full production checklist (auth, graceful shutdown, idle-timeout tuning, autoscaling, cost controls).

Observability

The SDK emits OpenTelemetry spans for every turn and tool call. Point it at your collector with two env vars, with no code changes to server.py (docs):

# In docker-compose.yml / modal_app.py / your k8s Deployment:
# OTEL_EXPORTER_OTLP_ENDPOINT=http://your-collector:4317
# OTEL_SERVICE_NAME=research-agent

Liveness

GET /health is already in server.py. Point your orchestrator's liveness probe at it (compose healthcheck:, Modal health checks, k8s livenessProbe).

Persistence beyond a volume

The /data volume mount is fine for single-host and Modal. For multi-host production, use a SessionStore adapter that mirrors transcripts to shared storage (S3, Postgres, Redis). Note that SessionStore is a mirror; the local disk write always happens first, and mirror failures emit mirror_error without interrupting the agent.

Wire format

server.py streams raw SDK message types. That's fine for a cookbook; for a real API you'd define a stable wire format so SDK version bumps don't break clients.


Choosing your tier

TierWhat it gives youPick it whenMove up when
1. DockerA container on a machine you control. Compose restarts it and a bind mount keeps /data. You operate one Docker host.Dev loop, internal tools, single-tenant apps, cron/batch jobs. You can restart it by hand and nobody outside your network calls it.Someone outside that machine needs a URL, or "restart it by hand" stops being acceptable.
2. ModalThe same image behind a public HTTPS URL with scale-to-zero and remote builds. You operate nothing.You want a callable endpoint today, traffic is bursty or zero most of the time, and a per-deploy bearer token is enough auth.You need real multi-tenant isolation, network-level egress control, or your platform team requires workloads on their cluster.
3. KubernetesPod-per-session isolation, an authenticating gateway with tenant-scoped sessions, egress lockdown, and a warm standby pool. You operate the cluster, the gateway, and Redis.Multi-tenant production, regulated environments, or you already run Kubernetes and want agents to follow the same operational model as everything else.This is the top of this notebook's ladder; from here you tune autoscaling, multi-region routing, and durable session stores rather than migrating.

The hosting guide's deployment patterns map onto these tiers directly. Ephemeral sessions (pattern 1: one prompt, one process, exit) are tier 1a: no server, run the container from cron or a queue worker on any host. Long-running and hybrid sessions (patterns 2 and 3, where a process holds or rehydrates conversation state across turns) are what server.py implements with resume= plus the /data volume; tiers 1b, 2, and 3 all serve this shape and differ only in who keeps that process alive and how callers reach it. Single containers (pattern 4, many sessions multiplexed into one container) is exactly what tiers 1b and 2 do; tier 3 exists for when that stops being acceptable and each session needs its own blast radius.


Appendix — Porting to other providers

Same hosting/Dockerfile, different deploy command. Each of these exposes port 8000 and gives you a URL; mount something at /data for persistence.

Fly Machines

fly launch --dockerfile hosting/Dockerfile --no-deploy # run from claude_agent_sdk/
fly volumes create data --size 1
fly deploy

E2B

from e2b import Sandbox
sbx = Sandbox(template="research-agent") # template built from hosting/Dockerfile
sbx.commands.run("./hosting/entrypoint.sh serve", background=True)
url = sbx.get_host(8000)

Daytona

from daytona import Daytona, CreateSandboxFromImageParams
sbx = Daytona().create(CreateSandboxFromImageParams(image="research-agent"))
sbx.process.exec("./hosting/entrypoint.sh serve")

Cloudflare Containers

// wrangler.toml points at hosting/Dockerfile
export class Agent extends Container { defaultPort = 8000 }

Vercel Sandbox

import { Sandbox } from "@vercel/sandbox";
const sbx = await Sandbox.create({ image: "research-agent", ports: [8000] });
await sbx.runCommand({ cmd: "./hosting/entrypoint.sh", args: ["serve"], detached: true });
Was this page helpful?