Claude Cookbook

Orchestrate subagents at scale with dynamic workflows

Trigger a dynamic workflow from the Agent SDK to fact-check a report against source documents with parallel verifier and skeptic subagents.

Preston Tuggle
Preston Tuggle
@preston-tuggle
Jimmy Chan
Jimmy Chan
@jimmyechan-ant
Published on July 22, 2026
Was this page helpful?

Orchestrate subagents at scale with dynamic workflows

Introduction

Fact-checking a draft investor update means checking many independent claims, applying real judgment to each, and making sure the verification actually runs: more items, judgment, and enforced verification than one context window comfortably holds. Dynamic workflows are a Claude Code feature for tasks like that, ones that need more agents than one conversation can coordinate. Instead of orchestrating turn by turn, Claude writes a JavaScript orchestration script for the task and passes it to the Workflow tool, whose runtime executes it in the background. The script spawns subagents in parallel or in stages, holds their results in variables, and applies the connecting logic (filtering, loops, verification passes) in plain code. Because the Agent SDK drives the Claude Code runtime, you can launch a workflow straight from Python.

Each of those subagents is a full Claude Code agent. It starts with a clean context, sees only the prompt the script gives it, and works in your session's working directory with the tool allowlist you configured. Every agent runs on your session's model by default, but the script can route a stage to a different one: a cheaper model for mechanical extraction and the strongest one for the hard judgment calls. You steer that from your prompt, or override every agent at once with the CLAUDE_CODE_SUBAGENT_MODEL environment variable. The runtime keeps up to 16 agents running concurrently (fewer on machines with limited CPU cores) and caps a run at 1,000 agents; a workflow that plans more work than the concurrency limit queues it until a slot frees up.

Because the plan lives in code instead of a model's context window, every item gets the same treatment, verification runs because the script says so, a single run can coordinate dozens to hundreds of agents, and the script is a file you can read, edit, save, and re-run. The cost is tokens: many subagents use substantially more of them. A workflow is worth it when a task outgrows one context window, when verification has to be enforced by structure, or when the orchestration itself is worth keeping.

By the end of this cookbook, you'll be able to:

  • Decide when a task calls for a dynamic workflow instead of a single agent or subagents
  • Trigger a dynamic workflow from the Python Agent SDK and stream its progress
  • Read the orchestration script Claude writes and recognize the patterns inside it (fan-out, adversarial verification)

The worked example fact-checks a draft investor update against its source documents. The same shape (many pieces, real judgment, a verification step) shows up in document audits, content migrations, research synthesis, and triage queues.

Note: All company names, metrics, and customer data in this notebook are fictional and generated for demonstration purposes.

Prerequisites

Required knowledge:

  • Python fundamentals, including async/await
  • Familiarity with the Claude Agent SDK basics (query() and ClaudeAgentOptions). See notebook 00 if you're new to it.

Required tools:

The Agent SDK bundles the Claude Code CLI it drives, and dynamic workflows live in that runtime. They require CLI v2.1.154 or later, which claude-agent-sdk 0.2.90 and up bundle. The install cell below sets that minimum version, so there is nothing else to set up.

Dynamic workflows are available on all paid plans, with Anthropic API access, and on Amazon Bedrock, Google Cloud's Agent Platform, and Microsoft Foundry; see the dynamic workflows documentation for the current details.

Cost note: workflows spawn many subagents, so they use meaningfully more tokens than a single-agent session. Running this notebook end to end costs roughly $2 to $4 in API usage, and more if a stage fails and the run retries. The workflow run prints its cost when it finishes.

Setup

Install the SDK and load your API key. The version floor below guarantees an SDK release whose bundled Claude Code CLI supports dynamic workflows, and the next cell checks it. If you upgraded the SDK in a kernel that had already imported an older version, restart the kernel so Python picks up the new one.

%%capture
%pip install -U "claude-agent-sdk>=0.2.90" python-dotenv
import re
import shutil
import time
from pathlib import Path
from dotenv import load_dotenv
from IPython.display import Markdown, display
import claude_agent_sdk
from claude_agent_sdk import (
AssistantMessage,
ClaudeAgentOptions,
ResultMessage,
TaskNotificationMessage,
TaskProgressMessage,
TextBlock,
ToolResultBlock,
ToolUseBlock,
UserMessage,
query,
)
load_dotenv()
MODEL = "claude-sonnet-5-5"
# Dynamic workflows require Claude Code v2.1.154+; SDK 0.2.90 and later bundle a compatible CLI.
version_match = re.match(r"(\d+)\.(\d+)\.(\d+)", claude_agent_sdk.__version__)
sdk_version = tuple(int(g) for g in version_match.groups()) if version_match else (0, 0, 0)
assert sdk_version >= (0, 2, 90), (
f"claude-agent-sdk {claude_agent_sdk.__version__} is too old for dynamic workflows - "
"re-run the install cell, then restart the kernel"
)
print(f"claude-agent-sdk {claude_agent_sdk.__version__}")
claude-agent-sdk 0.2.168

Create the OrbitCart workspace

Our fictional company is OrbitCart, an online cycling-gear store. The next cell writes a small workspace to disk: investor_update.md, a draft investor update that makes 10 factual claims, and a sources/ directory holding the ground truth those claims should trace back to (a monthly sales CSV, customer survey results, an uptime report, and a file of press mentions).

The draft has problems planted in it so the workflow has something real to catch:

  • Claims 1, 4, 5, and 6 contradict the sources. The sales CSV puts Q2 revenue at $4.61M, which is 28% above Q1, while the draft claims $4.8M and 42%. The survey puts NPS at 62, not 71. The uptime report averages 99.71% for the quarter (including a six-hour May incident), not 99.99%. TechPedal called OrbitCart "one of the fastest-growing online cycling retailers", not "the fastest-growing cycling retailer".
  • Claims 7 and 8 are unverifiable. No source mentions the June flash sale or support resolution times.
  • Claims 2, 3, 9, and 10 are supported by at least one source.

Agents work on files, so the data lives on disk, but we create it in the notebook so you can see exactly what the agents will see. After the run we'll compare the workflow's verdicts against this answer key.

WORKSPACE = Path("orbitcart_data").resolve()
SOURCES = WORKSPACE / "sources"
SOURCES.mkdir(parents=True, exist_ok=True)
# --- The draft investor update: 10 claims for the fact-check workflow ---
(WORKSPACE / "investor_update.md").write_text("""\
# OrbitCart - Q2 2026 Investor Update (DRAFT)
*Prepared by the founding team. Not yet reviewed.*
Dear investors,
Q2 was OrbitCart's strongest quarter yet. Highlights:
1. **Revenue:** Q2 revenue reached **$4.8M, up 42% from Q1**.
2. **Order volume:** We processed **over 38,000 orders** in the quarter.
3. **Customers:** Our active customer base grew to **12,400**.
4. **Customer love:** We earned a **Net Promoter Score of 71**.
5. **Reliability:** The platform maintained **99.99% uptime** across the quarter.
6. **Press:** TechPedal called us **"the fastest-growing cycling retailer in North America."**
7. **Growth:** Our June flash sale was **the biggest single sales day in company history**.
8. **Support:** Customer support resolution time improved to **under 4 hours**.
9. **Catalog:** We launched **3 new product categories** this quarter.
10. **Trust:** **Zero customer data was lost** during the brief May service interruption.
We look forward to discussing these results at the board meeting.
- The OrbitCart team
""")
# --- Source documents: the ground truth the claims should trace back to ---
(SOURCES / "monthly_sales.csv").write_text("""\
month,revenue_usd,orders,new_customers
2026-01,1150000,9800,1020
2026-02,1180000,10100,990
2026-03,1270000,9900,1100
2026-04,1480000,12800,1410
2026-05,1520000,12400,1380
2026-06,1610000,13200,1640
""")
(SOURCES / "customer_survey.txt").write_text("""\
OrbitCart Customer Survey - Q2 2026 Results
Survey window: June 10-17, 2026 | Responses: 2,140
Net Promoter Score (NPS): 62 (Q1: 58)
Active customers at end of Q2: 12,400
Support satisfaction (CSAT): 4.4 / 5
Selected verbatim feedback:
- "Ordering was painless and the bike arrived two days early." (Pro customer, Denver)
- "Great selection, but I wish there were more filter options." (Free customer, Toronto)
- "The team plan made it easy to outfit our whole shop." (Team customer, Portland)
""")
(SOURCES / "uptime_report.txt").write_text("""\
OrbitCart Platform Reliability Report - Q2 2026
April 2026: 99.97% uptime, no incidents
May 2026: 99.18% uptime
- May 14: checkout degraded for 5h 58m during a database failover.
No customer data was lost. Root cause: connection pool exhaustion.
June 2026: 99.98% uptime, no incidents
Quarter average: 99.71%
""")
(SOURCES / "press_coverage.md").write_text("""\
# Press mentions - Q2 2026
## TechPedal, May 3, 2026
"OrbitCart has quietly become one of the fastest-growing online cycling retailers
in North America, on the strength of a no-friction checkout and a generous
returns window."
## Gear & Grease Weekly, June 21, 2026
"The Portland-based startup recently expanded into bike maintenance tools, indoor
training equipment, and cycling apparel - three categories that traditional bike
shops have struggled to move online."
""")
print(f"Workspace: {WORKSPACE.name}/")
print(f"Investor update claims: 10 | Source documents: {len(list(SOURCES.iterdir()))}")
Workspace: orbitcart_data/
Investor update claims: 10 | Source documents: 4

Subagents vs. workflows

The Agent SDK already gives you two ways to run a multi-step task, and dynamic workflows add a third. The difference between them comes down to one question: who holds the plan?

Single agentSubagentsDynamic workflow
What it isOne agent works step by stepWorkers the lead agent spawnsA script the runtime executes
Who decides what runs nextClaude, turn by turnClaude, turn by turnThe script
Where intermediate results liveClaude's context windowThe lead agent's context windowScript variables
What's repeatableThe promptThe worker definitionsThe orchestration itself
ScaleOne context windowA few delegated tasks per turnDozens to hundreds of agents per run
InterruptionRestarts the turnRestarts the turnResumable within the same session

With subagents (the pattern from notebook 01), Claude is the orchestrator. It decides turn by turn what to delegate, and nothing guarantees that it delegates every piece, combines the results at the end, or verifies anything. Every worker's result lands back in the lead agent's context, which is fine for four delegations but not for four hundred. The plan also lives only in Claude's context: interrupt the run and the work restarts from scratch.

A dynamic workflow flips each of those properties. A script decides what runs, intermediate results live in script variables, and the script itself is an artifact you can read, save, edit, and re-run. The price is tokens, since a workflow spawns many subagents. Reach for one when the task is bigger than one context window, when you want verification enforced by structure, or when the orchestration itself is worth keeping.

Anatomy of a dynamic workflow

Triggering a workflow from the Agent SDK takes two things:

  1. Allow the Workflow tool in allowed_tools. This is the tool Claude calls to launch a workflow; the SDK auto-approves tools on this list.
  2. Ask for a workflow in your prompt in plain words: "use a workflow to…". Claude treats a direct request like that as an opt-in to orchestration-as-a-script instead of turn-by-turn work. (The interactive CLI adds a keyword trigger and an /effort ultracode mode; from the SDK, a plainly worded request is all you need.)

When Claude calls the Workflow tool, it passes a complete JavaScript orchestration script it wrote for your task. The runtime executes that script in the background: your query() stream stays live and progress events flow back while agents run. Because the launch is one turn and the completion is another, the stream yields a ResultMessage for each turn. The last one carries the final result, and the run_agent() helper below keeps that one. In the SDK there are no interactive permission prompts. Tool calls follow the permission rules you configure, which is why we set an explicit allowed_tools list. (You may still see a read-only call such as Bash succeed outside the allowlist: non-interactive runs auto-allow read-only commands and deny the rest.) The subagents the workflow spawns run in acceptEdits mode and inherit that allowlist.

Three things are worth knowing before the first run:

  • The script is a real artifact. The runtime writes it to a file under your session's directory in ~/.claude/projects/ and includes the path in the tool result, so run_agent() below can capture it. We read the script after the run.
  • Findings return to the script instead of landing in report files. Workflow agents hand back what they find as their return value, which is how the results reach script variables. In our runs, an agent that tried to write a report-style file such as SUMMARY.md was told to return the content instead. Real work products (converted documents, code, data files) write to disk normally.
  • Runs can fail and resume. If a stage fails mid-run (for example an agent exhausting its structured-output retries), you'll see a [Failed] notification in the log and Claude typically relaunches the workflow. Agents that already completed return cached results, so the retry mostly redoes the failed stage; expect the cost to rise accordingly. That is the resumability at work, not a broken notebook.
  • Behavior and limits. A workflow runs up to 16 agents concurrently (fewer on machines with limited CPU cores) and at most 1,000 agents per run. The orchestration script itself can't touch your filesystem or shell; only the agents it spawns can. A stopped run is resumable within the same session; a new session starts it fresh.

We hand-roll a small logger here instead of reusing the folder's agent_visualizer helpers, because workflows emit TaskProgressMessage and TaskNotificationMessage events those helpers don't cover. The next cell defines the helpers we'll use for the run: run_agent() streams a query and prints a compact activity log, workflow_options() builds the ClaudeAgentOptions, and show_script() displays the orchestration script Claude generated.

# The Workflow tool result mentions the persisted script path and task ID in plain
# text; these regexes scrape it. A convenience for this demo, not a stable API.
SCRIPT_PATH_RE = re.compile(r"Script file: (.+?\.js)")
TASK_ID_RE = re.compile(r"Task ID: (\S+)")
async def run_agent(prompt: str, options: ClaudeAgentOptions) -> dict:
"""Stream a query through the Agent SDK and print a compact activity log.
Returns a dict with the final result text, the total cost, and - when a
workflow ran - the path of the orchestration script Claude generated.
"""
info = {"result": None, "cost_usd": None, "script_path": None}
last_tool_count = 0 # throttle progress lines
started = time.monotonic()
async for msg in query(prompt=prompt, options=options):
if isinstance(msg, AssistantMessage):
for block in msg.content:
if isinstance(block, TextBlock):
# Show the first line of Claude's narration
if narration := block.text.strip():
print(f"\nClaude: {narration.splitlines()[0]}")
elif isinstance(block, ToolUseBlock):
if block.name == "Workflow":
script = block.input.get("script", "")
n_lines = len(script.splitlines())
print(
f"\n[Workflow tool] Claude wrote a {n_lines}-line orchestration script"
)
else:
print(f" -> {block.name}")
elif isinstance(msg, UserMessage):
blocks = msg.content if isinstance(msg.content, list) else []
for block in blocks:
if not isinstance(block, ToolResultBlock):
continue
text = block.content if isinstance(block.content, str) else str(block.content)
if match := SCRIPT_PATH_RE.search(text):
info["script_path"] = match.group(1)
task = TASK_ID_RE.search(text)
task_id = task.group(1) if task else "?"
print(f"[Launched] Workflow running in the background (task {task_id})")
elif isinstance(msg, TaskProgressMessage):
# Progress arrives every few seconds; print a line every ~8 new agent tool calls
tools = msg.usage.get("tool_uses", 0)
if tools - last_tool_count >= 8:
last_tool_count = tools
tokens = msg.usage.get("total_tokens", 0)
seconds = msg.usage.get("duration_ms", 0) / 1000
print(
f" ... {tools:>3} agent tool calls | {tokens:>9,} tokens | {seconds:>4.0f}s"
)
elif isinstance(msg, TaskNotificationMessage):
print(f"[{msg.status.capitalize()}] {msg.summary}")
elif isinstance(msg, ResultMessage):
# A background workflow yields one result per turn: the launch turn, then the
# final turn after the workflow completes. Keep the latest and report once.
info["result"] = msg.result
info["cost_usd"] = msg.total_cost_usd
cost = f" | ${info['cost_usd']:.2f}" if info["cost_usd"] is not None else ""
minutes = (time.monotonic() - started) / 60
print(f"\n=== Run complete in {minutes:.1f} min{cost} ===")
return info
def show_script(info: dict) -> None:
"""Render the orchestration script Claude generated during a run."""
path = info.get("script_path")
if not path or not Path(path).exists():
print("No workflow script was generated in this run.")
return
display(Markdown(f"```javascript\n{Path(path).read_text()}\n```"))
def workflow_options() -> ClaudeAgentOptions:
"""ClaudeAgentOptions for a workflow-enabled agent working in the OrbitCart workspace."""
return ClaudeAgentOptions(
cwd=str(WORKSPACE),
model=MODEL,
allowed_tools=["Read", "Write", "Edit", "Glob", "Grep", "Workflow"],
permission_mode="acceptEdits",
max_turns=40,
setting_sources=[], # self-contained: don't load user/project Claude Code settings
)

Example: fact-check the investor update

The job: legal won't sign off on investor_update.md until every claim is traced to a source document. There are 10 claims and four source files.

Why a workflow: a single agent checking 10 claims accumulates every source document in its context and starts skimming by claim 7. "Double-check your findings" is also just an instruction, and under context pressure it gets skipped. The workflow below makes verification structural:

  1. Extract: one agent reads the draft and pulls out every factual claim
  2. Verify: one agent per claim, each reading the sources fresh in its own clean context
  3. Adversarial check: a skeptic agent challenges every verdict before it's accepted
  4. Report: one agent compiles the verdicts into a go/no-go report

This is the fan-out + adversarial verification pattern. Notice how much of the prompt below describes the shape of the work rather than the task itself. With workflows, the prompt describes the harness you want.

FACT_CHECK_PROMPT = """\
Use a workflow to fact-check the draft investor update at investor_update.md against
the source documents in sources/.
Structure the workflow exactly like this:
1. EXTRACT: one agent reads investor_update.md and extracts its ten numbered
highlights as structured output (claim number, claim text). Keep the draft's own
numbering 1-10 and treat each numbered highlight as exactly one claim, even when it
bundles two figures.
2. VERIFY: one agent per claim, running in parallel. Each verifier reads the source
documents in sources/ and returns a verdict as structured output:
- "confirmed" if a source directly supports the claim (quote the supporting line)
- "contradicted" if a source conflicts with it (quote the conflicting line and
state the correct figure)
- "unverifiable" if no source covers it
Verifiers must quote the exact lines they relied on. Pay attention to subtle
differences between what a source says and what the draft claims it says.
3. SKEPTIC: for every "confirmed" verdict, one skeptic agent re-reads the cited
source and tries to refute the confirmation. If the skeptic finds the citation
does not actually support the claim, the verdict changes to "contradicted".
4. REPORT: one final agent compiles a markdown fact-check report: a table of every
claim with its verdict and evidence, then a summary of what must be fixed before
the update can be sent. Return this report as the workflow result.
The working directory is already set to the folder containing these files. Refer to
every file by relative path (e.g. investor_update.md, sources/monthly_sales.csv) in
the script and in agent prompts; do not embed absolute paths.
"""
factcheck_info = await run_agent(FACT_CHECK_PROMPT, workflow_options())
-> Skill


[Workflow tool] Claude wrote a 79-line orchestration script
[Launched] Workflow running in the background (task wl0y94urk)


Claude: The fact-check workflow is running in the background (run ID `wf_1f07705a-65b`). It has four stages:

    ...   9 agent tool calls |    38,330 tokens |   12s

    ...  17 agent tool calls |    65,728 tokens |   19s

    ...  25 agent tool calls |    93,097 tokens |   27s

    ...  33 agent tool calls |   132,471 tokens |   35s

    ...  41 agent tool calls |   171,435 tokens |   43s

    ...  50 agent tool calls |   198,723 tokens |   52s

[Completed] Dynamic workflow "Extract, verify, skeptic-check, and report on claims in investor_update.md" completed


Claude: The workflow finished. Of the ten claims, four are contradicted, two are unverifiable, and four are confirmed (some with wording caveats). The skeptic upheld all four confirmations, so none were flipped to contradicted.

=== Run complete in 1.3 min | $0.60 ===
display(Markdown(factcheck_info["result"] or "_(no result returned)_"))
<IPython.core.display.Markdown object>

Check the verdicts against the answer key, the wrinkles we planted in the data:

ClaimPlanted truth
1. "$4.8M, up 42%"Contradicted. The CSV totals $4.61M for Q2, up 28% from Q1's $3.6M
4. "NPS of 71"Contradicted. The survey says 62
5. "99.99% uptime"Contradicted. The reliability report says 99.71%, with a 6-hour May incident
6. TechPedal quoteContradicted. The article says "one of the fastest-growing online cycling retailers", not "the fastest-growing"
7. Flash sale, 8. Support timesUnverifiable. No source covers either
2, 3, 9, 10Supported by a source

Claim 6 is the one worth dwelling on. A single rushed agent often glosses over the difference between "the fastest-growing" and "one of the fastest-growing." A dedicated verifier with nothing else in its context, then challenged by a skeptic, is much harder to slip past. That precision comes from the structure of the workflow rather than from a smarter model.

Don't be surprised if the workflow comes back stricter than our answer key on the supported claims. Claims 3, 9, and 10 are the kind a skeptic pass tends to challenge: the survey confirms the 12,400 figure but no source establishes a prior baseline for "grew" (claim 3); the press article says the company "recently expanded" into three categories without confirming the launches happened within Q2 (claim 9); and while no data was lost in May, a skeptic may object to calling a six-hour outage a "brief" interruption (claim 10). Whether your run confirms them or flags them, that's the adversarial check doing its job. An over-strict flag costs a minute of human review; an under-strict pass costs credibility with investors.

Reading the script Claude wrote

The most instructive artifact is the script itself, because it shows how the work was organized. The Workflow tool result included a path to the persisted script, and run_agent() captured it. As you read the script, note the schema option that forces verifiers to return structured verdicts, and the plain-JavaScript logic between phases: routing only the confirmed verdicts to skeptics costs zero tokens.

show_script(factcheck_info)
<IPython.core.display.Markdown object>

How to read a workflow script

Every workflow script uses the same building blocks. The full option set is documented in the Workflow tool entry of the Agent SDK reference, but you can learn most of it by mapping the common primitives to what you see above:

PrimitiveWhat it does
export const meta = {name, description, phases}Declares the workflow's name and phases; the progress UI groups agents under these phases
agent(prompt, options)Spawns one subagent with a clean context: it sees only the prompt string it's given, nothing else. Options can set a label, a phase, a JSON schema for structured output, and a model
parallel([...])Runs a batch of agents concurrently and waits for all of them (a barrier) before continuing
pipeline(items, stage1, stage2, ...)Runs each item through a sequence of stages independently, so item A can be in stage 2 while item B is still in stage 1
phase("...")Marks which phase the following agents belong to
Plain JavaScript between callsFiltering, deduplication, merging, and loops, all exact, instant, and free of token cost
return {...}Whatever the script returns is what comes back to your session

Three properties fall out of this design:

  1. The plan is enforced by code. The skeptic pass runs after the verifiers because the script's control flow sequences it that way. Nothing depends on Claude remembering an instruction.
  2. Claude's context stays clean. Every verdict and quoted source line lived in script variables. Only the final compiled report reached the session that launched the workflow.
  3. The script is yours. It's a file on disk. You can read it (we just did), edit it, save it into a project's .claude/workflows/ directory, and re-run it by name. The orchestration becomes a reusable asset for your team.

When to reach for a workflow

Dynamic workflows sit at the top of the difficulty curve; single agents and subagents remain the right tools below it. A reasonable decision guide:

Reach for...When...
A single agentThe task fits in one context window and doesn't need independent verification. Most tasks live here.
SubagentsYou need a few specialized workers (a researcher, a reviewer) and the lead agent should adapt the plan as results come in
A dynamic workflowThe task outgrows one context window (many items, many sources), needs verification you can't afford to skip, or is a process you'll repeat

Three cost-control habits worth keeping from this notebook:

  1. Be explicit about structure in the prompt. The harness you describe is the harness you get, including how much verification runs and which stages could use a cheaper model.
  2. Watch the per-run cost. The run above printed one. Workflows that verify everything cost more than workflows that verify nothing, and that dial is set in the prompt.
  3. Keep the data scale honest. We used 10 claims and four sources so this notebook runs in minutes. The same structure scales to hundreds of items. The script doesn't mind the size; your token budget does.

Cleanup

Remove the workspace this notebook created. Skip this cell if you want to poke around the files and the fact-check evidence first, and re-run the workspace-creation cell before running the fact-check again.

shutil.rmtree(WORKSPACE, ignore_errors=True)
print("Workspace removed.")
Workspace removed.

What you learned

Mapping back to the objectives from the introduction:

  • When to use a workflow: when the task outgrows one context window, when verification must be structural instead of optional, or when the orchestration is worth keeping. Single agents and subagents remain the right tool below that line.
  • How to trigger one from the Agent SDK: allow the Workflow tool in allowed_tools, ask for a workflow in the prompt, and stream the run (launch, progress events, completion) through query().
  • How to read the scripts Claude writes: meta declares phases, agent() spawns clean-context workers, parallel() is a barrier, pipeline() streams items through stages, and plain JavaScript handles the logic in between for free. The fact-check used fan-out + adversarial verification; the same primitives compose into pipelines, tournaments, and triage queues.
  • How to make a workflow reusable: the script is a file. Save it into a project's .claude/workflows/ directory, commit it, and anyone (or any agent) working in that project can re-run the same orchestration by name.

Next steps

  • Point the pattern at your own data. The fact-check workflow works on any claims-vs-sources problem: reports, marketing copy, documentation. The same structure (extract, verify in parallel, challenge, compile) carries to content migrations, triage queues, and "rank many things by judgment" problems.
  • Try a workflow in the Claude Code CLI, where you can watch runs interactively with /workflows and save them with a keystroke. See the dynamic workflows documentation.
  • Compare with the other orchestration approaches in this series: notebook 01 covers subagents in depth, and the Building Effective Agents patterns show the same orchestration ideas implemented directly against the Messages API.
  • Read the Anthropic engineering blog on multi-agent systems, How we built our multi-agent research system, for the research behind when multi-agent setups beat single agents and what they cost.
Was this page helpful?