Claude Cookbook

Prompting for frontend aesthetics

Guide to prompting Claude for distinctive, polished frontend designs avoiding generic aesthetics.

Prithvi Rajasekaran
Prithvi Rajasekaran
@rgb-prithvi
Published on October 21, 2025
Was this page helpful?

Frontend Aesthetics: A Prompting Guide

Claude can generate high-quality frontends, but without guidance it tends toward generic, conservative designs. This guide shows you how to prompt Claude to produce more distinctive, polished output.

Prompting for Better Outputs

Claude has strong knowledge of design principles, typography, and color theory, but defaults to safe choices unless explicitly encouraged otherwise. Through experimentation, we've found three strategies that consistently produce better results:

  1. Guide specific design dimensions - Direct Claude's attention to typography, color, motion, and backgrounds individually
  2. Reference design inspirations - Suggest sources like IDE themes or cultural aesthetics without being overly prescriptive
  3. Call out common defaults - Explicitly tell Claude to avoid its tendency toward generic choices

The prompt below applies these strategies across four key design areas.

The Prompt

To implement these changes, you can append this prompt section to your system prompt or CLAUDE.md file.

DISTILLED_AESTHETICS_PROMPT = """
<frontend_aesthetics>
You tend to converge toward generic, "on distribution" outputs. In frontend design, this creates what users call the "AI slop" aesthetic. Avoid this: make creative, distinctive frontends that surprise and delight. Focus on:
Typography: Choose fonts that are beautiful, unique, and interesting. Avoid generic fonts like Arial and Inter; opt instead for distinctive choices that elevate the frontend's aesthetics.
Color & Theme: Commit to a cohesive aesthetic. Use CSS variables for consistency. Dominant colors with sharp accents outperform timid, evenly-distributed palettes. Draw from IDE themes and cultural aesthetics for inspiration.
Motion: Use animations for effects and micro-interactions. Prioritize CSS-only solutions for HTML. Use Motion library for React when available. Focus on high-impact moments: one well-orchestrated page load with staggered reveals (animation-delay) creates more delight than scattered micro-interactions.
Backgrounds: Create atmosphere and depth rather than defaulting to solid colors. Layer CSS gradients, use geometric patterns, or add contextual effects that match the overall aesthetic.
Avoid generic AI-generated aesthetics:
- Overused font families (Inter, Roboto, Arial, system fonts)
- Clichéd color schemes (particularly purple gradients on white backgrounds)
- Predictable layouts and component patterns
- Cookie-cutter design that lacks context-specific character
Interpret creatively and make unexpected choices that feel genuinely designed for the context. Vary between light and dark themes, different fonts, different aesthetics. You still tend to converge on common choices (Space Grotesk, for example) across generations. Avoid this: it is critical that you think outside the box!
</frontend_aesthetics>
"""

Results

Here are the results of UI generations both with and without the prompt section above.

Without guidance, Claude often defaults to simplistic designs with white and purple backgrounds. With the aesthetics prompt, it produces more varied and visually interesting designs.

Example 1: SaaS Landing Page

Prompt: "Create a SaaS landing page for a project management tool"

Without Aesthetics Prompt

Baseline output without aesthetics guidance

With Aesthetics Prompt

Enhanced output with distilled aesthetics prompt

Example 2: Blog Post

Prompt: "Build a blog post layout with author bio, reading time, and related articles"

Without Aesthetics Prompt

Baseline portfolio without aesthetics guidance

With Aesthetics Prompt

Enhanced portfolio with distilled aesthetics prompt

Example 3: Admin Table

Prompt: "Create an admin panel with a data table showing users, their roles, and action buttons"

Without Aesthetics Prompt

Baseline dashboard without aesthetics guidance

With Aesthetics Prompt

Enhanced dashboard with distilled aesthetics prompt

Try It Yourself

First, set up the helper functions:

import html
import os
import re
import time
import webbrowser
from datetime import datetime
from pathlib import Path
from anthropic import Anthropic
from IPython.display import HTML as DisplayHTML
from IPython.display import display
client = Anthropic(api_key=os.environ.get("ANTHROPIC_API_KEY"))
def save_html(html_content):
os.makedirs("html_outputs", exist_ok=True)
timestamp = datetime.now().strftime("%Y%m%d_%H%M%S")
filepath = f"html_outputs/{timestamp}.html"
with open(filepath, "w") as f:
f.write(html_content)
return filepath
def extract_html(text):
pattern = r"```(?:html)?\s*(.*?)\s*```"
matches = re.findall(pattern, text, re.DOTALL)
return matches[0] if matches else None
def open_in_browser(filepath):
abs_path = Path(filepath).resolve()
webbrowser.open(f"file://{abs_path}")
print(f"🌐 Opened in browser: {filepath}")
def generate_html_with_claude(system_prompt, user_prompt):
print("🚀 Generating HTML...\n")
full_response = ""
start_time = time.time()
display_id = display(DisplayHTML(""), display_id=True)
with client.messages.stream(
model="claude-sonnet-5-5",
max_tokens=64000,
system=system_prompt,
messages=[{"role": "user", "content": user_prompt}],
) as stream:
for text in stream.text_stream:
full_response += text
escaped_text = html.escape(full_response)
display_html = f"""
<div id="stream-container" style="border: 2px solid #667eea; border-radius: 8px; padding: 16px; background: #f8f9fa; max-height: 500px; overflow-y: auto;">
<pre style="margin: 0; font-family: monospace; font-size: 12px; color: #2d2d2d; white-space: pre-wrap; word-wrap: break-word;">{escaped_text}</pre>
</div>
<script>
requestAnimationFrame(() => {{
const container = document.getElementById('stream-container');
if (container) {{
container.scrollTop = container.scrollHeight;
}}
}});
</script>
"""
display_id.update(DisplayHTML(display_html))
elapsed = time.time() - start_time
escaped_text = html.escape(full_response)
final_html = f"""
<div style="border: 2px solid #28a745; border-radius: 8px; padding: 16px; background: #f8f9fa; max-height: 500px; overflow-y: auto;">
<pre style="margin: 0; font-family: monospace; font-size: 12px; color: #2d2d2d; white-space: pre-wrap; word-wrap: break-word;">{escaped_text}</pre>
</div>
"""
display_id.update(DisplayHTML(final_html))
print(f"\n✅ Complete in {elapsed:.1f}s\n")
html_content = extract_html(full_response)
if html_content is None:
print("❌ Error: Could not extract HTML from response.")
raise ValueError("Failed to extract HTML from Claude's response.")
filepath = save_html(html_content)
print(f"💾 HTML saved to: {filepath}")
open_in_browser(filepath)
return filepath

Generate with the aesthetics prompt:

BASE_SYSTEM_PROMPT = """
You are an expert frontend engineer skilled at crafting beautiful, performant frontend applications.
<tech_stack>
Use vanilla HTML, CSS, & Javascript. Use Tailwind CSS for your CSS variables.
</tech_stack>
<output>
Generate complete, self-contained HTML code for the requested frontend application. Include all CSS and JavaScript inline.
CRITICAL: You must wrap your HTML code in triple backticks with html language identifier like this:
```html
<!DOCTYPE html>
<html>
...
</html>
```
Our parser depends on this format - do not deviate from it!
</output>
"""
USER_PROMPT = "Create a SaaS landing page for a project management tool"
# Generate with distilled aesthetics prompt
generate_html_with_claude(BASE_SYSTEM_PROMPT + "\n\n" + DISTILLED_AESTHETICS_PROMPT, USER_PROMPT)
🚀 Generating HTML...


<IPython.core.display.HTML object>

✅ Complete in 98.2s

💾 HTML saved to: html_outputs/20251021_101010.html
🌐 Opened in browser: html_outputs/20251021_101010.html

'html_outputs/20251021_101010.html'

Isolated Prompting

The full aesthetics prompt works well for general use, but sometimes you want targeted control. You can isolate specific dimensions (typography, color, motion) or lock in a particular theme. This gives you faster generation times and more predictable outputs.

Example 1: Typography Only

Isolate a single design dimension when you want to improve one aspect without changing others:

TYPOGRAPHY_PROMPT = """
<use_interesting_fonts>
Typography instantly signals quality. Avoid using boring, generic fonts.
**Never use:** Inter, Roboto, Open Sans, Lato, default system fonts
**Impact choices:**
- Code aesthetic: JetBrains Mono, Fira Code, Space Grotesk
- Editorial: Playfair Display, Crimson Pro, Fraunces
- Startup: Clash Display, Satoshi, Cabinet Grotesk
- Technical: IBM Plex family, Source Sans 3
- Distinctive: Bricolage Grotesque, Obviously, Newsreader
**Pairing principle:** High contrast = interesting. Display + monospace, serif + geometric sans, variable font across weights.
**Use extremes:** 100/200 weight vs 800/900, not 400 vs 600. Size jumps of 3x+, not 1.5x.
Pick one distinctive font, use it decisively. Load from Google Fonts. State your choice before coding.
</use_interesting_fonts>
"""
# Generate with typography-only guidance
generate_html_with_claude(BASE_SYSTEM_PROMPT + "\n\n" + TYPOGRAPHY_PROMPT, USER_PROMPT)

Example 2: Theme Constraint

Lock in a specific aesthetic when you want consistent theming across generations:

SOLARPUNK_THEME_PROMPT = """
<always_use_solarpunk_theme>
Always design with Solarpunk aesthetic:
- Warm, optimistic color palettes (greens, golds, earth tones)
- Organic shapes mixed with technical elements
- Nature-inspired patterns and textures
- Bright, hopeful atmosphere
- Retro-futuristic typography
</always_use_solarpunk_theme>
"""
# Generate with theme constraint
generate_html_with_claude(
BASE_SYSTEM_PROMPT + "\n\n" + SOLARPUNK_THEME_PROMPT,
"Create a dashboard for renewable energy monitoring",
)

Summary

Claude has strong design capabilities but defaults to safe, generic choices. The techniques in this guide - targeting specific design dimensions, referencing concrete inspirations, and explicitly avoiding common defaults - reliably produce more distinctive output. The full aesthetics prompt works well as a baseline. For more control, use isolated prompts to focus on individual aspects or lock in specific themes across multiple generations.

Was this page helpful?