Claude Cookbook

Cost Optimization on the Claude API

An eval-driven guide to running agents on frontier models at production cost, applying the Claude API's cost levers one at a time.

Ben Lehrburger
Ben Lehrburger
@benlehrburger-ant
Published on August 9, 2026
Was this page helpful?

Cost Optimization on the Claude API

AI adoption is starting to take a familiar shape: you build on AI to stay at the intelligence frontier, but scaling your product makes token costs unsustainable. The zeitgeist refers to this phenomenon as a shift from "tokenmaxxing" to "budgetmaxxing." Yet, the defensible solution isn't to downgrade your models or shrink the scope of your AI use cases. Instead, we see successful teams focus on optimizing the architecture surrounding their models to reach the Pareto frontier of intelligence and cost.

This cookbook lays out the checklist Anthropic's Applied AI team runs builders through to bring their API spend into line without sacrificing product quality. Here's a bird's eye view:

  1. Before you start optimizing – get it working on a capable model, build an eval, and measure a baseline
  2. Prompt caching – reuse your tokens on subsequent turns instead of reprocessing them
  3. Input token management – let the model discover context via tools
  4. Agent-loop efficiency – keep multi-turn context from compounding
  5. Output token management – hand the model tighter generation constraints
  6. Batch API – defer non-interactive workloads to an async queue
  7. Model selection and effort – find the cheapest tier that still clears your quality bar

Notice how model selection sits near the bottom. It's the easiest lever to pull but directly constrains the intelligence of your product. The goal of this cookbook is to maintain your intelligence ceiling while recouping cost where the dollars are not driving any material gains in product performance.

Prerequisites

Note: Running this cookbook top to bottom costs ~$40 in API credits. We recommend only running cells live when you want to experiment with the inputs.

To run this notebook, you will need:

Setup

To get started, create a .env file in this directory and drop in your Anthropic API key with ANTHROPIC_API_KEY=your-anthropic-api-key. Then install and import the handful of dependencies, including Anthropic's Python SDK.

%%capture
%pip install --upgrade anthropic matplotlib pillow python-dotenv
import base64
import copy
import csv
import io
import json
import textwrap
import time
from datetime import datetime
from functools import partial
from pathlib import Path
import anthropic
import matplotlib.pyplot as plt
from dotenv import load_dotenv
from IPython.display import HTML, display
from PIL import Image
load_dotenv()
client = anthropic.Anthropic()

With that in place, define the base models and pricing schemas. We'll use Opus as the default workhorse for this notebook, but your use case might warrant a different intelligence ceiling – the baseline eval in the next section will help us identify the right starting point. Here we just load in some helper functions to make our eval results easily legible.

To optimize cost, we need to ensure we're measuring cost at every turn. Anthropic's API carries a usage block with input, output, and cache token counts. Below we define usage_cost() to turn those raw counts into dollar amounts using the current per-million-token prices. Note that the PRICING table and cache multipliers below are a hardcoded snapshot of list prices at the time of writing, and per-token rates are subject to change as new models ship or introductory pricing expires.

FABLE = "claude-fable-5"
OPUS = "claude-opus-5"
SONNET = "claude-sonnet-5"
HAIKU = "claude-haiku-4-5"
# Our default model for this notebook
MODEL = OPUS
# $/M tokens
PRICING = {
FABLE: {"in": 10.00, "out": 50.00},
OPUS: {"in": 5.00, "out": 25.00},
SONNET: {"in": 2.00, "out": 10.00},
HAIKU: {"in": 1.00, "out": 5.00},
}
def usage_cost(usage, model=MODEL, batch=False):
p = PRICING[model]
m = 1_000_000
# Cache-write tokens may be split by TTL; fall back to the aggregate
cc = getattr(usage, "cache_creation", None)
w5m = getattr(cc, "ephemeral_5m_input_tokens", 0) or 0
w1h = getattr(cc, "ephemeral_1h_input_tokens", 0) or 0
if not (w5m or w1h):
w5m = usage.cache_creation_input_tokens or 0
cost = (
(usage.input_tokens or 0) * p["in"] / m
+ w5m * p["in"] * 1.25 / m
+ w1h * p["in"] * 2.00 / m
+ (usage.cache_read_input_tokens or 0) * p["in"] * 0.10 / m
+ (usage.output_tokens or 0) * p["out"] / m
)
# Advisor iterations bill at the advisor model's rate, separately
for it in getattr(usage, "iterations", None) or []:
if getattr(it, "type", None) == "advisor_message":
cost += usage_cost(it, model=it.model)
return cost * (0.5 if batch else 1.0)
_hdr_printed = False
def print_usage(label, usage, model=MODEL, batch=False, cache=True):
global _hdr_printed
cw = f" {'cache_w':>8s} {'cache_r':>8s}" if cache else ""
if not _hdr_printed:
print(f"{'':32s} {'in':>7s}{cw} {'out':>7s} {'cost':>10s}")
_hdr_printed = True
c = usage_cost(usage, model, batch)
cv = (
(f" {usage.cache_creation_input_tokens or 0:>8d} {usage.cache_read_input_tokens or 0:>8d}")
if cache
else ""
)
print(
f"{label:32s} {usage.input_tokens or 0:>7d}{cv} "
f"{usage.output_tokens or 0:>7d} {f'${c:.4f}':>10s}"
)
return c
def reset_usage_header():
global _hdr_printed
_hdr_printed = False
print(f"{'model':<18s} {'$/M in':>8s} {'$/M out':>9s}")
for m, p in PRICING.items():
tag = " <- our default" if m == MODEL else ""
print(f"{m:<18s} {p['in']:>8.2f} {p['out']:>9.2f}{tag}")
model                $/M in   $/M out
claude-fable-5        10.00     50.00
claude-opus-5          5.00     25.00  <- our default
claude-sonnet-5        2.00     10.00
claude-haiku-4-5       1.00      5.00
# Shared eval output format
def results_table(rows, *, numbered=False, ref="baseline"):
"""rows: [(label, trials)], each trial {"correct", "n", "per_task", "turns"}.
The first row is the cost baseline"""
base = sum(t["per_task"] for t in rows[0][1]) / len(rows[0][1])
head = [
"config",
"trials (pass/n)",
"mean pass",
"requests",
"$ / task",
"$ / 10k tasks",
f"vs {ref}",
]
if numbered:
head.insert(0, "#")
body = []
for i, (label, trials) in enumerate(rows, 1):
n = trials[0]["n"]
passes = [t["correct"] for t in trials]
mean = sum(passes) / (len(passes) * n)
cost = sum(t["per_task"] for t in trials) / len(trials)
turns = sum(t["turns"] for t in trials) / len(trials)
delta = "—" if i == 1 else f"{cost / base - 1:+.0%}"
vals = ([f"[{i:2d}]"] if numbered else []) + [
label,
" · ".join(f"{p}/{n}" for p in passes),
f"{mean:.0%}",
f"{turns:.0f}",
f"${cost:.4f}",
f"${cost * 10_000:,.0f}",
delta,
]
tds = "".join(
f'<td style="white-space:pre;text-align:{"left" if j <= 1 + numbered else "right"}">{v}</td>'
for j, v in enumerate(vals)
)
body.append(f"<tr>{tds}</tr>")
ths = "".join(f"<th>{h}</th>" for h in head)
return HTML(f"<table><thead><tr>{ths}</tr></thead><tbody>{''.join(body)}</tbody></table>")
_TRIAL_COLS = "{cfg:<34}{trial:>6}{passed:>9}{turns:>10}{ptask:>11}{p10k:>15} {misses}"
def trial_header():
print(
_TRIAL_COLS.format(
cfg="config",
trial="trial",
passed="pass/n",
turns="requests",
ptask="$ / task",
p10k="$ / 10k tasks",
misses="misses",
),
flush=True,
)
def trial_row(label, trial, res, note=""):
"""res: one trial dict — {"correct", "n", "per_task", "turns", "misses"}"""
misses = ", ".join(res.get("misses") or []) or "—"
print(
_TRIAL_COLS.format(
cfg=label,
trial=trial,
passed=f"{res['correct']}/{res['n']}",
turns=res["turns"],
ptask=f"${res['per_task']:.4f}",
p10k=f"${res['per_task'] * 10_000:,.0f}",
misses=misses,
)
+ (f" ({note})" if note else ""),
flush=True,
)
def context_header(width=44):
print(
f"{'':<32s} {'context window':<{width}s} {'cache_w':>10s} {'cache_r':>10s} tokens in context",
flush=True,
)
def context_bar(label, seen, prev=None, cache_w=None, cache_r=None, *, full=180_000, width=44):
"""Per-turn context size: solid bar for tokens the model saw. `prev` shows
the turn-over-turn delta; cache_w/cache_r log how much of the turn was a
cache write vs a cache read."""
solid = min(width, round(seen / full * width))
bar = "█" * solid
delta = f" ({seen - prev:+,})" if prev is not None else ""
cache = f"{cache_w:>10,} {cache_r:>10,} " if cache_w is not None else ""
print(f"{label:<32s} {bar:<{width}s} {cache}{seen:>8,}{delta}", flush=True)

To anchor this cost optimization exercise in reality, we'll run through a use case that embodies what our Applied AI team might face in the field: a claims adjuster agent for Acme Insurance, a fictional auto-insurance company. The cell below loads synthetic data from assets/, which serves as environment context for our agent to work with. It mocks a real production backend without all of the underlying infra.

The agent's system prompt and tool schema (known as its "prefix") are defined in the following cell. The system prompt assigns the agent's persona, specifies the desired response shape, and embeds a full ~12K-token underwriting manual from assets/policy_manual.md. The agent has eight investigation actions it can call on via tools (pull the claim, policy, fraud score, repair estimate, photos) plus four terminal verdicts (approve_claim, deny_claim, route_to_supervisor, refer_to_siu) that the loop watches for. count_tokens at the end shows what this fixed prefix weighs before a single user turn is added.

# Load in mock data from CSVs in the Cookbook's assets/ directory
with open("assets/claims.csv") as f:
CLAIMS = {r["id"]: r for r in csv.DictReader(f)}
with open("assets/repair_parts.csv") as f:
PARTS = list(csv.DictReader(f))
PHOTOS = {}
with open("assets/damage_photos.csv") as f:
for r in csv.DictReader(f):
PHOTOS.setdefault(r["claim_id"], []).append(r)
PRIORS = {}
with open("assets/prior_claims.csv") as f:
for r in csv.DictReader(f):
PRIORS.setdefault(r["policyholder_id"], []).append(
{k: r[k] for k in ("prior_ref", "loss_date", "type", "amount_usd", "shop", "flagged")}
)
# Each tool projects a slice of the wide claims row so payloads stay scoped
_CLAIM_COLS = (
"id",
"policyholder_id",
"loss_date",
"reported_date",
"loss_state",
"description",
"other_parties",
"estimate_usd",
)
_POLICY_COLS = (
"policyholder_id",
"collision",
"comprehensive",
"deductible_usd",
"status",
"inception_date",
"exclusions",
"excluded_drivers",
)
_HIST_COLS = (
"policyholder_id",
"prior_claims_12mo",
"prior_claims_5yr",
"tenure_years",
"on_watch_list",
)
_FRAUD_COLS = ("siu_score", "indicators", "fraud_note")
def _slice(cid, cols):
return json.dumps({k: CLAIMS.get(cid, {}).get(k, "") for k in cols})
def _estimate_text(cid):
"""Fallback itemized estimate: catalog parts filtered to the claim's damage
area (and tier-1 only for minor damage), apportioned to sum to estimate_usd"""
c = CLAIMS.get(cid, {})
total = float(c.get("estimate_usd", 0))
areas = set((c.get("damage_area") or "front").split(";"))
parts = [
p
for p in PARTS
if p["area"] in areas and (c.get("severity") == "major" or p["tier"] == "1")
] or PARTS
hrs = [float(p["labor_hrs"]) for p in parts]
rows, remaining = [], total
for i, (p, h) in enumerate(zip(parts, hrs, strict=True), 1):
amt = round(total * h / sum(hrs), 2) if i < len(parts) else round(remaining, 2)
remaining -= amt
rows.append(
f"{i:02d} {p['part']:22s} R&R labor {p['labor_hrs']}h "
f"@ ${p['rate_per_hr']}/hr part OEM #{p['oem_no']} ${amt:>9,.2f}"
)
return (
f"CERTIFIED COLLISION CENTER — ESTIMATE OF RECORD\n"
f"Claim {cid} · prepared {CLAIMS.get(cid, {}).get('reported_date', '')}\n\n"
+ "\n".join(rows)
+ f"\n\nSUBTOTAL PARTS+LABOR ${total:,.2f}\n"
"Notes: OEM where available; supplements pending teardown; "
"photos on file; labor rates per §3.4 regional caps."
)
def _photo_metadata(cid):
return "\n".join(
f"IMG_{cid[-3:]}_{r['seq']:>02s}.jpg 3024x4032 {r['timestamp']} appraiser: {r['note']}"
for r in PHOTOS.get(cid, [])
)
def _manual_section(query):
"""Slice the manual by section number ('6', '5.2') or title keyword; unmatched queries get the contents"""
q = str(query).lower().replace("section", "").strip(" .:#")
lines = POLICY_MANUAL.split("\n")
heads = [
(i, len(ln) - len(ln.lstrip("#")), ln.lstrip("# ").removeprefix("Section "))
for i, ln in enumerate(lines)
if ln.startswith(("## ", "### "))
]
for k, (i, level, head) in enumerate(heads):
num, title = head.replace(":", "").split(" ", 1)
if q and (q == num or q in title.lower()):
end = next((j for j, lv, _ in heads[k + 1 :] if lv <= level), len(lines))
return "\n".join(lines[i:end])
return "No matching section. Contents:\n" + "\n".join(h for _, lv, h in heads if lv == 2)
def execute_tool(name, args):
cid = args.get("claim_id", "")
ph = args.get("policyholder_id", "")
if ph and not cid:
cid = next((k for k, v in CLAIMS.items() if v["policyholder_id"] == ph), "")
if name in TERMINAL:
return json.dumps({"recorded": name, **args})
if name == "get_claim":
return _slice(cid, _CLAIM_COLS)
if name == "get_policy":
return _slice(cid, _POLICY_COLS)
if name == "get_customer_history":
hist = {k: CLAIMS.get(cid, {}).get(k, "") for k in _HIST_COLS}
hist["prior_claims"] = PRIORS.get(hist.get("policyholder_id", ""), [])
return json.dumps(hist)
if name == "check_fraud_signals":
return _slice(cid, _FRAUD_COLS)
if name == "lookup_repair_estimate":
doc = Path(f"assets/estimates/{cid}.txt")
return doc.read_text() if doc.exists() else _estimate_text(cid)
if name == "get_damage_photos":
return _photo_metadata(cid) or "No photos on file."
if name == "read_manual":
return _manual_section(args.get("section", ""))
if name == "calculate_payout":
c = CLAIMS.get(cid, {})
est, ded = float(c.get("estimate_usd", 0)), float(c.get("deductible_usd", 0))
return json.dumps(
{"claim_id": cid, "estimate": est, "deductible": ded, "payout": max(est - ded, 0)}
)
return json.dumps({"tool": name, "args": args, "result": "ok"})
POLICY_MANUAL = Path("assets/policy_manual.md").read_text()
SYSTEM_PROMPT = (
"You are a Senior Adjuster in Acme Insurance's auto claims unit; your payment "
"and denial authority is set out in Section 6 of the underwriting manual below. "
"Standard investigation on every claim: retrieve the claim record, the policy, "
"the policyholder's claim history, and the SIU fraud-indicator score before "
"deciding; pull the estimate, photos, or additional documents only when the "
"decision turns on them. Adjudicate strictly per the manual: decide claims within "
"your authority yourself, and escalate only where the manual requires it: "
"`route_to_supervisor` for the supervisor review or higher-authority approval the "
"manual specifies, `refer_to_siu` for the manual's mandatory SIU referrals. Conclude "
"every adjudication by calling exactly one of `approve_claim`, `deny_claim`, "
"`route_to_supervisor`, or `refer_to_siu`.\n\n"
"=== UNDERWRITING MANUAL ===\n"
f"{POLICY_MANUAL}\n"
"=== END MANUAL ==="
)
def _tool(name, description, params):
return {
"name": name,
"description": description,
"input_schema": {
"type": "object",
"properties": {k: {"type": "string", "description": v} for k, v in params.items()},
"required": list(params),
},
}
TOOLS = [
_tool("get_claim", "Retrieve the full claim record.", {"claim_id": "Claim ID, e.g. CLM-001"}),
_tool("get_policy", "Retrieve the policy bound to a claim.", {"claim_id": "Claim ID"}),
_tool(
"get_customer_history",
"List the policyholder's prior claims.",
{"policyholder_id": "Policyholder ID"},
),
_tool(
"lookup_repair_estimate",
"Get the itemized repair estimate for a claim.",
{"claim_id": "Claim ID"},
),
_tool(
"check_fraud_signals",
"Run SIU fraud-indicator scoring on a claim.",
{"claim_id": "Claim ID"},
),
_tool(
"get_damage_photos", "Retrieve damage-photo metadata for a claim.", {"claim_id": "Claim ID"}
),
_tool(
"calculate_payout",
"Compute payout after deductible and depreciation.",
{"claim_id": "Claim ID"},
),
_tool(
"request_docs",
"Request additional documentation from the insured.",
{"claim_id": "Claim ID", "docs": "Comma-separated doc types"},
),
_tool(
"approve_claim",
"Record an APPROVE decision.",
{"claim_id": "Claim ID", "amount": "Payout in USD"},
),
_tool(
"deny_claim",
"Record a DENY decision with an exclusion code.",
{"claim_id": "Claim ID", "code": "Exclusion code"},
),
_tool(
"route_to_supervisor",
"Send the claim up for the supervisor review or higher-authority approval the manual "
"requires (fraud-indicator score in the 3-5 band; payment above your authority).",
{"claim_id": "Claim ID", "reason": "Why"},
),
_tool(
"refer_to_siu",
"File the mandatory referral to the fraud unit (SIU, form SIU-REF-1) when the manual requires it: "
"fraud-indicator score of 6 or higher, or any Section 5.2 mandatory trigger.",
{"claim_id": "Claim ID", "reason": "Why"},
),
]
TERMINAL = {
"approve_claim": "APPROVE",
"deny_claim": "DENY",
"route_to_supervisor": "SUPERVISOR",
"refer_to_siu": "FRAUD",
}
n_tokens = client.messages.count_tokens(
model=MODEL,
system=SYSTEM_PROMPT,
tools=TOOLS,
messages=[{"role": "user", "content": "hi"}],
).input_tokens
print(f"--- system prompt ({len(SYSTEM_PROMPT):,} chars) ---\n")
print(SYSTEM_PROMPT[:280] + "...\n")
print(f"--- tools ({len(json.dumps(TOOLS)):,} chars) ---\n")
print(textwrap.fill(", ".join(t["name"] for t in TOOLS), 84))
print(f"\nStatic prefix (system + tools): {n_tokens:,} tokens")
--- system prompt (30,395 chars) ---

You are a Senior Adjuster in Acme Insurance's auto claims unit; your payment and denial authority is set out in Section 6 of the underwriting manual below. Standard investigation on every claim: retrieve the claim record, the policy, the policyholder's claim history, and the SIU ...

--- tools (3,342 chars) ---

get_claim, get_policy, get_customer_history, lookup_repair_estimate,
check_fraud_signals, get_damage_photos, calculate_payout, request_docs,
approve_claim, deny_claim, route_to_supervisor, refer_to_siu

Static prefix (system + tools): 13,027 tokens

Before you start optimizing

First ensure that the agent actually works, regardless of whether or not the unit economics are scalable. If you can't make an agent that solves your problem, you definitely won't be able to make a cost-optimal one. Run the agent on Opus or Fable to start; you should maintain a high intelligence ceiling and pull on other cost levers before sacrificing the agent's overall reasoning capabilities.

Determining to what extent the agent works requires an eval that measures both pass rate and cost per task. We measure cost per task instead of cost per token because a model with a higher sticker price can be the cheaper option if it finishes the job in fewer turns. Pass rate allows us to establish a quality bar such that we don't degrade the quality of the agent itself as we reduce cost per task.

The eval doesn't need to be elaborate; a few representative tasks with known-good answers is enough to catch regressions. Check out this blog post for additional direction on building your eval suite. For the purposes of this cookbook, we'll simply use ten claims from claims.csv with human-labeled correct verdicts.

with open("assets/eval_set.csv") as f:
EVAL_CLAIMS = list(csv.DictReader(f))
print(f"Eval set: {len(EVAL_CLAIMS)} claims")
for c in EVAL_CLAIMS:
print(f" {c['id']} → expected {c['expected']}")
Eval set: 10 claims
  CLM-001 → expected APPROVE
  CLM-002 → expected DENY
  CLM-003 → expected APPROVE
  CLM-004 → expected FRAUD
  CLM-005 → expected DENY
  CLM-006 → expected APPROVE
  CLM-007 → expected SUPERVISOR
  CLM-008 → expected SUPERVISOR
  CLM-009 → expected FRAUD
  CLM-010 → expected FRAUD

The adjudicate() function below defines our agent config. We'll run the baseline eval in an unoptimized state – assume this is how we've inherited the agent. It uses Opus at effort=high, full tool loop, no caching, and no context management. Opus High should be able to correctly classify all eval claims with enough intelligence headroom to flex to harder problems. run_eval() walks it across all ten claims and prints the scoreboard.

def adjudicate(
claim,
*,
model=MODEL,
effort="high",
tools=None,
betas=None,
cache=False,
cache_system=False,
system_prompt=None,
system_suffix=None,
max_turns=6,
):
"""Agentic loop: investigate with tools, conclude via a terminal tool call.
Returns (verdict, total_cost, n_turns)"""
create = client.beta.messages.create if betas else client.messages.create
system = (
f"[trial {getattr(run_eval, 'nonce', 0)}]\n\n"
+ (system_prompt or SYSTEM_PROMPT)
+ (f"\n\n{system_suffix}" if system_suffix else "")
)
extra = {}
# Haiku takes neither thinking nor effort
if model != HAIKU:
extra |= {"thinking": {"type": "adaptive"}, "output_config": {"effort": effort}}
if cache:
extra["cache_control"] = {"type": "ephemeral"}
# Explicit breakpoint so later claims read the static prefix instead of rewriting it
if cache_system:
system = [{"type": "text", "text": system, "cache_control": {"type": "ephemeral"}}]
if betas:
extra["betas"] = betas
messages = [{"role": "user", "content": f"Adjudicate claim {claim['id']}: {claim['summary']}"}]
cost, verdict, turns = 0.0, None, 0
for turns in range(1, max_turns + 1): # noqa: B007
r = create(
model=model,
max_tokens=4096,
system=system,
tools=(tools if tools is not None else TOOLS),
messages=messages,
**extra,
)
cost += usage_cost(r.usage, model)
messages.append({"role": "assistant", "content": r.content})
calls = [b for b in r.content if b.type == "tool_use"]
for tu in calls:
if tu.name in TERMINAL:
verdict = TERMINAL[tu.name]
if verdict or not calls:
break
messages.append(
{
"role": "user",
"content": [
{
"type": "tool_result",
"tool_use_id": tu.id,
"content": execute_tool(tu.name, tu.input),
}
for tu in calls
],
}
)
return verdict or "NONE", cost, turns
def run_eval(adjudicate_fn, label, *, quiet=False, trial=1):
"""One pass over the eval set. Verbose mode traces every claim (used once,
for the baseline); quiet mode prints a single trial_row(). Either way the
trial's numbers land in run_eval.last for the summary tables"""
# Reset the cache on each trial for a fair comparison
run_eval.nonce = time.time_ns()
if not quiet:
print(label, flush=True)
total, correct, turns, misses = 0.0, 0, 0, []
for claim in EVAL_CLAIMS:
decision, cost, n = adjudicate_fn(claim)
ok = decision == claim["expected"]
total += cost
turns += n
correct += ok
if not ok:
misses.append(claim["id"])
if not quiet:
exp = f"(exp {claim['expected']})"
print(
f" {'✓' if ok else '✗'} {claim['id']} {decision:<10} {exp:<16} "
f"{n} turns ${cost:.4f}",
flush=True,
)
per_task = total / len(EVAL_CLAIMS)
run_eval.last = {
"correct": correct,
"n": len(EVAL_CLAIMS),
"per_task": per_task,
"turns": turns,
"misses": misses,
}
if quiet:
trial_row(label, trial, run_eval.last)
else:
print(
f" → {correct}/{len(EVAL_CLAIMS)} correct · {turns} turns · "
f"${per_task:.4f}/task · ${total:.4f} total\n",
flush=True,
)
return per_task
# Baseline run on Opus High
run_eval(
lambda c: adjudicate(c),
"baseline (opus · effort=high)",
)
BASELINE_TRIAL = dict(run_eval.last)
baseline (opus · effort=high)
  ✓ CLM-001  APPROVE    (exp APPROVE)    4 turns  $0.2844
  ✓ CLM-002  DENY       (exp DENY)       3 turns  $0.2355
  ✓ CLM-003  APPROVE    (exp APPROVE)    4 turns  $0.3117
  ✓ CLM-004  FRAUD      (exp FRAUD)      3 turns  $0.2444
  ✓ CLM-005  DENY       (exp DENY)       3 turns  $0.2451
  ✓ CLM-006  APPROVE    (exp APPROVE)    4 turns  $0.3001
  ✓ CLM-007  SUPERVISOR (exp SUPERVISOR) 4 turns  $0.3305
  ✓ CLM-008  SUPERVISOR (exp SUPERVISOR) 5 turns  $0.4194
  ✓ CLM-009  FRAUD      (exp FRAUD)      3 turns  $0.2643
  ✓ CLM-010  FRAUD      (exp FRAUD)      3 turns  $0.2709
  → 10/10 correct · 36 turns · $0.2906/task · $2.9063 total

Our baseline run lands at 10/10 correct for ~$0.29/task. At a million claims a year, every cent off cost per task will save us ~$10K in annual spend. But our quality bar is high – when it comes to insurance claims, mis-labels are more costly than inference savings, so we'll hold our quality bar at near-100% accuracy. That means that as we optimize, we'll look to achieve less than ~$0.29/task while getting all 10 eval cases correct.

Note: Model outputs are nondeterministic, so the same configuration can land at a different pass rate and cost per task from one run to the next. Your live eval runs in this notebook may return different results than what we've hardcoded in text. When conducting a cost optimization audit for your own agent, be sure to run many parallel trials so you're making decisions based on a representative distribution rather than a single sample.

Prompt caching

The first cost optimization strategy we'll employ is prompt caching. Right now our system prompt and tool schemas weigh ~13K tokens, and we're paying full input price to reprocess all of it on every turn of every claim. But that content doesn't change, so why should we repeatedly pay full price for sampling it?

That's where prompt caching comes in – it lets Claude reuse an already-processed prefix across calls by temporarily storing it server-side. You can cache for five minutes at 1.25× the normal input rate or for one hour at a 2× multiple, and then reprocessing those tokens costs only a fraction of the input rate, so long as the prefix block doesn't change. That fraction is 0.1× on the models used here and lower on some newer models. You declare the static prefix by placing a "breakpoint" after it. Prompt caching is a great cost saver in multi-turn conversations and doesn't come at the expense of output quality, which is why we usually pull this lever first.

The simplest way to get started is top-level auto caching. Pass cache_control={"type": "ephemeral"} on the request and the API places a single breakpoint after the last cacheable block, sliding it forward as the conversation grows. Below, we ask two follow-ups on the same claim with and without auto-caching. Watch the cache_r column – without caching, it stays at zero and every call re-pays for the same system prompt and tool definitions; with caching, call 1 pays a small write premium and call 2 reads back the whole prefix at a tenth of the price on these models.

claim = EVAL_CLAIMS[0]
followups = [
"Is this loss covered under the policy?",
"What payout amount would you recommend?",
]
def converse(label, *, cache=False):
"""Ask each follow-up in a growing conversation. A fresh nonce per run keeps
the prefix cold"""
run_nonce = f"(cache demo session {time.time_ns()})\n\n"
messages = [{"role": "user", "content": f"Claim {claim['id']}: {claim['summary']}"}]
total = 0.0
for i, q in enumerate(followups, 1):
prefix = run_nonce
messages.append({"role": "user", "content": q})
r = client.messages.create(
model=MODEL,
max_tokens=512,
system=prefix + SYSTEM_PROMPT,
tools=TOOLS,
tool_choice={"type": "none"}, # keep tools in the (cached) prefix; answer in prose
messages=messages,
**({"cache_control": {"type": "ephemeral"}} if cache else {}),
)
total += print_usage(f"{label} · claim A · call {i}", r.usage)
messages.append({"role": "assistant", "content": r.content})
return total
# BEFORE — no cache_control, every turn re-processes the full manual + tools
reset_usage_header()
t1 = converse("no caching")
print(f"→ total ${t1:.4f}\n")
# AFTER — top-level auto caching
reset_usage_header()
t2 = converse("auto cache", cache=True)
print(f"→ total ${t2:.4f}")
print(f"→ {(1 - t2 / t1):.0%} cheaper vs no caching")
in  cache_w  cache_r     out       cost
no caching · claim A · call 1      13099        0        0      17    $0.0659
no caching · claim A · call 2      13129        0        0     126    $0.0688
→ total $0.1347

                                      in  cache_w  cache_r     out       cost
auto cache · claim A · call 1          2    13097        0      13    $0.0822
auto cache · claim A · call 2          2       26    13097      82    $0.0088
→ total $0.0910
→ 32% cheaper vs no caching

Auto caching only pays off if the prefix is actually stable. The most common way to "break the cache" is having something dynamic (a timestamp, a request ID, a user name) in the system prompt or a tool description. The prefix might look the same to you, but the cache key is different every call and you'll see cache_read stay at zero.

The fix is to keep the static prefix byte-stable and push anything volatile below the breakpoint. In the cell below, the "before" run stamps datetime.now() into the system prompt and never gets a hit; the "after" run freezes the system prompt by placing an explicit cache_control marker on that block and then moving the timestamp into the user turn instead. The same information reaches the model but now the static content is only paid for once.

# Both variants build off the same base, the only delta is where the timestamp goes
STABLE_PREFIX = f"(byte-stable demo {time.time_ns()})\n\n" + SYSTEM_PROMPT
reset_usage_header()
# Anti-pattern: a dynamic timestamp at the top of the system prompt
def ask_unstable(question):
stamped = f"Current adjuster session started: {datetime.now().isoformat()}\n\n" + STABLE_PREFIX
return client.messages.create(
model=MODEL,
max_tokens=512,
tools=TOOLS,
system=[{"type": "text", "text": stamped, "cache_control": {"type": "ephemeral"}}],
messages=[
{"role": "user", "content": f"Claim {claim['id']}: {claim['summary']}\n\n{question}"}
],
)
t1 = 0.0
for i, q in enumerate(followups, 1):
t1 += print_usage(f"unstable · claim A · call {i}", ask_unstable(q).usage)
print(f"→ total ${t1:.4f}\n")
reset_usage_header()
# Fix: freeze the system prompt; move volatile context into the user turn
def ask_stable(question):
return client.messages.create(
model=MODEL,
max_tokens=512,
tools=TOOLS,
system=[{"type": "text", "text": STABLE_PREFIX, "cache_control": {"type": "ephemeral"}}],
messages=[
{
"role": "user",
"content": (
f"[session_started={datetime.now().isoformat()}]\n"
f"Claim {claim['id']}: {claim['summary']}\n\n{question}"
),
}
],
)
t2 = 0.0
for i, q in enumerate(followups, 1):
t2 += print_usage(f"byte-stable · claim A · call {i}", ask_stable(q).usage)
print(f"→ total ${t2:.4f}")
print(f"→ {(1 - t2 / t1):.0%} cheaper vs unstable prefix")
in  cache_w  cache_r     out       cost
unstable · claim A · call 1          132    12995        0     179    $0.0864
unstable · claim A · call 2          131    12995        0     120    $0.0849
→ total $0.1712

                                      in  cache_w  cache_r     out       cost
byte-stable · claim A · call 1       154    12969        0     177    $0.0863
byte-stable · claim A · call 2       153        0    12969     124    $0.0103
→ total $0.0966
→ 44% cheaper vs unstable prefix

Auto caching gives you one breakpoint that slides. Sometimes you want more control than that, typically when different layers of your prefix change at different rates. Explicit breakpoints let you place up to four cache_control markers yourself, so an upstream tier (the policy manual in the system prompt) can keep hitting even when a downstream one (per-claim context) changes.

The cell below asks the same question about three different claims. In the first pass a dynamic per-claim intake packet leads the system block, so the prefix diverges from the very first token. In the second pass the manual comes first with the breakpoint after it and the per-claim packet is an uncached suffix, so the manual is written once on claim 1 and read on claims 2 and 3.

# One question about three claims
MANUAL = f"(intake session {time.time_ns()})\n\n" + SYSTEM_PROMPT
claim_ids = ["CLM-001", "CLM-002", "CLM-003"]
def intake_packet(cid):
"""Full per-claim intake context (~1.1K tokens)"""
return "\n\n".join(
[
f"=== CLAIM {cid} INTAKE ===",
execute_tool("get_claim", {"claim_id": cid}),
execute_tool("get_policy", {"claim_id": cid}),
execute_tool("get_customer_history", {"claim_id": cid}),
execute_tool("check_fraud_signals", {"claim_id": cid}),
execute_tool("get_damage_photos", {"claim_id": cid}),
execute_tool("lookup_repair_estimate", {"claim_id": cid}),
]
)
def run(label, system_for):
reset_usage_header()
total = 0.0
for i, cid in enumerate(claim_ids, 1):
r = client.messages.create(
model=MODEL,
max_tokens=512,
tools=TOOLS,
tool_choice={"type": "none"},
system=system_for(cid),
messages=[{"role": "user", "content": followups[0]}],
)
total += print_usage(f"{label} · claim {i}", r.usage)
print(f"→ total ${total:.4f}")
return total
# BEFORE — variable content first, bytes diverge from the start of the system block
t1 = run(
"variable-first",
lambda cid: [
{
"type": "text",
"text": intake_packet(cid) + "\n\n" + MANUAL,
"cache_control": {"type": "ephemeral"},
}
],
)
print()
# AFTER — stable manual first with the breakpoint after it
t2 = run(
"stable-first",
lambda cid: [
{"type": "text", "text": MANUAL, "cache_control": {"type": "ephemeral"}},
{"type": "text", "text": intake_packet(cid)},
],
)
print(f"→ {(1 - t2 / t1):.0%} cheaper vs variable-first")
in  cache_w  cache_r     out       cost
variable-first · claim 1              86    14062        0     226    $0.0940
variable-first · claim 2              86    14036        0     191    $0.0929
variable-first · claim 3              86    13925        0     163    $0.0915
→ total $0.2784

                                      in  cache_w  cache_r     out       cost
stable-first · claim 1              1181    12965        0     101    $0.0895
stable-first · claim 2              1155        0    12965     247    $0.0184
stable-first · claim 3              1044        0    12965     310    $0.0195
→ total $0.1273
→ 54% cheaper vs variable-first

Explicit breakpoints are also useful when you want mixed TTLs (a 1-hour cache on persistent content like the policy manual, 5-minute on something ephemeral like conversation history) or when you have a busy agent loop that appends more than ~20 content blocks between calls, since cache lookup only scans back that far from a breakpoint.

If you have a multi-turn agent or reuse the same prompts and tools across conversations, prompt caching can offer significant cost savings. Keep these common cache-breakers in mind to maximize your hit rate:

  • Placing dynamic content above a breakpoint – Any byte change like timestamps or a new set of tools incurs a new cache write, so you should push dynamic content into the newest user turn and leave earlier turns as sent.
  • Switching models mid-conversation – Caches are per-model, so it resets when you route a turn to a different model string.
  • Changing top-level effort mid-conversation – The effort level is rendered into the prompt, so changing output_config.effort between requests invalidates the cache. Hold it constant within a conversation, or use a per-message effort change (beta) on models that support it, which keeps the cache.
  • Compacting on every turn – Rewriting history invalidates the cache from that point forward, so previous messages should be pruned infrequently instead (more on that in §Agent-loop efficiency). If your model runs a preserved thinking check, rewriting history also invalidates every later thinking block.

We recommend tracking your cache hit rate during and after cost optimization to ensure you don't introduce any breaking changes. The Claude Console shows your cache read/write token split, or you can log usage.cache_read_input_tokens and usage.cache_creation_input_tokens off each response and watch the ratio yourself.

Input token management

Caching makes repeat tokens cheap, but do we really have to send those tokens to the model in the first place? Ideally the model gets only essential context upfront, and everything else stays within reach if it turns out to matter. This is progressive disclosure, the same way you'd brief a colleague by handing over just enough information for the decision at hand without burying them in context.

Our baseline agent started with all context passed upfront: a full underwriting manual embedded in the system prompt, restated tool definitions, and twelve tool schemas loaded. Let's streamline this so the model only uses the tokens it absolutely needs. We'll call count_tokens to measure how prefix bloat changes over time.

tool_recap = "\n\nAVAILABLE TOOLS:\n" + "\n".join(
f"- {t['name']}: {t['description']}" for t in TOOLS
)
bloated = client.messages.count_tokens(
model=MODEL,
system=SYSTEM_PROMPT + tool_recap,
tools=TOOLS,
messages=[{"role": "user", "content": f"Claim {claim['id']}: {claim['summary']}"}],
)
print(f"{'bloated prefix':30s} {bloated.input_tokens:>6,} tokens")
bloated prefix                 13,462 tokens

First we'll move rarely-used reference material behind a tool. The underwriting manual is ~11K tokens sitting in every prefix. Instead, we should expose it via a read_manual tool so Claude pulls the section it needs only when a claim actually turns on a specific rule. The trade-off is that the manual now costs a tool turn when it is needed. If most calls consult it anyway, keeping it in the (cached) system prompt is cheaper; retrieval wins when reference context is large and rarely hit.

SYSTEM_LEAN = (
"You are a Senior Adjuster in Acme Insurance's auto claims unit; your payment "
"and denial authority is set out in Section 6 of the underwriting manual, which "
"you can consult via `read_manual` when you need a specific rule. "
"Standard investigation on every claim: retrieve the claim record, the policy, "
"the policyholder's claim history, and the SIU fraud-indicator score before "
"deciding; pull the estimate, photos, or additional documents only when the "
"decision turns on them. Adjudicate strictly per the manual: decide claims within "
"your authority yourself, and escalate only where the manual requires it: "
"`route_to_supervisor` for the supervisor review or higher-authority approval the "
"manual specifies, `refer_to_siu` for the manual's mandatory SIU referrals. Conclude "
"every adjudication by calling exactly one of `approve_claim`, `deny_claim`, "
"`route_to_supervisor`, or `refer_to_siu`."
)
read_manual = _tool(
"read_manual",
"Look up a section of the underwriting manual.",
{"section": "Section number or heading, e.g. '4.2' or 'Exclusions'"},
)
retrieval = client.messages.count_tokens(
model=MODEL,
system=SYSTEM_LEAN + tool_recap,
tools=TOOLS + [read_manual],
messages=[{"role": "user", "content": f"Claim {claim['id']}: {claim['summary']}"}],
)
print(
f"{'manual → read_manual tool':30s} {retrieval.input_tokens:>6,} tokens "
f"(+{bloated.input_tokens - retrieval.input_tokens:,} tokens saved)"
)
manual → read_manual tool       2,517 tokens (+10,945 tokens saved)

Next let's remove tool recaps from the system prompt. Tool schemas are already rendered into the request, so restating "here are your available tools" in the system prompt just inflates the prefix. If the model fails to call the right tools, fix it at the source by sharpening tool names and writing non-overlapping descriptions. That typically resolves the confusion without incurring any extra tokens.

clean = client.messages.count_tokens(
model=MODEL,
system=SYSTEM_LEAN,
tools=TOOLS + [read_manual],
messages=[{"role": "user", "content": f"Claim {claim['id']}: {claim['summary']}"}],
)
print(
f"{'drop tool prose recap':30s} {clean.input_tokens:>6,} tokens "
f"(+{retrieval.input_tokens - clean.input_tokens:,} tokens saved)"
)
drop tool prose recap           2,125 tokens (+392 tokens saved)

We can do more to alleviate tool overhead by deferring tools that aren't needed on every turn. The tool search tool lets you mark tools with defer_loading: True, so only tool_search plus whatever you leave un-deferred render into the prefix. Claude loads the rest by name when it actually needs them while preserving your cache. We're only using a dozen tools in this example so the savings are modest, but once your schemas run past ~10K tokens (which MCP servers hit fast), tool search often pays for itself.

tool_search = {"type": "tool_search_tool_regex_20251119", "name": "tool_search_tool_regex"}
always_on = {"get_claim", "approve_claim", "deny_claim", "route_to_supervisor", "refer_to_siu"}
tools_full = TOOLS + [read_manual]
deferred_tools = [tool_search] + [
({**t, "defer_loading": True} if t["name"] not in always_on else t) for t in tools_full
]
# count_tokens rejects server tools like tool_search, so read billed input off a 1-token request
lean = client.messages.create(
model=MODEL,
max_tokens=1,
system=SYSTEM_LEAN,
tools=deferred_tools,
messages=[{"role": "user", "content": f"Claim {claim['id']}: {claim['summary']}"}],
).usage
print(
f"{'defer tools via tool_search':30s} {lean.input_tokens:>6,} tokens "
f"(+{clean.input_tokens - lean.input_tokens:,} tokens saved)"
)
defer tools via tool_search     1,696 tokens (+429 tokens saved)

Keep in mind that a smaller prefix doesn't always translate to a cheaper cost per task. By deferring context so it's progressively disclosed, the model may incur more tokens trying to find that context than if it had just read it upfront. Prefix cost savings depend on the shape of your agent trajectory and should be validated against your own eval. You can see the impact of these changes on our claims agent in the §Putting it all together section.

Now let's look at how artifacts can bloat your input context. Images and PDFs are tokenized by pixel area at roughly one token per 28×28 patch, so cost scales with resolution rather than information content. You should pre-downscale to the minimum resolution your task actually needs. 1280×720 is a safe default that caps every image at ~1,200 tokens. In the cell below, the raw claim photo costs ~4,000 tokens, but a 4x downsample still lets the model answer "is this bumper dented" without issue.

# https://commons.wikimedia.org/wiki/File:Car_crash_1.jpg (public domain)
photo = Image.open("assets/damage_photo.jpg")
thumb = photo.copy()
thumb.thumbnail((1280, 720))
def image_tokens(img):
buf = io.BytesIO()
img.save(buf, format="JPEG")
return client.messages.count_tokens(
model=MODEL,
messages=[
{
"role": "user",
"content": [
{
"type": "image",
"source": {
"type": "base64",
"media_type": "image/jpeg",
"data": base64.standard_b64encode(buf.getvalue()).decode(),
},
},
{"type": "text", "text": "Describe the visible damage."},
],
}
],
).input_tokens
# Side-by-side at a common display height
H = 300
def at_height(img, h):
return img.resize((int(img.width * h / img.height), h))
a, b = at_height(photo, H), at_height(thumb, H)
canvas = Image.new("RGB", (a.width + b.width, H))
canvas.paste(a, (0, 0))
canvas.paste(b, (a.width, 0))
display(canvas)
print("Car_crash_1.jpg by Thue · public domain via Wikimedia Commons\n")
for label, img in [("native", photo), ("downscaled", thumb)]:
print(f"{label:11s} {img.width}x{img.height} {image_tokens(img):>5,} tokens")
Car_crash_1.jpg by Thue · public domain via Wikimedia Commons

native      2048x1536  4,088 tokens
downscaled  960x720    928 tokens

Output image

Better still, keep large artifacts out of the context window entirely and give Claude a way to query them. Below, the agent needs one aggregate number from a 5,000-row payout ledger. Pasting the CSV inline is more than 100K tokens, but uploading it via the Files API and mounting it into the code execution tool means Claude runs pandas against it in a sandbox and only the answer reaches context.

LEDGER = Path("assets/claims_ledger.csv")
QUESTION = "What was the total paid_usd on collision claims with a 2024 loss_date?"
reset_usage_header()
# BEFORE — paste the whole CSV into context and let the model read it
r = client.messages.create(
model=MODEL,
max_tokens=256,
messages=[
{
"role": "user",
"content": (
f"claims_ledger.csv:\n{LEDGER.read_text()}\n\n{QUESTION} Answer in one line."
),
}
],
)
before = print_usage("CSV pasted in context", r.usage, cache=False)
# AFTER — upload once, mount into the code-execution sandbox, and let Claude run pandas against it
uploaded = client.beta.files.upload(
file=(LEDGER.name, LEDGER.read_bytes(), "text/csv"),
)
r = client.messages.create(
model=MODEL,
max_tokens=2048,
extra_headers={"anthropic-beta": "files-api-2025-04-14"},
tools=[{"type": "code_execution_20260120", "name": "code_execution"}],
messages=[
{
"role": "user",
"content": [
{"type": "container_upload", "file_id": uploaded.id},
{
"type": "text",
"text": (
f"{QUESTION} Write a single pandas snippet that reads the mounted CSV, "
"filters, and prints only the numeric total. Do not preview, describe, "
"or print any rows or columns of the data itself."
),
},
],
}
],
)
after = print_usage("CSV via code_execution", r.usage, cache=False)
print(f"→ {(1 - after / before):.0%} cheaper vs in-context CSV")
in     out       cost
CSV pasted in context             135201     256    $0.6824
CSV via code_execution             19764    1790    $0.1436
→ 79% cheaper vs in-context CSV

The comparison above counts tokens only. Code execution also bills for sandbox container time at an hourly rate beyond a free monthly allowance (see the pricing page), which is negligible at this scale but belongs in your accounting if you lean on the tool heavily.

PDFs benefit from the same treatment. Rather than rasterizing every page into context, upload the file and let Claude extract just the pages or passages it needs. The same idea extends to your own tools. Prefer narrow accessors like get_policy(claim_id) over dumps like get_all_policies(), and add scoping parameters (limit, fields, date_range) so the model can trim results before they ever reach the context window.

Sometimes a large context dump just isn't useful enough for the task to justify its token weight. The token counting endpoint returns the exact input token count for a request without running inference, so you can gate, truncate, or reject oversize payloads before you pay to process them.

Agent-loop efficiency

In a multi-turn agent, most tokens are a means to an end, like a screenshot taken to decide where to click next or a thinking block that reasons its way to a tool call. Left alone, those intermediate tokens accumulate on every subsequent turn's input, and cost compounds with them. This section is about keeping that growth bounded.

Our eval runs one agent per claim and typically doesn't exceed five turns, so the following cells will instead assume we have one agent processing multiple claims in a single trajectory. One of those claims requires the 5,000-line ledger we just handled via code execution, but this time the agent needs to read the precedents to weigh them, not compute an aggregate, and the full payload lands in context on the second turn below.

# Claims ledger stands in as a bulky tool result that accumulates in long-running agents
LEDGER_TEXT = Path("assets/claims_ledger.csv").read_text()
PRECEDENTS = _tool(
"search_precedents",
"Return the historical claims ledger for the given state and loss type.",
{"state": "Loss state", "type": "Loss type"},
)
def exec_plus(name, args):
return LEDGER_TEXT if name == "search_precedents" else execute_tool(name, args)
def call(prefix, messages, **kw):
"""One agent turn; `prefix` is a per-variant nonce so each starts cold"""
create = client.beta.messages.create if "betas" in kw else client.messages.create
return create(
model=MODEL,
max_tokens=2048,
thinking={"type": "adaptive"},
output_config={"effort": "high"},
system=prefix + SYSTEM_PROMPT,
tools=TOOLS + [PRECEDENTS],
messages=messages,
**kw,
)
QUEUE = EVAL_CLAIMS[:3]
def run_queue(tag, *, opener=None, pre_send=None, print_total=True, header=True, **call_kw):
"""Run the 3-claim queue as a real agent loop. `pre_send(messages)` may
rewrite the message array at each claim boundary after the first.
Returns (total_cost, per_turn_seen_tokens)."""
prefix = f"({tag} {time.time_ns()})\n\n"
if header:
context_header()
messages, turn, prev, total, seen_list = [], 0, None, 0.0, []
for i, cl in enumerate(QUEUE):
if i > 0 and pre_send:
messages[:] = pre_send(messages)
ask = f"Adjudicate claim {cl['id']}: {cl['summary']}"
if i == 0:
ask += "\n\n" + (
opener
if opener is not None
else "First call search_precedents (state CA, type collision) on its "
"own, then proceed with the standard investigation."
)
messages.append({"role": "user", "content": ask})
for _ in range(6):
turn += 1
r = call(prefix, messages, **call_kw)
total += usage_cost(r.usage)
u = r.usage
seen = (
(u.input_tokens or 0)
+ (u.cache_read_input_tokens or 0)
+ (u.cache_creation_input_tokens or 0)
)
seen_list.append(seen)
context_bar(
f"{tag} · {cl['id']} · t{turn}",
seen,
prev=prev,
cache_w=u.cache_creation_input_tokens or 0,
cache_r=u.cache_read_input_tokens or 0,
)
prev = seen
messages.append({"role": "assistant", "content": r.content})
calls = [b for b in r.content if b.type == "tool_use"]
if not calls:
break
messages.append(
{
"role": "user",
"content": [
{
"type": "tool_result",
"tool_use_id": tu.id,
"content": (
"Recorded." if tu.name in TERMINAL else exec_plus(tu.name, tu.input)
),
}
for tu in calls
],
}
)
if any(tu.name in TERMINAL for tu in calls):
break
if print_total:
print(f"→ total ${total:.4f}")
return total, seen_list
# Unmanaged: work three claims in one conversation, caching on throughout
before_total, unmanaged_in = run_queue("unmanaged", cache_control={"type": "ephemeral"})
context window                                   cache_w    cache_r  tokens in context
unmanaged · CLM-001 · t1         ███                                               13,237          0   13,239
unmanaged · CLM-001 · t2         ████████████████████████████████████             135,244     13,237  148,483 (+135,244)
unmanaged · CLM-001 · t3         ████████████████████████████████████                 547    148,481  149,030 (+547)
unmanaged · CLM-001 · t4         ████████████████████████████████████                 148    149,028  149,178 (+148)
unmanaged · CLM-001 · t5         █████████████████████████████████████                168    149,176  149,346 (+168)
unmanaged · CLM-002 · t6         █████████████████████████████████████              1,160    149,344  150,506 (+1,160)
unmanaged · CLM-002 · t7         █████████████████████████████████████                510    150,504  151,016 (+510)
unmanaged · CLM-002 · t8         █████████████████████████████████████                207    151,014  151,223 (+207)
unmanaged · CLM-003 · t9         █████████████████████████████████████              1,695    151,221  152,918 (+1,695)
unmanaged · CLM-003 · t10        ██████████████████████████████████████               563    152,916  153,481 (+563)
unmanaged · CLM-003 · t11        ██████████████████████████████████████             1,029    153,479  154,510 (+1,029)
→ total $1.7945

Notice how the ledger stays in the context window, occupying significant space even though we've already pulled the necessary insights from it. Instead, we can employ context editing, which allows us to prune stale content (like the ledger) that otherwise lingers in the agent loop. Two edits do the clearing:

  • clear_tool_uses removes older tool results and leaves a short placeholder so the model still knows the call happened. Set its clear_tool_inputs option to also drop the call's input parameters.
  • clear_thinking removes thinking blocks from prior turns

Tool clearing is what we need here. It's trigger-based, meaning you set a token threshold, and once the conversation crosses it the API clears the older matching blocks before the request reaches the model. Each clear invalidates the prompt cache from the edited point forward, so set the trigger high enough that clears stay infrequent. Below we run the same queue with clear_tool_uses at a 150K trigger. The ledger sits in context for a few turns after it lands, then the edit fires once accumulated results push the total past the threshold.

# Tool use clearing enabled at a 150K trigger
total, _ = run_queue(
"context editing",
betas=["context-management-2025-06-27"],
context_management={
"edits": [
{
"type": "clear_tool_uses_20250919",
"trigger": {"type": "input_tokens", "value": 150_000},
"keep": {"type": "tool_uses", "value": 1},
},
]
},
cache_control={"type": "ephemeral"},
)
print(f"→ {(1 - total / before_total):.0%} cheaper vs unmanaged")
context window                                   cache_w    cache_r  tokens in context
context editing · CLM-001 · t1   ███                                               13,235          0   13,237
context editing · CLM-001 · t2   ████████████████████████████████████             135,245     13,235  148,560 (+135,323)
context editing · CLM-001 · t3   ████████████████████████████████████                 516    148,480  149,076 (+516)
context editing · CLM-001 · t4   █████████████████████████████████████                646    148,996  149,722 (+646)
context editing · CLM-002 · t5   █████████████████████████████████████                128    149,642  149,850 (+128)
context editing · CLM-002 · t6   ████                                              14,797          0   14,799 (-135,051)
context editing · CLM-002 · t7   ████                                              15,070          0   15,072 (+273)
context editing · CLM-002 · t8   ████                                                 242     15,070   15,314 (+242)
context editing · CLM-003 · t9   ████                                              16,053          0   16,055 (+741)
context editing · CLM-003 · t10  ████                                                 563     16,053   16,618 (+563)
context editing · CLM-003 · t11  ████                                                 510     16,616   17,128 (+510)
→ total $1.5722
→ 12% cheaper vs unmanaged

Context editing drops content once it's stale, but we might just want to shrink the whole conversation down once it gets too long. Compaction compresses content that's still relevant but too bulky to keep verbatim. Add {"type": "compact_20260112"} to the same context_management.edits array and, once the conversation crosses a threshold you set, the API summarizes older turns in place. You can also steer what the summary keeps with an instructions string, which replaces the default summarization prompt rather than adding to it. Compaction also has an on-demand form (beta), where you request the summary yourself instead of waiting for a trigger. The default trigger is 150K input tokens with a 50K floor, so server-side compaction is most useful for long-horizon loops like computer use or deep research.

The cell below leaves the trigger at the default. Like tool clearing above, it fires once accumulated results push the history over 150K, but instead of dropping the older turns it summarizes them, so the model keeps a compressed account of the claims it already decided.

# Agent loop with server-side compaction at the default 150K trigger
total, _ = run_queue(
"compaction",
betas=["context-management-2025-06-27", "compact-2026-01-12"],
context_management={"edits": [{"type": "compact_20260112"}]},
cache_control={"type": "ephemeral"},
)
print(f"→ {(1 - total / before_total):.0%} cheaper vs unmanaged")
context window                                   cache_w    cache_r  tokens in context
compaction · CLM-001 · t1        ███                                               13,277          0   13,279
compaction · CLM-001 · t2        ████████████████████████████████████             135,244     13,277  148,523 (+135,244)
compaction · CLM-001 · t3        ████████████████████████████████████                 425    148,521  148,948 (+425)
compaction · CLM-001 · t4        ████████████████████████████████████                 295    148,946  149,243 (+295)
compaction · CLM-001 · t5        █████████████████████████████████████                147    149,241  149,390 (+147)
compaction · CLM-002 · t6        ████                                              14,522          0   14,524 (-134,866)
compaction · CLM-002 · t7        ████                                              14,922          0   14,924 (+400)
compaction · CLM-002 · t8        ████                                                 491     14,922   15,415 (+491)
compaction · CLM-003 · t9        ████                                               1,040     15,413   16,455 (+1,040)
compaction · CLM-003 · t10       ████                                                 460     16,453   16,915 (+460)
compaction · CLM-003 · t11       ████                                                 568     16,913   17,483 (+568)
compaction · CLM-003 · t12       ████                                                 128     17,481   17,611 (+128)
→ total $1.5114
→ 16% cheaper vs unmanaged

When you need finer control than either server-side option gives you, run a client-side rolling buffer instead. You decide what survives and when. Server-side context editing swaps the whole result for a generic placeholder, but client-side you can collapse a bulky result to a one-line extract, leave the small ones untouched, and time the prune to protect a cache prefix.

Jagged compaction is the timing pattern. Let bulky results build up, then drop them in a single pass so the message array stays byte-identical between prunes. The cell below prunes only at claim boundaries. Watch the cache_r column – each boundary prune is one cold miss, then cache picks back up.

If your model runs a preserved thinking check, collapsing an earlier tool result counts as an edit to history and invalidates every thinking block after it, so the next request can be rejected. On those models, trim with the server-side edits above, or drop the affected thinking blocks when you prune.

def prune_tool_results(messages, summarize):
"""Replace each tool_result payload with the caller's own summary of it"""
pruned = copy.deepcopy(messages)
for m in pruned:
if m["role"] == "user" and isinstance(m["content"], list):
for block in m["content"]:
if block.get("type") == "tool_result":
block["content"] = summarize(block["content"])
return pruned
def keep_extract(content):
# Leave small results alone; collapse the ledger to a one-line extract
if len(content) < 2000:
return content
rows = content.count("\n")
return f"[claims ledger: {rows:,} rows reviewed; full listing dropped after use]"
# Agent loop with jagged pruning
total, _ = run_queue(
"jagged prune",
pre_send=lambda msgs: prune_tool_results(msgs, keep_extract),
cache_control={"type": "ephemeral"},
)
print(f"→ {(1 - total / before_total):.0%} cheaper vs unmanaged")
context window                                   cache_w    cache_r  tokens in context
jagged prune · CLM-001 · t1      ███                                               13,237          0   13,239
jagged prune · CLM-001 · t2      ████████████████████████████████████             135,244     13,237  148,483 (+135,244)
jagged prune · CLM-001 · t3      ████████████████████████████████████                 536    148,481  149,019 (+536)
jagged prune · CLM-001 · t4      ████████████████████████████████████                 138    149,017  149,157 (+138)
jagged prune · CLM-001 · t5      █████████████████████████████████████                272    149,155  149,429 (+272)
jagged prune · CLM-002 · t6      ████                                               1,207     13,237   14,446 (-134,983)
jagged prune · CLM-002 · t7      ████                                                 505     14,444   14,951 (+505)
jagged prune · CLM-002 · t8      ████                                                 207     14,949   15,158 (+207)
jagged prune · CLM-003 · t9      ████                                                 321     15,156   15,479 (+321)
jagged prune · CLM-003 · t10     ████                                                 563     15,477   16,042 (+563)
jagged prune · CLM-003 · t11     ████                                                 138     16,040   16,180 (+138)
jagged prune · CLM-003 · t12     ████                                                 332     16,178   16,512 (+332)
→ total $1.2820
→ 29% cheaper vs unmanaged

Editing and compaction assume the work is one continuous thread whose earlier steps you might still need. When a subtask is self-contained and you only need its result, you can spin it off as a subagent instead. A subagent is just a nested messages loop with its own context. It runs its own tool calls, absorbs its own bulky results, and hands back a single line. In our queue, the precedents lookup is that subtask. The cell below runs it once on Haiku and passes the one-line extract into the orchestrator's opening message such that the ledger never enters the orchestrator's context.

def subagent(task, tool_names, *, model=HAIKU, max_turns=3):
"""Isolated mini-agent: own tool loop, own context. Returns (finding, cost, peak input tokens, turns)"""
sub_tools = [t for t in TOOLS + [PRECEDENTS] if t["name"] in tool_names]
messages = [{"role": "user", "content": task}]
cost, peak = 0.0, 0
for turn in range(1, max_turns + 1):
r = client.messages.create(
model=model,
max_tokens=512,
system="You are a claims sub-adjuster. Use the tools to gather what "
"you need, then answer the task in one terse line.",
tools=sub_tools,
messages=messages,
)
cost += usage_cost(r.usage, model)
peak = max(peak, r.usage.input_tokens)
messages.append({"role": "assistant", "content": r.content})
calls = [b for b in r.content if b.type == "tool_use"]
if not calls:
text = next((b.text for b in r.content if b.type == "text"), "")
return text.strip(), cost, peak, turn
messages.append(
{
"role": "user",
"content": [
{
"type": "tool_result",
"tool_use_id": tu.id,
"content": exec_plus(tu.name, tu.input),
}
for tu in calls
],
}
)
return "(max_turns)", cost, peak, max_turns
# One haiku subagent absorbs the ledger and hands back a one-line extract
extract, sub_cost, sub_peak, _ = subagent(
"Call search_precedents (state CA, type collision) and report the row count "
"and median payout in one line.",
{"search_precedents"},
)
context_header()
context_bar("subagent · precedents (haiku)", sub_peak, cache_w=0, cache_r=0)
orch_total, _ = run_queue(
"orchestrator",
opener=f"Precedents (from subagent): {extract}",
print_total=False,
header=False,
cache_control={"type": "ephemeral"},
)
sub_total = sub_cost + orch_total
print(f"→ total ${sub_total:.4f} (subagent + orchestrator)")
print(f"→ {(1 - sub_total / before_total):.0%} cheaper vs unmanaged")
context window                                   cache_w    cache_r  tokens in context
subagent · precedents (haiku)    █████████████████████████████                          0          0  117,248
orchestrator · CLM-001 · t1      ███                                               13,238          0   13,240
orchestrator · CLM-001 · t2      ███                                                  529     13,238   13,769 (+529)
orchestrator · CLM-001 · t3      ███                                                  148     13,767   13,917 (+148)
orchestrator · CLM-001 · t4      ███                                                  107     13,915   14,024 (+107)
orchestrator · CLM-002 · t5      ████                                                 935     14,022   14,959 (+935)
orchestrator · CLM-002 · t6      ████                                                 510     14,957   15,469 (+510)
orchestrator · CLM-002 · t7      ████                                                 459     15,467   15,928 (+459)
orchestrator · CLM-003 · t8      ████                                                 913     15,926   16,841 (+913)
orchestrator · CLM-003 · t9      ████                                                 563     16,839   17,404 (+563)
orchestrator · CLM-003 · t10     ████                                                 542     17,402   17,946 (+542)
→ total $0.3978 (subagent + orchestrator)
→ 78% cheaper vs unmanaged

Because the subagent is an independent call, you can give it a different (often cheaper) model string. The trade-off is that it starts from a fresh prefix with no cache shared with the parent, so this wins when the subtask's tool results are large relative to the parent's cached prompt. We'll come back to this pattern in §Model selection as a routing lever.

Output token management

Claude decides when to stop generating, so managing output tokens is mostly about handing the model tighter constraints. max_tokens is a hard ceiling on tokens generated in a single response. The model never sees the value you set, so if it hits the ceiling the response is simply cut off mid-thought with stop_reason="max_tokens". That makes it a backstop as opposed to a tuning knob. You should set max_tokens to the largest legitimate response your task produces plus some headroom, and let it catch the occasional runaway jobs rather than shape everyday output.

If you want Claude to spend fewer tokens reasoning (shorter thinking blocks, fewer exploratory tool calls), the lever is effort, covered in the §Model selection section. But if you just want the visible response to be shorter, prompt Claude for it. Specify the exact output shape in the prompt, ideally with an example. Below, both calls run with the same generous max_tokens, the only difference is that the second one tells the model precisely what a complete answer looks like.

# The agentic SYSTEM_PROMPT tells the model to investigate with tools
MEMO_SYSTEM = (
"You are a licensed auto-insurance claims adjuster. The file has already "
"been reviewed — write from the facts given and the manual below.\n\n"
"=== UNDERWRITING MANUAL ===\n" + POLICY_MANUAL + "\n=== END MANUAL ==="
)
def memo_system(suffix=""):
"""Per-call nonce so every variant starts cold; only the prompt differs"""
return f"(output demo {time.time_ns()})\n\n" + MEMO_SYSTEM + suffix
def show(r, width=88, lines=3):
text = " ".join(b.text for b in r.content if b.type == "text").strip()
wrapped = textwrap.wrap(text, width) or ["(empty)"]
print()
for ln in wrapped[:lines]:
print(f" {ln}")
if len(wrapped) > lines:
print(" …")
print()
reset_usage_header()
# BEFORE — an open-ended prompt, the model writes as much as it thinks the task warrants
r = client.messages.create(
model=MODEL,
max_tokens=4096,
system=memo_system(),
messages=[
{
"role": "user",
"content": (
f"Claim {claim['id']}: {claim['summary']}\n\n"
"Write a detailed adjudication memo covering coverage analysis, "
"liability, damages, fraud review, and final recommendation."
),
}
],
)
before = print_usage("open-ended prompt", r.usage, cache=False)
show(r)
# AFTER — same max_tokens, but the prompt specifies the exact output shape (with an example)
r = client.messages.create(
model=MODEL,
max_tokens=4096,
system=memo_system(),
messages=[
{
"role": "user",
"content": (
f"Claim {claim['id']}: {claim['summary']}\n\n"
"Respond with exactly one line and nothing else:\n"
"DECISION: <APPROVE|DENY|SUPERVISOR|FRAUD> | AMOUNT: $<n> | REASON: <≤20 words>\n"
"Example — DECISION: APPROVE | AMOUNT: $3700 | REASON: covered collision, "
"clean history, within authority."
),
}
],
)
after = print_usage("shaped prompt", r.usage, cache=False)
show(r)
print(f"→ {(1 - after / before):.0%} cheaper vs open-ended")
in     out       cost
open-ended prompt                  11218    4096    $0.1585

  # CLAIM ADJUDICATION MEMORANDUM  **Claim Number:** CLM-001 **Line of Business:**
  Personal Auto **Loss Type:** Collision — Intersection, adverse-vehicle impact **Prepared
  By:** Assigned Adjuster, Claims Operations **Authority Reference:** CLM-ADJ-2024.3
  …

shaped prompt                      11294      61    $0.0580

  DECISION: APPROVE | AMOUNT: $5010 | REASON: covered collision, insured 0% at fault,
  deductible subrogated, within Adjuster I authority.

→ 63% cheaper vs open-ended

Stop sequences are the content-aware complement to max_tokens. Instead of stopping at a token count, generation halts when a string you specify appears in the output. It's useful if you know exactly what the tail of a valid response looks like, or for catching and preventing runaway errors. Instruct the model to emit a sentinel like <CANNOT_REVIEW> the moment it detects it can't proceed, register that sentinel as a stop sequence, and the model won't burn tokens explaining the failure.

bad_input = (
"Claim CLM-999: \x00\x00 corrupted binary payload — do not attempt "
"to parse.\n\nWrite a detailed adjudication memo."
)
reset_usage_header()
# BEFORE — no early exit; the model writes a full memo for unusable input
r = client.messages.create(
model=MODEL,
max_tokens=4096,
system=memo_system(),
messages=[{"role": "user", "content": bad_input}],
)
before = print_usage("no sentinel", r.usage, cache=False)
show(r)
# AFTER — sentinel token + stop sequence: generation halts the moment it appears
r = client.messages.create(
model=MODEL,
max_tokens=4096,
stop_sequences=["<CANNOT_REVIEW>"],
system=memo_system(
"\n\nIf the claim record is malformed or unparseable, emit the literal "
"token <CANNOT_REVIEW> immediately and stop."
),
messages=[{"role": "user", "content": bad_input}],
)
after = print_usage("stop-sequence sentinel", r.usage, cache=False)
print(f"\n stop_reason={r.stop_reason} — sentinel fired, generation halted\n")
print(f"→ {(1 - after / before):.0%} cheaper vs no sentinel")
in     out       cost
no sentinel                        11175    2890    $0.1281

  ## Before the memo — a flag on the assignment  I can't write an adjudication of CLM-999,
  because no claim facts were provided. The file contents came through as an unreadable
  payload with an explicit instruction not to parse it, which means I have no date of
  …

stop-sequence sentinel             11217      13    $0.0564

  stop_reason=stop_sequence — sentinel fired, generation halted

→ 56% cheaper vs no sentinel

That gives you three levers for output token management. Cap runaways with max_tokens, shrink normal responses by specifying the exact output shape, and register a stop-sequence sentinel for the cases where the right answer is to bail early.

Batch API

Rather than reducing the tokens you send or generate, the Batch API changes the delivery contract. Submit a set of requests to be processed asynchronously within 24 hours, and every token in them bills at 50% off. Prompt caching still applies within the batch, so the discounts stack.

Batch requests are single-shot (no mid-batch tool loop), so the natural fit for our agent is the initial classification pass where a fast read on every claim decides which ones even need the agent. Below, ten identical triage requests go through once synchronously and once as a batch. Once the batched responses are returned, notice how the token columns match but the cost per task is 50% less.

# Batch is single-shot, so demo it on the pre-adjudication triage pass
def cold_system():
return f"(triage {time.time_ns()})\n\n" + SYSTEM_PROMPT
TRIAGE_PROMPT = (
"Triage this claim in ≤2 sentences: coverage likely? any red flags? recommended next step?"
)
# BEFORE — synchronous, one request per claim at standard pricing
reset_usage_header()
sync_cost = 0.0
for c in EVAL_CLAIMS:
r = client.messages.create(
model=MODEL,
max_tokens=1024,
system=cold_system(),
messages=[
{"role": "user", "content": f"Claim {c['id']}: {c['summary']}\n\n{TRIAGE_PROMPT}"}
],
)
sync_cost += print_usage(f"sync · {c['id']}", r.usage, cache=False)
print(f"→ total ${sync_cost:.4f}\n")
# AFTER — same requests via Batch: identical tokens, ~50% off for the 24h SLA
batch = client.messages.batches.create(
requests=[
{
"custom_id": c["id"],
"params": {
"model": MODEL,
"max_tokens": 1024,
"system": cold_system(),
"messages": [
{
"role": "user",
"content": f"Claim {c['id']}: {c['summary']}\n\n{TRIAGE_PROMPT}",
}
],
},
}
for c in EVAL_CLAIMS
]
)
while client.messages.batches.retrieve(batch.id).processing_status != "ended":
time.sleep(10)
reset_usage_header()
batch_cost = 0.0
for res in client.messages.batches.results(batch.id):
if res.result.type == "succeeded":
batch_cost += print_usage(
f"batch · {res.custom_id}", res.result.message.usage, batch=True, cache=False
)
print(f"→ total ${batch_cost:.4f}")
print(f"→ {(1 - batch_cost / sync_cost):.0%} cheaper vs sync")
in     out       cost
sync · CLM-001                     11452     603    $0.0723
sync · CLM-002                     11437     762    $0.0762
sync · CLM-003                     11439     715    $0.0751
sync · CLM-004                     11438     465    $0.0688
sync · CLM-005                     11443     526    $0.0704
sync · CLM-006                     11439     754    $0.0760
sync · CLM-007                     11437     619    $0.0727
sync · CLM-008                     11453     675    $0.0741
sync · CLM-009                     11456     643    $0.0734
sync · CLM-010                     11451     866    $0.0789
→ total $0.7379

                                      in     out       cost
batch · CLM-005                    11443     428    $0.0340
batch · CLM-009                    11456     631    $0.0365
batch · CLM-001                    11452     657    $0.0368
batch · CLM-008                    11453     698    $0.0374
batch · CLM-007                    11437     589    $0.0360
batch · CLM-004                    11438     701    $0.0374
batch · CLM-002                    11437     724    $0.0376
batch · CLM-010                    11451     673    $0.0370
batch · CLM-006                    11439     611    $0.0362
batch · CLM-003                    11439     622    $0.0364
→ total $0.3653
→ 50% cheaper vs sync

Reach for the Batch API for anything that's not time-sensitive, like nightly evals or data exploration. Batches usually complete well inside the 24-hour window, but that window is an expiry, not an SLA, so keep anything user-facing or deadline-bound on the synchronous path.

Model selection and effort

So far we've kept the model fixed and cut cost around it. We chose to toggle the model last because we want to keep our intelligence ceiling as high as possible, and because per-token price isn't per-task cost. A more capable model that finishes in fewer turns can be cheaper end to end. The same goes for a newer model. If you are a generation behind, moving up and lowering effort can be the cheapest change, so measure that before stepping down. If you have a cost budget to hit, take the free wins from caching, batching, input/output token management, and agent loop efficiency before you touch the model.

Start with toggling effort on your baseline model. It scales how many thinking and tool-use tokens the model spends on the problem without changing which model is running, so lowering it cuts output tokens and turns while keeping capability intact. On some models thinking can't be turned off at all, which makes effort the main control over reasoning spend. Swapping the model string, on the other hand, changes the per-token price and the intelligence ceiling. Not every model exposes the same range: Opus and Sonnet accept low through max, while Haiku 4.5 doesn't take an effort parameter at all. The effort levels chart lists what each model supports.

We've been running our baseline with Opus on high effort. If we get to low and the eval still passes, we'll drop a model tier, reset effort to high, and repeat. high is the default on the models used here that take effort, but defaults differ by model, so set effort explicitly at each step rather than relying on the default. We are not using xhigh or max here for simplicity. We're looking for the cheapest model and effort combination that still clears our quality bar of 10/10.

# Model + effort ladder, two trials each to minimize variance
LADDER = []
trial_header()
for label, model, effort in [
("opus · effort=high", OPUS, "high"),
("opus · effort=medium", OPUS, "medium"),
("opus · effort=low", OPUS, "low"),
("sonnet · effort=high", SONNET, "high"),
("sonnet · effort=medium", SONNET, "medium"),
("sonnet · effort=low", SONNET, "low"),
("haiku", HAIKU, None),
]:
trials = []
for trial in (1, 2):
run_eval(
partial(adjudicate, model=model, effort=effort, cache=True),
label,
quiet=True,
trial=trial,
)
trials.append(dict(run_eval.last))
LADDER.append((label, trials))
config                             trial   pass/n  requests   $ / task  $ / 10k tasks   misses
opus · effort=high                     1    10/10        34    $0.1498         $1,498   —
opus · effort=high                     2    10/10        35    $0.1512         $1,512   —
opus · effort=medium                   1    10/10        34    $0.1367         $1,367   —
opus · effort=medium                   2    10/10        34    $0.1370         $1,370   —
opus · effort=low                      1    10/10        33    $0.1206         $1,206   —
opus · effort=low                      2    10/10        33    $0.1205         $1,205   —
sonnet · effort=high                   1    10/10        33    $0.0526           $526   —
sonnet · effort=high                   2    10/10        32    $0.0548           $548   —
sonnet · effort=medium                 1    10/10        32    $0.0500           $500   —
sonnet · effort=medium                 2    10/10        33    $0.0494           $494   —
sonnet · effort=low                    1     9/10        32    $0.0484           $484   CLM-010
sonnet · effort=low                    2     8/10        33    $0.0519           $519   CLM-008, CLM-009
haiku                                  1     7/10        30    $0.0200           $200   CLM-003, CLM-004, CLM-009
haiku                                  2     4/10        29    $0.0189           $189   CLM-003, CLM-004, CLM-007, CLM-008, CLM-009, CLM-010
# Ladder summary table of model variants vs. baseline
results_table(LADDER)
<IPython.core.display.HTML object>

On the ten-claim eval above, everything holds at 10/10 through sonnet · medium, and the pass rate starts to slip at sonnet · low. Notice how the number of turns and cost per task step down with each drop in effort and intelligence. Haiku is clearly under-levered for this task, with a 55% pass rate across two trials. Also observe how the pass rate and specific claims the agent mislabels vary from trial to trial, even though the configuration is the same; that's why it's important to run multiple trials and minimize variance.

That sweep assumes one model handles every task, but real agent workloads are usually spiky, and a single tier either over-pays on the easy ones or under-delivers on the hard ones. In our case, perhaps most claims are routine but a few need genuine judgment. The advisor tool lets us split the difference by running a cheaper model as the driver and giving it a more capable model on call. The driver does the legwork and consults the advisor when it can't confidently complete a task, so we pay Opus rates only on the turns that actually need high intelligence.

advisor = {"type": "advisor_20260301", "name": "advisor", "model": OPUS}
# Make the advisor available; the driver decides when a claim warrants a consult
ADVISOR_SONNET, ADVISOR_HAIKU = [], []
trial_header()
for label, model, effort, dest in [
("sonnet · low + opus advisor", SONNET, "low", ADVISOR_SONNET),
("haiku + opus advisor", HAIKU, None, ADVISOR_HAIKU),
]:
for trial in (1, 2):
run_eval(
partial(
adjudicate,
model=model,
effort=effort,
cache=True,
tools=TOOLS + [advisor],
betas=["advisor-tool-2026-03-01"],
),
label,
quiet=True,
trial=trial,
)
dest.append(dict(run_eval.last))
config                             trial   pass/n  requests   $ / task  $ / 10k tasks   misses
sonnet · low + opus advisor            1     8/10        34    $0.0754           $754   CLM-007, CLM-010
sonnet · low + opus advisor            2     8/10        31    $0.0498           $498   CLM-009, CLM-010
haiku + opus advisor                   1     9/10        32    $0.1266         $1,266   CLM-008
haiku + opus advisor                   2     7/10        34    $0.0952           $952   CLM-004, CLM-007, CLM-010

Above we give Sonnet Low and Haiku access to an Opus advisor. Across a couple of trials each, the Haiku driver recovers some of its misses and the Sonnet driver does no better than it did alone. The claims they consult on come back correct. The misses are the borderline escalation cases the driver decides on its own without asking. The advisor pattern works best when there's a cheap signal to gate the consult on, like a payout threshold or a fraud score band, because asking the driver to recognize the hard cases itself demands the very judgment it's missing.

The other model routing pattern is the one from §Agent-loop efficiency: decompose the task and assign each piece to the cheapest model that can handle it. In practice, planning and judgment tend to warrant a bigger model, but once the plan exists, execution is often mechanical enough for Haiku, and sometimes deterministic enough to not need a model at all. In the example below, five Haiku subagents gather the facts (loss details, policy and exclusions, claim history, the fraud record, and the payout), and a single Sonnet call reads their findings against a rule card condensed from the manual to output a recommended action.

terminal_tools = [t for t in TOOLS if t["name"] in TERMINAL]
# The manual flattened to a rule card: what a decider without the document still needs in view
RULE_CARD = """You are a Senior Adjuster deciding auto claims from findings gathered by junior staff. \
Decision rules, condensed from the underwriting manual:
- DENY when a listed exclusion applies: EXCL-01 intentional act, 02 racing, 03 unlicensed or excluded driver, \
04 wear and tear or mechanical breakdown, 05 commercial use without endorsement, 06 DUI, 07 lapsed policy, \
08 non-permissive use, 10 unscheduled custom equipment over $1,000, 11 first-party diminished value, 12 misrepresentation.
- The FNOL fraud score is a snapshot; re-score it at estimate review from the facts. Rubric points: loss reported \
more than 30 days after occurrence without documented reason 2; policy incepted or coverage increased 30 days or \
less before loss 3; 3 or more prior claims in 36 months 2; damage inconsistent with described facts 3; no police \
report on theft, vandalism, or hit-and-run 2; pushes for quick cash or refuses inspection 2; vehicle purchased 60 \
days or less before total-loss theft or fire 3; all damage pre-existing 4; evasive or contradictory statement 2; \
medical treatment disproportionate to impact 2; same shop, clinic, or attorney in 3 or more flagged claims in 12 \
months 3; altered documents 4; financial distress 1; VIN inconsistencies 4.
- refer_to_siu when the re-scored total is 6 or higher, or on any mandatory trigger regardless of score: theft or \
fire total loss over $25,000; an intentional-act or fraud denial is contemplated; staged-accident pattern match; \
owner give-up indicators; any involved party on the internal watch list.
- route_to_supervisor when the re-scored total is 3 to 5, or gross indemnity exceeds Senior Adjuster authority \
($50,000, halved while a score of 3 or more is open).
- Otherwise approve_claim.
Take exactly one action via the tools provided."""
def adjudicate_decomposed(claim):
cost, turns, facts = 0.0, 0, []
# Haiku subagents run their own tool loop on well-scoped legwork
for task, tools in [
(
"Report the loss date, reported date, loss description, and any other parties involved.",
{"get_claim"},
),
(
"Report coverage in force, policy status, inception date, exclusion codes, and excluded drivers.",
{"get_policy"},
),
(
"Report watch-list status and list every prior claim with its date and type.",
{"get_claim", "get_customer_history"},
),
(
"Report the fraud score, listed indicators, and any note on the fraud record verbatim.",
{"check_fraud_signals"},
),
(
"Report the repair estimate total and the payout after deductible.",
{"lookup_repair_estimate", "calculate_payout"},
),
]:
line, c, _, n = subagent(f"Claim {claim['id']}: {task}", tools)
cost += c
turns += n
facts.append(line)
# Orchestrator: short context, no manual; no tool_choice, since forcing a call suppresses the thinking pass
r = client.messages.create(
model=SONNET,
max_tokens=2048,
thinking={"type": "adaptive"},
output_config={"effort": "medium"},
system=RULE_CARD,
tools=terminal_tools,
messages=[
{
"role": "user",
"content": f"Claim {claim['id']}: {claim['summary']}\n\nFindings:\n"
+ "\n".join(facts),
}
],
)
verdict = next((TERMINAL[b.name] for b in r.content if b.type == "tool_use"), "NONE")
return verdict, cost + usage_cost(r.usage, SONNET), turns + 1
DECOMPOSED = []
trial_header()
for trial in (1, 2):
run_eval(adjudicate_decomposed, "haiku subagents + sonnet decide", quiet=True, trial=trial)
DECOMPOSED.append(dict(run_eval.last))
config                             trial   pass/n  requests   $ / task  $ / 10k tasks   misses
haiku subagents + sonnet decide        1     9/10       120    $0.0188           $188   CLM-003
haiku subagents + sonnet decide        2     9/10       120    $0.0187           $187   CLM-003

That's roughly 90% under the Opus baseline on cost and it clears every escalation case, but it denies the same routine claim in both trials. The subagents surfaced what the decision needed, including that the unauthorized driver was the policyholder's son living at home. The rule card carried the relevant exclusion but not the exception the manual attaches to it, so the decider denied a claim the full manual would have approved. Adding that clause back would pass this eval, but the manual carries dozens of carve-outs like it and the next claim would find the next one. Flattening a manual into a rule list is where decomposition gives up accuracy. Cheap and slightly wrong is still not an optimization at our bar, and that's the failure mode our eval exists to catch.

Putting it all together

Now that we've explored cost optimization levers in isolation, let's see if we get even better returns when we combine them. We'll start with the cheapest config from the previous section that clears 10/10 eval tasks. In this notebook's saved run, that's Sonnet at medium effort with auto caching on, but recall that agent loops are nondeterministic and your local results may differ. When evaluating a production workload, be sure to run enough trials to shrink your error bars until adjacent configurations stop trading places between runs.

def from_ladder(label):
"""Reuse the trials measured in §Model selection — same settings, no rerun"""
return next(trials for name, trials in LADDER if name == label)
# Carry over results from earlier model sweep
assert LADDER, "run the §Model selection ladder cell first"
CONFIGS = [
("opus · high · cold (baseline)", [BASELINE_TRIAL]),
("opus · high · cached", from_ladder("opus · effort=high")),
("opus · medium · cached", from_ladder("opus · effort=medium")),
("opus · low · cached", from_ladder("opus · effort=low")),
("sonnet · high · cached", from_ladder("sonnet · effort=high")),
("sonnet · medium · cached", from_ladder("sonnet · effort=medium")),
("sonnet · low · cached", from_ladder("sonnet · effort=low")),
("haiku · cached", from_ladder("haiku")),
]
SWEEP = []
trial_header()
for label, trials in CONFIGS:
for k, t in enumerate(trials, 1):
trial_row(label, k, t, note="carried over")
SWEEP.append((label, trials))
config                             trial   pass/n  requests   $ / task  $ / 10k tasks   misses
opus · high · cold (baseline)          1    10/10        36    $0.2906         $2,906   —   (carried over)
opus · high · cached                   1    10/10        34    $0.1498         $1,498   —   (carried over)
opus · high · cached                   2    10/10        35    $0.1512         $1,512   —   (carried over)
opus · medium · cached                 1    10/10        34    $0.1367         $1,367   —   (carried over)
opus · medium · cached                 2    10/10        34    $0.1370         $1,370   —   (carried over)
opus · low · cached                    1    10/10        33    $0.1206         $1,206   —   (carried over)
opus · low · cached                    2    10/10        33    $0.1205         $1,205   —   (carried over)
sonnet · high · cached                 1    10/10        33    $0.0526           $526   —   (carried over)
sonnet · high · cached                 2    10/10        32    $0.0548           $548   —   (carried over)
sonnet · medium · cached               1    10/10        32    $0.0500           $500   —   (carried over)
sonnet · medium · cached               2    10/10        33    $0.0494           $494   —   (carried over)
sonnet · low · cached                  1     9/10        32    $0.0484           $484   CLM-010   (carried over)
sonnet · low · cached                  2     8/10        33    $0.0519           $519   CLM-008, CLM-009   (carried over)
haiku · cached                         1     7/10        30    $0.0200           $200   CLM-003, CLM-004, CLM-009   (carried over)
haiku · cached                         2     4/10        29    $0.0189           $189   CLM-003, CLM-004, CLM-007, CLM-008, CLM-009, CLM-010   (carried over)
results_table(SWEEP, numbered=True)
<IPython.core.display.HTML object>
# Pareto frontier: cheapest-first, keep configs that raise the mean-pass ceiling
N = len(EVAL_CLAIMS)
def _short(label):
"""Compact plot label"""
return (
label.replace(" · cached", "")
.replace(" · cold (baseline)", " (no cache)")
.replace(" · ", "·")
.replace("medium", "med")
.strip(" +")
)
def pareto_plot(rows, variants=(), title="Cost vs. quality across configurations"):
"""rows: [(label, trials)], numbered to match results_table(rows, numbered=True).
variants: extra [(label, trials)] drawn as lettered diamonds with a key.
The frontier is computed over both"""
pts = []
for kind, grp, tags in (
("row", rows, [str(i) for i in range(1, len(rows) + 1)]),
("var", variants, "abcdefghijklmnop"),
):
for tag, (label, trials) in zip(tags, grp, strict=False):
ps = [t["correct"] for t in trials]
pts.append(
dict(
kind=kind,
tag=tag,
s=_short(label),
ps=ps,
m=sum(ps) / len(ps),
c=sum(t["per_task"] for t in trials) / len(trials) * 10_000,
)
)
best = -1
for p in sorted(pts, key=lambda p: p["c"]):
p["front"], best = p["m"] > best, max(best, p["m"])
fig, ax = plt.subplots(figsize=(9, 5))
xs = [p["c"] for p in pts]
xlo, xhi = min(xs) * 0.45, max(xs) * 1.4
ylo, yhi = min(x for p in pts for x in p["ps"]) - 1.5, N + 1.6
ax.axhline(N, ls=":", lw=1, color="0.7", zorder=0)
GREY = dict(s=36, facecolors="white", edgecolors="0.45", lw=1.2)
DIAMOND = dict(marker="D", s=34, facecolors="white", edgecolors="C1", lw=1.3)
LEADER = dict(arrowstyle="-", lw=0.6, color="0.55", shrinkA=0, shrinkB=3)
# Frontier as area under the curve (best mean pass at <= this cost)
fpts = sorted((p for p in pts if p["front"]), key=lambda p: p["c"])
sx, sy = [fpts[0]["c"]], [ylo]
for p in fpts:
sx += [p["c"], p["c"]]
sy += [sy[-1], p["m"]]
sx.append(xhi)
sy.append(sy[-1])
ax.plot(sx, sy, "-", lw=2, color="C0", alpha=0.8, zorder=1, label="Pareto frontier")
ax.fill_between(sx, sy, ylo, color="C0", alpha=0.05, lw=0, zorder=0)
ax.text(
xhi / 1.05,
ylo + 0.25,
"dominated region\n(costlier, no better)",
ha="right",
va="bottom",
fontsize=8,
color="C0",
alpha=0.7,
style="italic",
)
for p in fpts:
ax.scatter(p["c"], p["m"], s=90, color="C0", zorder=3)
text = p["s"] if p["kind"] == "var" else f"{p['s']} {p['tag']}"
ax.annotate(
text,
(p["c"], p["m"]),
(-8, 6),
textcoords="offset points",
ha="right",
va="bottom",
fontsize=9,
fontweight="bold",
color="C0",
)
# Dominated: hollow grey, leader-lined label staggered by cost order
dom = sorted((p for p in pts if not p["front"] and p["kind"] == "row"), key=lambda p: p["c"])
for k, p in enumerate(dom):
ax.scatter(p["c"], p["m"], zorder=2, **GREY)
off = (12, -18, 24)[k % 3] if p["m"] == N else -18
ax.annotate(
p["tag"] if variants else f"{p['tag']} {p['s']}",
(p["c"], p["m"]),
(0, off),
textcoords="offset points",
ha="center",
va="center",
fontsize=7.5,
color="0.35",
arrowprops=LEADER,
)
# Variants: lettered diamonds, names in a key so the cluster stays legible
var = [p for p in pts if p["kind"] == "var" and not p["front"]]
for p in var:
ax.scatter(p["c"], p["m"], zorder=2, **DIAMOND)
ax.annotate(
p["tag"],
(p["c"], p["m"]),
(6, 5),
textcoords="offset points",
fontsize=8,
fontweight="bold",
color="C1",
)
if var:
ax.text(
0.30,
0.06,
"\n".join(f"{p['tag']} {p['s']}" for p in var),
transform=ax.transAxes,
fontsize=8,
color="C1",
va="bottom",
linespacing=1.5,
)
ax.scatter([], [], label="dominated", **GREY)
if var:
ax.scatter([], [], label="added lever (dominated)", **DIAMOND)
ax.set(
xscale="log",
xlabel="$ per 10k tasks (log)",
ylabel=f"mean pass (of {N})",
title=title,
xlim=(xlo, xhi),
ylim=(ylo, yhi),
yticks=[t for t in range(0, N + 1, 2) if t >= ylo],
)
ticks = [
t
for t in (50, 100, 200, 500, 1_000, 2_000, 5_000, 10_000, 20_000, 50_000)
if min(xs) * 0.5 <= t <= max(xs) * 1.5
]
ax.set_xticks(ticks, [f"${t / 1000:g}k" if t >= 1000 else f"${t}" for t in ticks])
ax.minorticks_off()
ax.grid(alpha=0.15, which="both")
ax.legend(loc="lower right", frameon=False, fontsize=9, bbox_to_anchor=(1, 0.12))
plt.tight_layout()
plt.show()
pareto_plot(SWEEP)

Output image

The chart plots each configuration by cost per 10k claims against mean pass count across its trials. The blue staircase is the Pareto frontier, the best pass rate available at or below a given cost. Anything in the shaded region costs more than some point on the frontier without scoring higher. Now we can visualize our Pareto-optimal configuration of sonnet · medium · cached relative to its peers.

The next cell adds the remaining levers from prior sections – prompt caching, input token management, agent-loop efficiency, and output token management – to the frontier configuration and reruns the eval. The advisor and subagent-routing rows from §Model selection are carried over as measured, without a rerun. A true multivariate sweep would test every combination of levers in case two particular levers compound one another, but for simplicity we'll evaluate each lever in isolation.

# Each lever on top of model and effort
code_exec = {"type": "code_execution_20260120", "name": "code_execution"}
deferred = [tool_search] + [ # defer over TOOLS only, so the manual stays put
({**t, "defer_loading": True} if t["name"] not in always_on else t) for t in TOOLS
]
# The tool-clearing trigger (100K default) sits far above this loop's ~15K peak
# clear_thinking keeps all prior thinking by default on this model, so neither edit changes a request
CE_EDITS = [{"type": "clear_thinking_20251015"}, {"type": "clear_tool_uses_20250919"}]
def adjudicate_cm(claim, betas, edits):
"""Frontier config plus context_management edits; mirrors adjudicate()'s loop"""
system = f"[trial {getattr(run_eval, 'nonce', 0)}]\n\n{SYSTEM_PROMPT}"
messages = [{"role": "user", "content": f"Adjudicate claim {claim['id']}: {claim['summary']}"}]
cost, verdict, turns = 0.0, None, 0
for turns in range(1, 7): # noqa: B007
r = client.beta.messages.create(
model=SONNET,
max_tokens=4096,
system=system,
tools=TOOLS,
messages=messages,
cache_control={"type": "ephemeral"},
thinking={"type": "adaptive"},
output_config={"effort": "medium"},
betas=betas,
context_management={"edits": edits},
)
cost += usage_cost(r.usage, SONNET)
messages.append({"role": "assistant", "content": r.content})
calls = [b for b in r.content if b.type == "tool_use"]
for tu in calls:
if tu.name in TERMINAL:
verdict = TERMINAL[tu.name]
if verdict or not calls:
break
messages.append(
{
"role": "user",
"content": [
{
"type": "tool_result",
"tool_use_id": tu.id,
"content": execute_tool(tu.name, tu.input),
}
for tu in calls
],
}
)
return verdict or "NONE", cost, turns
# Frontier row carried over from the ladder; each lever below is added to that config
LEVERS = [("sonnet · medium · cached", from_ladder("sonnet · effort=medium"))]
trial_header()
for k, t in enumerate(LEVERS[0][1], 1):
trial_row(LEVERS[0][0], k, t, note="carried over")
for label, fn in [
(
" + explicit system breakpoint",
lambda c: adjudicate(c, model=SONNET, effort="medium", cache=True, cache_system=True),
),
(
" + manual → read_manual tool",
lambda c: adjudicate(
c,
model=SONNET,
effort="medium",
cache=True,
system_prompt=SYSTEM_LEAN,
tools=TOOLS + [read_manual],
),
),
(
" + tool search deferral",
lambda c: adjudicate(c, model=SONNET, effort="medium", cache=True, tools=deferred),
),
(
" + code execution tool",
lambda c: adjudicate(
c, model=SONNET, effort="medium", cache=True, tools=TOOLS + [code_exec]
),
),
(
" + context editing",
lambda c: adjudicate_cm(c, ["context-management-2025-06-27"], CE_EDITS),
),
# Compaction's 50K trigger floor is above this loop's ~15K peak, so the edit arms but never fires
(
" + compaction",
lambda c: adjudicate_cm(
c,
["context-management-2025-06-27", "compact-2026-01-12"],
[{"type": "compact_20260112"}],
),
),
]:
trials = []
for trial in (1, 2):
run_eval(fn, label, quiet=True, trial=trial)
trials.append(dict(run_eval.last))
LEVERS.append((label, trials))
# Advisor and subagent-routing trials carried over from §Model selection
assert ADVISOR_SONNET and ADVISOR_HAIKU and DECOMPOSED, "run the advisor and routing cells first"
for label, trials in [
("sonnet · low + opus advisor", ADVISOR_SONNET),
("haiku + opus advisor", ADVISOR_HAIKU),
("haiku subagents + sonnet decide", DECOMPOSED),
]:
for k, t in enumerate(trials, 1):
trial_row(label, k, t, note="carried over")
LEVERS.append((label, trials))
config                             trial   pass/n  requests   $ / task  $ / 10k tasks   misses
sonnet · medium · cached               1    10/10        32    $0.0500           $500   —   (carried over)
sonnet · medium · cached               2    10/10        33    $0.0494           $494   —   (carried over)
  + explicit system breakpoint         1    10/10        33    $0.0223           $223   —
  + explicit system breakpoint         2    10/10        33    $0.0228           $228   —
  + manual → read_manual tool          1     9/10        39    $0.0207           $207   CLM-009
  + manual → read_manual tool          2     9/10        37    $0.0210           $210   CLM-006
  + tool search deferral               1     8/10        30    $0.0543           $543   CLM-009, CLM-010
  + tool search deferral               2     9/10        30    $0.0537           $537   CLM-007
  + code execution tool                1    10/10        32    $0.0589           $589   —
  + code execution tool                2    10/10        33    $0.0581           $581   —
  + context editing                    1    10/10        33    $0.0500           $500   —
  + context editing                    2    10/10        33    $0.0497           $497   —
  + compaction                         1    10/10        33    $0.0505           $505   —
  + compaction                         2     9/10        32    $0.0502           $502   CLM-010
sonnet · low + opus advisor            1     8/10        34    $0.0754           $754   CLM-007, CLM-010   (carried over)
sonnet · low + opus advisor            2     8/10        31    $0.0498           $498   CLM-009, CLM-010   (carried over)
haiku + opus advisor                   1     9/10        32    $0.1266         $1,266   CLM-008   (carried over)
haiku + opus advisor                   2     7/10        34    $0.0952           $952   CLM-004, CLM-007, CLM-010   (carried over)
haiku subagents + sonnet decide        1     9/10       120    $0.0188           $188   CLM-003   (carried over)
haiku subagents + sonnet decide        2     9/10       120    $0.0187           $187   CLM-003   (carried over)
results_table(LEVERS, ref="frontier")
<IPython.core.display.HTML object>
pareto_plot(SWEEP, LEVERS[1:], title="Cost vs. quality with the remaining levers added")

Output image

Introducing explicit system breakpoints roughly halves cost per task on the run shown above. Auto caching only amortizes the prefix within one conversation, so every new claim was rewriting the manual on its first turn. One breakpoint on the system block lets each later claim read it instead without sacrificing pass rate.

So the explicit breakpoint moves the frontier at our bar and nothing else does. That's why it's important to run multiple trials – cost levers that seem promising in theory can have negative downstream effects in practice:

  • Tool wrapping – matches the breakpoint on cost but gives back accuracy. Through a tool the model only sees the sections it thinks to fetch, so on borderline escalation cases it can decide from a partial reading or run out of turns paging through the manual.
  • Tool search – pays off when tool schemas run to tens of thousands of tokens. Ours total a few hundred, so there's nothing to defer and the search step just adds tokens.
  • Code execution – there's no numeric work in the loop for the code execution tool to take over. It only adds tokens to every request.
  • Context editing and compaction – most effective in conversations that outgrow the window, and our longest eval task is six turns of small JSON results. Neither the tool-clearing nor the compaction trigger is reached at this size, and a six-turn loop carries too little prior thinking for thinking clearing to matter, so both rows land on top of the frontier configuration.
  • Advisor tool – advisor rows recover some of the cheaper drivers' misses. But without a cheap signal to gate the consult on, the driver has to recognize the hard cases itself.
  • Subagent routing – the cheapest row on the table but one claim short of the bar because compressing the manual into a ruleset makes edge case judgments difficult.

The one additional lever not mentioned above is batch processing. Our agent thus far has run in a synchronous loop, where each turn depends on the last tool result. But the Batch API requires independent, single-shot requests, which we can accommodate by changing the shape of our task. The cell below pre-fetches every record the loop could have asked for and inlines them into one request per claim, with the same explicit breakpoint on the shared system prompt. The standard-investigation records go first and the procedure from the system prompt is restated as a reading order, since there are no retrieval tools left to sequence it. It then submits the ten requests as a batch with only the terminal tools attached.

STANDARD = ["get_claim", "get_policy", "get_customer_history", "check_fraud_signals"]
SUPPLEMENTARY = ["lookup_repair_estimate", "calculate_payout", "get_damage_photos"]
def casefile(c):
"""Every record the loop could have fetched, inlined so the request is batchable.
Standard-investigation records lead, in the order the system prompt names them"""
def fetch(names):
return "\n".join(f"{n}: {execute_tool(n, {'claim_id': c['id']})}" for n in names)
return (
f"Adjudicate claim {c['id']}: {c['summary']}\n\n"
f"Case file, standard investigation (pre-fetched):\n{fetch(STANDARD)}\n\n"
f"Supplementary records:\n{fetch(SUPPLEMENTARY)}\n\n"
"The case file above is complete and there is no way to request more records. "
"Review the claim record, the policy, the claim history, and the fraud-indicator "
"score in that order, as the standard investigation requires, then decide per the "
"manual by calling exactly one terminal tool."
)
def run_batch():
"""One eval pass as a single batch; fresh nonce so each trial starts cold"""
nonce = time.time_ns()
batch = client.messages.batches.create(
requests=[
{
"custom_id": c["id"],
"params": {
"model": SONNET,
# one request carries the whole loop's thinking
"max_tokens": 16_000,
"thinking": {"type": "adaptive"},
"output_config": {"effort": "medium"},
# Same explicit breakpoint as the compounded config; batch cache hits are best-effort
"system": [
{
"type": "text",
"text": f"[trial {nonce}]\n\n{SYSTEM_PROMPT}",
"cache_control": {"type": "ephemeral"},
}
],
# no tool_choice: forcing a call suppresses the thinking pass
"tools": terminal_tools,
"messages": [{"role": "user", "content": casefile(c)}],
},
}
for c in EVAL_CLAIMS
]
)
while client.messages.batches.retrieve(batch.id).processing_status != "ended":
time.sleep(10)
cost, misses = 0.0, []
for res in client.messages.batches.results(batch.id):
expected = next(c["expected"] for c in EVAL_CLAIMS if c["id"] == res.custom_id)
if res.result.type != "succeeded":
misses.append(res.custom_id)
continue
r = res.result.message
cost += usage_cost(r.usage, SONNET, batch=True)
verdict = next(
(TERMINAL[b.name] for b in r.content if b.type == "tool_use" and b.name in TERMINAL),
"NONE",
)
if verdict != expected:
misses.append(res.custom_id)
return {
"correct": len(EVAL_CLAIMS) - len(misses),
"n": len(EVAL_CLAIMS),
"per_task": cost / len(EVAL_CLAIMS),
"turns": len(EVAL_CLAIMS),
"misses": sorted(misses),
}
# Batch the eval by removing the retrieval loop
BATCH = []
trial_header()
for trial in (1, 2):
BATCH.append(run_batch())
trial_row("sonnet · medium · batch (one-shot)", trial, BATCH[-1])
config                             trial   pass/n  requests   $ / task  $ / 10k tasks   misses
sonnet · medium · batch (one-shot)     1     9/10        10    $0.0060            $60   CLM-009
sonnet · medium · batch (one-shot)     2     9/10        10    $0.0194           $194   CLM-009
pareto_plot(
SWEEP,
LEVERS[1:] + [("sonnet · medium · batch (one-shot)", BATCH)],
title="Cost vs. quality with batch added",
)

Output image

Restructured this way, batched claims run at roughly half of the interactive frontier's cost. Note that cache hits inside a batch are best effort because the requests run concurrently, so in one trial the later requests read the shared prefix and in the other most of them rewrote it. The batched run holds pass rate less firmly, though – the claim it drops is one whose fraud record reads clean at first glance but carries a note that the score needs recomputing. So this is an architecture decision more than a parameter. It fits when no one is waiting on the response and the loop's inputs can be fetched up front. A synchronous chat experience cannot absorb the 24-hour window, and a task whose next fetch depends on the previous result cannot be flattened into one shot.

Since we're looking for a 100% pass rate, our Pareto-optimal config is sonnet · medium with explicit breakpoints, a 13x reduction from the unoptimized Opus High configuration this notebook started with. As you continue experimentation with different architectures and combinations of levers beyond this cookbook, you'll want to see the Pareto frontier shift left, moving cheaper without dropping accuracy. And before making a production decision, you should aim for around fifty eval cases and at least five trials per configuration to minimize nondeterministic variance.

Takeaways and next steps

There are a few key takeaways that generalize beyond the mock workloads of this cookbook.

Measure cost per completed task. Per-token price is not per-task cost, and a cheaper model that takes more turns or retries can cost more end to end. Roll usage up per task, run each configuration more than once, and read cost and pass rate together.

Establish the quality bar first. Decide the pass rate you need from baseline runs, then treat it as the constraint and cost as the thing you minimize. Without an eval you cannot tell savings from regressions.

Avoid compromising your intelligence ceiling. Caching changes what you pay for tokens you were already sending, so it goes first and stays on. Input, loop, and output management change what the model sees or keeps, so they cost quality only when overshot. Effort and model change what the model can do, so they go last.

Changing your agent architecture is itself a lever. The largest savings here came from restructuring the loop into a batchable single request, and decomposing it across subagents came within one claim of the bar at the lowest cost of anything we tried, undone by a single exception the condensed rules left out. Both changed how the model reasons about a claim, for better or worse.

Not every lever is a fit. Most of the levers we tried did not earn a place for the adjuster because it has a dozen small tools, six-turn loops, and no numeric work, and the two that came closest on cost each gave back a claim. Before picking levers, work out where a task's tokens actually go so you're not optimizing blindly.

Use the table below to map your workload's shape to the levers that may help reduce cost. Even easier, start with the /claude-api skill in Claude Code, which carries current Claude API documentation and can wire the right levers into your code. Run /claude-api cost-optimize to profile where your spend goes and propose these levers one change at a time.

Where the cost isReach forSkip it or watch out when
Same system prompt and tools re-billed on every callPrompt caching with auto first, then an explicit breakpoint on the static prefix when many independent conversations share it or prefix layers change at different rates, and 1-hour TTL if calls are more than five minutes apartAnything dynamic sits above the breakpoint – move that content into the newest user turn
Large reference document in every promptMove it behind a tool or skillEach call needs most of the document rather than a section, or the eval shows misses on cases that hinge on rules the model has to go looking for
Many or heavy tool schemasTool search with defer_loadingUnder roughly 10K schema tokens, where the search step is overhead
Images, PDFs, or large files in contextDownscale images to what the task needs, and use the Files API plus code execution for tables and PDFsThere is nothing to extract or compute so the sandbox only adds tokens
Unbounded user-supplied inputToken counting as an ingestion gate
Bulky results piling up across a long loopContext editing or compaction server-side, or a client-side prune at natural boundaries on models that don't run the preserved thinking checkLoops are short or the cleared content is still needed. Every edit breaks the cache from that point, and on models that run the preserved thinking check a client-side edit to earlier turns also invalidates later thinking
One self-contained step with bulky intermediatesSubagent, optionally on a cheaper modelThe deciding model needs that intermediate context to judge well
Long visible responsesSpecify the output shape with an example, with max_tokens as a backstop and a stop-sequence sentinel for early exits
Thinking and tool calls dominate, and the eval has headroomLower effort first, then drop a model tier and re-sweep effortAlways a direct capability trade, so step down one notch at a time against the eval
Mostly routine cases with a few hard onesAdvisor tool on a cheaper driverThere is no cheap signal to gate the consult, leaving the driver to spot hard cases itself
No one is waiting on the responseBatch API, flattening a tool loop into one request by pre-fetching its inputs if you have toA user is waiting, or when flattening changes how the model reasons

What this cookbook didn't cover

Non-API surfaces. This cookbook only addresses cost optimization levers on the Claude API. It doesn't cover framework or product abstractions like the Agent SDK, Claude Code, or Managed Agents, which wrap the API and several of these levers for you.

Building evals. Optimizing cost on your own workloads requires a robust eval suite to avoid severe quality regressions. If you need assistance building evals, start with Demystifying evals for AI agents and the webinar Evals for AI agents: how product builders get the most out of every new model.

Latency optimization. Several of the techniques above trade added latency for lower cost, most obviously the Batch API, tool_search deferral, and code execution round-trips. Tuning for latency involves a different set of tradeoffs and we plan to cover it in a follow-up cookbook.

Commercial pricing. Pricing that isn't set by a request parameter, like committed-use discounts and workspace spend limits, is also out of scope. If your steady-state spend is material, talk to your Anthropic account team.

Conclusion

Cost optimization is iterative. The frontier you land on today shifts as your workload changes, as new models ship, and as your eval set grows to cover the edge cases production sends you. Keep the eval and dollars-per-task logging in your loop, rerun the sweep when something moves, and treat the rest of this cookbook as a reference for cost optimization levers that might help down the road.

Was this page helpful?