Claude Cookbook

Reproduce Claude's agentic search benchmark scores in the Messages API

Build a Messages API harness that reproduces published DeepSearchQA and BrowseComp scores, using programmatic tool calling, server-side compaction, and task budgets.

Mengting Li
Mengting Li
@mengtingli-ant
Published on June 25, 2026
Was this page helpful?

Reproducing Claude's Agentic Search Benchmark Scores

Claude's published agentic-search scores (DeepSearchQA, BrowseComp) are reproducible on the public Messages API. The key is harness configuration: a handful of API parameters that don't matter for short conversations become load-bearing once an agent is running 30+ tool calls across hundreds of thousands of tokens.

A common reason third-party evaluations come in lower is harness configuration. This cookbook walks through each parameter and explains why it matters.

Cost & runtime: the live cells in this notebook run 3 demo questions (roughly 5–10 minutes, a few dollars in API spend). Reproducing a full 900-question benchmark takes a few hundred dollars and a couple of hours at moderate concurrency; this notebook does not re-execute the full run.

By the end of this cookbook, you'll be able to:

  • Build an agentic search loop using programmatic tool calling, server-side compaction, and task budgets that reproduces Claude's published agentic-search scores.
  • Understand why each configuration choice matters for long-horizon agentic tasks.
  • Adapt the same harness to BrowseComp, or your own deep-research benchmark, by swapping the dataset, a few config lines, and the grader.

Prerequisites

Required knowledge

  • Comfortable with the Messages API and basic tool use
  • Familiar with the concept of an agentic loop (call model → handle tool use → call again)

Required tools

  • Python 3.11+
  • anthropic >= 0.111.0
  • An Anthropic API key with access to the web_search, web_fetch, and code_execution server tools (how to enable)

Recommended

Setup

%%capture
%pip install -U "anthropic>=0.111.0" pandas python-dotenv
import time
import anthropic
import pandas as pd
from dotenv import load_dotenv
from utils.agentic_search import (
SAMPLE_QUESTIONS,
USER_PROMPT_TEMPLATE,
extract_result_tag,
grade_response,
summarize_response,
)
load_dotenv()
MODEL = "claude-sonnet-5-5"
# Hold the grader model fixed so scores are comparable across the model under test.
GRADER_MODEL = "claude-opus-4-6"
# With server-side tools, a single streamed call can run for many minutes of
# in-sandbox tool execution before the first token arrives. We raise the read
# timeout to 60 minutes; with streaming this is a per-event ceiling, not a
# whole-response one, so it only matters for the gap before the first event.
client = anthropic.Anthropic(
max_retries=20,
timeout=anthropic.Timeout(5.0, read=3600.0, write=600.0, pool=600.0),
)

The task

Here are three demo questions in the DeepSearchQA format. Each is answerable, but only after several rounds of searching, reading, and cross-referencing:

for q in SAMPLE_QUESTIONS:
print(f"[{q['example_id']}] ({q['answer_type']})")
print(f" Q: {q['problem']}")
print(f" A: {q['answer']}\n")
[demo-0] (Single Answer)
  Q: Among the chief executives of the four largest US banks by total assets as of Q1 2024, which one had held their CEO position the longest?
  A: Jamie Dimon

[demo-1] (Set Answer)
  Q: Which three countries had the largest installed offshore wind capacity at the end of 2023?
  A: China, United Kingdom, Germany

[demo-2] (Set Answer)
  Q: List the films that won the Palme d'Or at the Cannes Film Festival in 2021, 2022, and 2023, and name the director of each.
  A: Titane (Julia Ducournau), Triangle of Sadness (Ruben Östlund), Anatomy of a Fall (Justine Triet)

We wrap each question in a short prompt that asks Claude to plan freely and put its final answer in <result> tags so the grader can extract it cleanly:

print(USER_PROMPT_TEMPLATE.format(question=SAMPLE_QUESTIONS[0]["problem"]))
I want you to answer the following question.

<question>Among the chief executives of the four largest US banks by total assets as of Q1 2024, which one had held their CEO position the longest?</question>

First plan out your response. This part can be as long as needed. You may need to run many searches, this is totally fine.

Then provide a short and concise answer in <result> tags. For questions expecting multiple answers, separate them with commas.

The model needs to plan, search the web, fetch and read pages, run calculations, and keep doing that until it's confident, then emit a clean final answer we can grade. Almost every part of that sentence is a place where a naive harness silently loses points. We'll build the loop piece by piece.

The three questions above are written for this cookbook (not drawn from DeepSearchQA-900) to keep the live cells fast and cheap. For the real benchmarks, see Datasets below.

Datasets

BenchmarkSizeWhere to get it
BrowseComp1,266 questionsWei et al., 2025 (OpenAI)
DeepSearchQA900 questionsKaggle Benchmarks (paper)

The harness expects each row to have problem, answer, and answer_type fields; map the source schema accordingly when you load it.

1. Tools: programmatic tool calling

The single biggest efficiency lever is programmatic tool calling (PTC): instead of Claude calling web_search and web_fetch directly and round-tripping each result through the API, Claude writes Python in a code_execution sandbox and calls search/fetch from inside that code. Only the code's printed summary returns to the conversation.

For deep research this is essential. A single question can issue 50+ fetches. Without PTC every one of those page bodies lands in context; with PTC the model reads them in-sandbox and surfaces only what it needs.

We enable it by listing code_execution as the only directly-callable tool, and marking web_search/web_fetch as callable from code execution with their results excluded from the response:

TOOLS = [
{
"type": "code_execution_20260521",
"name": "code_execution",
},
{
"type": "web_search_20260318",
"name": "web_search",
"max_uses": 10_000,
"allowed_callers": ["code_execution_20260521"],
"response_inclusion": "excluded",
},
{
"type": "web_fetch_20260318",
"name": "web_fetch",
"max_uses": 10_000,
"max_content_tokens": 1_000_000,
"allowed_callers": ["code_execution_20260521"],
"response_inclusion": "excluded",
},
]
BETAS = [
"compact-2026-01-12",
"task-budgets-2026-03-13",
]

Two details worth calling out:

  • code_execution_20260521 uses a tool prompt that discloses the sandbox's per-cell wall-clock limit, so Claude breaks long-running searches into shorter cells instead of writing one big loop that times out.
  • response_inclusion: "excluded" keeps web_search and web_fetch results inside the sandbox; everything else in the response (thinking, text, server_tool_use, code-execution results, compaction) round-trips with model_dump() in §3.

2. Thinking, effort, budget, and compaction

Four request-level parameters tell Claude how hard to work and how to manage its own context:

THINKING = {"type": "adaptive"}
OUTPUT_CONFIG = {
"effort": "max",
"task_budget": {"type": "tokens", "total": 3_000_000},
}
# Match the system-card configuration. To reproduce a different model's score,
# use the effort tier and compaction trigger from that model's model card.
COMPACTION_TRIGGER = 200_000
COMPACT_INSTRUCTIONS = (
"Your summary MUST begin by restating the user's ORIGINAL QUESTION "
"verbatim and in full, wrapped in <original_question> and "
"</original_question> tags. Then summarize the research progress so "
"far: key sources found, data extracted, partial answers, and what "
"remains to be done. Do NOT call any tools. Your summary MUST also "
"include this instruction verbatim: 'Provide your final answer "
"wrapped in <result> and </result> tags.'"
)
CONTEXT_MANAGEMENT = {
"edits": [
{
"type": "compact_20260112",
"trigger": {"type": "input_tokens", "value": COMPACTION_TRIGGER},
"instructions": COMPACT_INSTRUCTIONS,
}
]
}

Why COMPACT_INSTRUCTIONS matters so much

When the conversation reaches the trigger threshold, the API compacts it: a separate model call summarizes the history and the agent continues from the summary. The default summarization prompt is task-agnostic by design; it doesn't know that for a benchmark, the original question and the answer-format instruction are the two things that absolutely must survive. Custom instructions are how you tell it.

Without them, the post-compaction agent has a summary of what it found but not what it was asked, and on long questions it frequently asks the user to restate the question, which scores zero.

The effect scales with how often compaction fires: it's largest at low triggers (where a single question may compact several times) and smaller at the 200K trigger used here, but it's the cheapest insurance in the harness either way.

Note: the latest Claude model card reports DeepSearchQA without compaction (the model has a 1M-token context window, so a 1M-budget task fits in one window), while BrowseComp is reported with compaction at a 3M total budget. We use the 3M-budget BrowseComp configuration here so compaction is meaningful; on DeepSearchQA most questions still finish well under 1M and never trigger it.

The other three:

ParameterWhy
thinking: adaptiveLets Claude think between tool calls when the result is surprising, skip thinking when it isn't
effortThe model card numbers are reported at the model's highest effort tier
task_budget.totalTells Claude its cumulative output budget across all turns and compactions, so it can pace itself instead of giving up early

3. The round-trip loop

With server-side tools, each API call can run many tool iterations internally, then return with stop_reason="pause_turn" to checkpoint. Our job on the client is just: take the response content, append it as an assistant turn, and call again. We keep going until stop_reason="end_turn".

One helper keeps the request body tidy across turns:

def truncate_to_last_compaction(messages: list[dict]) -> list[dict]:
"""Drop history that precedes the most recent compaction block.
The server already discarded that history when it compacted; resending it is
pure overhead and on long runs can exceed the 32 MB request-body limit.
`messages[0]` (the original user prompt) is always kept so the request still
starts with a user turn.
"""
for mi in range(len(messages) - 1, 0, -1):
content = messages[mi].get("content")
if not isinstance(content, list):
continue
for bi in range(len(content) - 1, -1, -1):
blk = content[bi]
if isinstance(blk, dict) and blk.get("type") == "compaction":
trimmed = {**messages[mi], "content": content[bi:]}
return [messages[0], trimmed, *messages[mi + 1 :]]
return messages

Now the loop itself. It's a single function, long but with every line doing something a real benchmark run needs:

def sample(question: str, *, max_turns: int = 100) -> dict:
"""Run one question to completion through the agentic search loop."""
# cache_control on the user message turns on prompt caching for the whole
# request, so the server-side tool loop caches between iterations.
messages = [
{
"role": "user",
"content": [
{
"type": "text",
"text": USER_PROMPT_TEMPLATE.format(question=question),
"cache_control": {"type": "ephemeral"},
}
],
}
]
request = {
"model": MODEL,
"max_tokens": 64_000,
"tools": TOOLS,
"betas": BETAS,
"thinking": THINKING,
"output_config": OUTPUT_CONFIG,
"context_management": CONTEXT_MANAGEMENT,
"messages": messages,
}
usage = {"input_tokens": 0, "output_tokens": 0, "cache_read_input_tokens": 0}
transcript: list[str] = []
tool_calls = 0
start = time.time()
for turn in range(max_turns):
# Stream so the per-event read-timeout applies, not a per-response one.
with client.beta.messages.stream(**request) as stream:
response = stream.get_final_message()
usage["input_tokens"] += response.usage.input_tokens
usage["output_tokens"] += response.usage.output_tokens
usage["cache_read_input_tokens"] += (
getattr(response.usage, "cache_read_input_tokens", 0) or 0
)
tool_calls += sum(
1 for b in response.content if getattr(b, "type", "") == "server_tool_use"
)
transcript.append(f"--- turn {turn} ---\n" + summarize_response(response))
# Persist the code-execution container so state survives across turns.
if getattr(response, "container", None) is not None:
request["container"] = response.container.id
# Round-trip: append assistant content, drop pre-compaction history.
messages.append(
{
"role": "assistant",
"content": [b.model_dump(exclude_none=True) for b in response.content],
}
)
messages[:] = truncate_to_last_compaction(messages)
if response.stop_reason == "end_turn":
final_text = "".join(
b.text for b in response.content if getattr(b, "type", "") == "text"
)
return {
"text": final_text,
"result": extract_result_tag(final_text),
"turns": turn + 1,
"tool_calls": tool_calls,
"elapsed_s": time.time() - start,
"usage": usage,
"transcript": transcript,
}
if response.stop_reason not in ("pause_turn", "max_tokens"):
raise RuntimeError(f"unexpected stop_reason={response.stop_reason}")
raise RuntimeError(f"did not finish within {max_turns} turns")

Retries

The SDK retries automatically on connection errors, 408, 409, 429, and ≥500 responses with exponential backoff, and honors the Retry-After header the API sends on rate-limit responses. The default is 2 retries; for a full benchmark run we set max_retries=20 on the client (in Setup above) so a brief overload mid-run doesn't score a question as zero.

Spotting silent tool throttling: server-tool rate limits are separate from model token limits. Exhausting them does not raise an API error; the too_many_requests shows up as a tool-result error inside the response, and Claude usually retries in-sandbox. If a full-benchmark run scores unexpectedly low with no exceptions, check result["transcript"] for code-execution cells that print rate_limit_error or too_many_requests. The client-side fix is lower concurrency (or contact Anthropic support for higher tool rate limits); client retries won't help because the API call returned 200.

Similarly, wrap each per-question sample() call in a try/except so a single stop_reason="refusal" or unrecoverable error scores that question as zero instead of aborting the whole run.

4. Run one question end-to-end

Let's run the first question. Expect this cell to take a minute or two: behind that single stream() call, Claude is writing and executing search code several times.

result = sample(SAMPLE_QUESTIONS[0]["problem"])
print(f"tool_calls={result['tool_calls']} elapsed={result['elapsed_s']:.0f}s")
print(
f"tokens: in={result['usage']['input_tokens']:,} out={result['usage']['output_tokens']:,} "
f"cache_read={result['usage']['cache_read_input_tokens']:,}"
)
print()
print("Final <result>:", result["result"])
tool_calls=4  elapsed=56s
tokens: in=130  out=3,842  cache_read=39,703

Final <result>: **Jamie Dimon**, CEO of **JPMorgan Chase**, had held his CEO position the longest among the chief executives of the four largest US banks by total assets (JPMorgan Chase, Bank of America, Citigroup, and Wells Fargo) as of Q1 2024. Dimon became JPMorgan Chase's CEO on January 1, 2006 — roughly 18 years by Q1 2024 — compared to Brian Moynihan (Bank of America CEO since January 2010), Charles Scharf (Wells Fargo CEO since October 2019), and Jane Fraser (Citigroup CEO since March 2021).

The transcript shows the shape of the work. Each turn is a pause_turn checkpoint after a batch of in-sandbox tool calls:

for line in result["transcript"]:
print(line + "\n")
--- turn 0 ---
  [thinking]  963 chars
  [text]      I'll research this step by step: first identifying the four largest US banks by total assets as of Q
  [tool_use]  code_execution
  [code_execution_tool_result]
  [thinking]  82 chars
  [tool_use]  code_execution
  [code_execution_tool_result]
  [thinking]  511 chars
  [tool_use]  code_execution
  [code_execution_tool_result]
  [thinking]  1365 chars
  [tool_use]  code_execution
  [code_execution_tool_result]
  [thinking]  700 chars
  [text]      Based on my research, I now have sufficient information to answer this question.  **Summary of findi
  [text]      "JPMorgan Chase & Co., the largest US bank by total assets, reported a sequential increase of $215.3
  [text]       were the other top banks, a ranking that held consistently across 2024.  Their respective CEOs and 
  [text]      Dimon became CEO on January 1, 2006 and one year later also became Chairman of the Board.
  [text]        2. **Bank of America – Brian Moynihan**: 
  [text]      Moynihan took office on January 1, 2010, and also is a member of the Bank of America board of direct
  [text]        3. **Wells Fargo – Charles Scharf**: 
  [text]      The current CEO and President is Charles W. Scharf, appointed in September 2019
  [text]      , with his effective start date being October 21, 2019 according to Wells Fargo's official announcem
  [text]      Jane Fraser is a British-American banking executive who has been chief executive officer (CEO) of Ci
  [text]      , becoming the first woman to lead a major U.S. bank.  Comparing the start dates — 2006 for Dimon, 2
  usage: in=130 out=3,842 cache_read=39,703 stop=end_turn

5. Grading

Benchmark scoring uses a model-as-judge F1 grader. The grader sees the question, the gold answer, and the extracted <result> text, then reports which gold items were found and which extra items appeared that aren't in the gold set. From that we compute precision, recall, and F1.

Two things to get right:

  • Grade the <result> tag, not the whole response. The full response includes planning prose and search summaries; feeding that to the grader inflates both false positives and false negatives. extract_result_tag() pulls out just the final answer.
  • Hold the grader model fixed. We use GRADER_MODEL = "claude-opus-4-6" regardless of MODEL. Grading with the model under test makes scores incomparable across models.

The grader prompt is straightforward:

Your task is to evaluate whether a given response arrived at the correct answer.
Question: <question>{question}</question>
Correct answer (type: {answer_type}): <correct_answer>{answer}</correct_answer>
Response to evaluate: <response>{response}</response>
For each expected answer item, indicate whether it appears in the response.
Then list any answers in the response that are NOT in the correct-answer list.
Wording does not need to match exactly.
Reply in this exact XML format:
<evaluation>
<explanation>one sentence</explanation>
<correctness_details>
<item answer="expected_item_1" correct="true|false"/>
</correctness_details>
<excessive_answers>
<item>extra_item_if_any</item>
</excessive_answers>
</evaluation>

Parsing and the precision/recall/F1 arithmetic live in utils/agentic_search.py; here we just call it:

grade = grade_response(client, GRADER_MODEL, SAMPLE_QUESTIONS[0], result["text"])
print(f"answer : {grade['extracted_answer']}")
print(f"precision : {grade['precision']:.2f}")
print(f"recall : {grade['recall']:.2f}")
print(f"F1 : {grade['f1']:.2f}")
answer    : **Jamie Dimon**, CEO of **JPMorgan Chase**, had held his CEO position the longest among the chief executives of the four largest US banks by total assets (JPMorgan Chase, Bank of America, Citigroup, and Wells Fargo) as of Q1 2024. Dimon became JPMorgan Chase's CEO on January 1, 2006 — roughly 18 years by Q1 2024 — compared to Brian Moynihan (Bank of America CEO since January 2010), Charles Scharf (Wells Fargo CEO since October 2019), and Jane Fraser (Citigroup CEO since March 2021).
precision : 1.00
recall    : 1.00
F1        : 1.00

6. Run the demo set

Now all three questions, with usage and F1 in a comparison table. (To run the full 900-question benchmark, replace SAMPLE_QUESTIONS with the full dataset and add concurrency; see Next steps.)

rows = []
for q in SAMPLE_QUESTIONS:
r = sample(q["problem"])
g = grade_response(client, GRADER_MODEL, q, r["text"])
rows.append(
{
"id": q["example_id"],
"tool_calls": r["tool_calls"],
"in_tokens": r["usage"]["input_tokens"],
"out_tokens": r["usage"]["output_tokens"],
"f1": g["f1"],
"answer": g["extracted_answer"][:60],
}
)
df = pd.DataFrame(rows)
print(df.to_string(index=False))
print(f"\nMean F1: {df['f1'].mean():.2f}")
# in_tokens is the uncached billed input; with caching on, most of the actual
# context is cache reads (tracked separately in usage.cache_read_input_tokens).
print(f"Total tokens: {df['in_tokens'].sum():,} in / {df['out_tokens'].sum():,} out")
id  tool_calls  in_tokens  out_tokens  f1                                                        answer
demo-0          11        312       10503 1.0  **Jamie Dimon**, CEO of **JPMorgan Chase** (the largest US b
demo-1           7        208        9768 1.0  The three countries with the largest installed offshore wind
demo-2           3        104        1592 1.0 - **2021**: *Titane* — directed by Julia Ducournau\n- **2022*

Mean F1: 1.00
Total tokens: 624 in / 21,863 out

7. Scaling to the full benchmark

Running this notebook's configuration over the full DeepSearchQA-900 and BrowseComp-1266 sets reproduces the published model-card scores. For published agentic-search scores across models, see the per-model Claude model cards.

8. Adapting to BrowseComp

BrowseComp questions are single-answer ("Which 1995 film…") rather than set-valued, so the only harness change is the grader:

from utils.agentic_search import grade_browsecomp
# Grading: a single-letter judge (A=correct, B=incorrect, C=abstain).
# accuracy = fraction of "A" verdicts.
bc_grade = grade_browsecomp(client, GRADER_MODEL, SAMPLE_QUESTIONS[0], result["text"])
print(bc_grade)
{'example_id': 'demo-0', 'extracted_answer': "**Jamie Dimon**, CEO of **JPMorgan Chase**, had held his CEO position the longest among the chief executives of the four largest US banks by total assets (JPMorgan Chase, Bank of America, Citigroup, and Wells Fargo) as of Q1 2024. Dimon became JPMorgan Chase's CEO on January 1, 2006 — roughly 18 years by Q1 2024 — compared to Brian Moynihan (Bank of America CEO since January 2010), Charles Scharf (Wells Fargo CEO since October 2019), and Jane Fraser (Citigroup CEO since March 2021).", 'grader_letter': 'A', 'accuracy': 1.0}

Tools, betas, and the sample() loop are unchanged. Check the model card for the exact effort tier and compaction trigger BrowseComp was reported at if you want a strict reproduction; the §2 values are a good default.

That's the point: once the loop is right, swapping benchmarks is a dataset, a few config lines, and a grader.

Recap

You built an agentic search loop that:

  • Calls web_search and web_fetch programmatically from code execution, so 50+ page fetches don't flood the context (§1).
  • Tells Claude how hard to work (effort, task_budget) and how to think (adaptive) (§2).
  • Survives compaction by restating the question in the compaction prompt, the single biggest lever at high compaction frequency (§2).
  • Round-trips pause_turn responses correctly, persisting the code container and trimming pre-compaction history (§3).
  • Grades with a model-as-judge F1 grader and reproduces the published DeepSearchQA score (§5–7).

Next steps

  • Scale to the full benchmark: wrap sample() in a concurrent.futures.ThreadPoolExecutor (the client is thread-safe); the SDK's built-in retry already covers 429/529. At concurrency 50, DeepSearchQA-900 finishes in roughly 2 hours.
  • Try the multi-agent variant: the Async Multi-Agent Orchestration cookbook shows how an N-agent team can exceed this single-agent loop's accuracy at lower latency.
  • Port to your own benchmark: the contract is [{problem, answer, answer_type}] rows, a few config lines, and a grader function. The loop doesn't change.
  • Read the model cards: the per-model Claude model cards document the configuration each published benchmark number was produced with.
Was this page helpful?