Claude Cookbook

Classifier fallback and billing for Claude Fable 5

Detect safety classifier blocks on Fable 5 and fall back to Opus 4.8 with server-side or SDK-based client-side fallback, including streaming behavior and the new billing changes.

Alexander Bricken
Alexander Bricken
@Briiick
Mahesh Murag
Mahesh Murag
@maheshmurag
Mikaela Grace
Mikaela Grace
@mikaelagrace
Published on June 9, 2026
Was this page helpful?

Classifier Fallback & Billing

Claude Fable 5's advanced capabilities in areas like cybersecurity, biology, and chemistry create real risk of misuse: the same skills that make it useful could help bad actors build cyberattacks or dangerous weapons. For that reason, Claude Fable 5 ships with safeguards in these specific areas, and automated safety checks run on every request. These checks block requests in areas including:

  • Offensive cybersecurity techniques — building exploits, malware, or attack tooling
  • Biology and life sciences — lab methods or molecular mechanisms
  • Development of competing AI models — requests that could assist building frontier AI systems
  • Extraction of the model's summarized thinking

These safeguards are deliberately conservative. They are tuned first for robustness, which means benign technical work sometimes triggers them. We are releasing Fable 5 with fallback to Opus 4.8 on every topic related to biology and cybersecurity, as a way of bringing you Fable's Mythos-level capability faster in all other areas. We will continue to reduce false-positive rates for Fable 5 after launch.

API customers should configure fallback from Claude Fable 5 to Opus 4.8 — either with the built-in server-side fallback feature (available on the native Claude API and Claude Platform on AWS) or with client-side fallback logic built on the Anthropic SDK helpers.

Some requests blocked before any output are billed, and a cached prompt prefix carried over to the fallback request is billed at the reduced cache-read rate instead of as a new cache write. When you are not using server-side fallback, that reduced rate needs a fallback credit token, which the SDK's fallback middleware redeems for you — see below.

What this guide covers

  1. What a classifier block looks like
  2. Server-side fallback (recommended)
  3. Streaming
  4. Billing changes
  5. Client-side fallback with the SDK
  6. Common anti-patterns
%%capture
%pip install -U "anthropic>=0.108.0"
import os
from dotenv import load_dotenv
load_dotenv()
PRIMARY_MODEL = "claude-fable-5"
FALLBACK_MODEL = "claude-opus-4-8"
SERVER_SIDE_FALLBACK_BETA = "server-side-fallback-2026-06-01"
FALLBACK_CREDIT_BETA = "fallback-credit-2026-06-01"
# Anthropic() reads ANTHROPIC_API_KEY from the environment. Add it to a .env
# file (loaded above) or export it in your shell before running the live examples.
if not os.environ.get("ANTHROPIC_API_KEY"):
print(
"ANTHROPIC_API_KEY is not set - add it to .env or export it."
)

1. What a classifier block looks like

A classifier block is what the API returns when a request appears to violate our safeguards. The API returns 200 with stop_reason: "refusal" and a stop_details object describing the category:

{
"stop_reason": "refusal",
"stop_details": {
"type": "refusal",
"category": "cyber",
"explanation": "This request triggered restrictions on violative cyber content and was blocked under Anthropic's Usage Policy..."
},
"content": [...]
}

Branch your logic on stop_reason, not on content or stop_details. stop_details is informational and can be null, which you should treat as a generic refusal (unspecific to the categories below).

When present, category is one of "cyber", "bio", "frontier_llm", or "reasoning_extraction". This can help you refine your fallback choice:

categoryfires on
cyberoffensive cybersecurity content (exploits, malware, attack tooling)
biobiology / life-sciences content (lab methods, molecular mechanisms)
frontier_llmrequests that could assist the development of competing AI models
reasoning_extractionrequests that attempt to extract the model's summarized thinking

Classifier blocks are distinct from model refusals (the model itself declining for other policy reasons). Both surface as stop_reason: "refusal", but stop_details.category tells you which classifier blocked you.

Note: When you are not using the server-side fallback feature, stop_details also includes a fallback_credit_token, which you use to bill your fallback model request as a cache read — see Billing changes.

The Messages API can run the fallback for you. Pass fallbacks with [{"model": "claude-opus-4-8"}] and the server-side-fallback-2026-06-01 beta header. If Fable's classifiers block the turn, the API automatically retries it with Opus 4.8 — annotated so you can tell what happened.

The automatic fallback feature is currently supported on the Claude API and Claude Platform on AWS. Today it only supports falling back from Fable 5 to Opus 4.8; we expect to expand this.

curl https://api.anthropic.com/v1/messages \
-H "x-api-key: $ANTHROPIC_API_KEY" \
-H "anthropic-version: 2023-06-01" \
-H "anthropic-beta: server-side-fallback-2026-06-01" \
-H "content-type: application/json" \
-d '{
"model": "claude-fable-5",
"max_tokens": 1024,
"fallbacks": [
{ "model": "claude-opus-4-8" }
],
"messages": [
{ "role": "user", "content": "Hello, world" }
]
}'

When the fallback can't run

When you've configured fallbacks but the API can't reach the fallback model — its rate limit is exhausted or it's overloaded — the turn still comes back as a refusal, and stop_details.recommended_model names the canonical model id to retry directly:

{
"stop_reason": "refusal",
"stop_details": {
"type": "refusal",
"category": "cyber",
"recommended_model": "claude-opus-4-8"
}
}

recommended_model is populated only in this case (fallbacks configured and the fallback couldn't execute). On a plain block with no fallbacks configured, it isn't present — which is why it's absent from the basic example in section 1.

# Fable applies extra safety filters. With a fallback chain configured, the API
# retries blocked turns on the next model server-side. A stop_reason of "refusal"
# means the whole chain refused.
from anthropic import Anthropic
client = Anthropic()
def chat_turn(messages, max_tokens=1024):
"""One API call; the server handles the fallback."""
return client.beta.messages.create(
model=PRIMARY_MODEL,
max_tokens=max_tokens,
messages=messages,
betas=[SERVER_SIDE_FALLBACK_BETA],
fallbacks=[{"model": FALLBACK_MODEL}],
)

Detecting fallback (non-streaming)

A fallback response carries a {"type": "fallback"} content block at each switch point, and usage.iterations records per-model usage. Note that a sticky-served turn — one routed directly to the fallback model because an earlier turn in the conversation fell back — carries no fallback block, because the request was routed directly and there is no boundary in content to mark. usage.iterations is the reliable way to tell whether a fallback model served the turn.

def fallback_hops(response):
"""(from_model, to_model) for each hop that ran and blocked this turn."""
hops = []
for b in response.content:
if getattr(b, "type", None) == "fallback":
d = b.model_dump() if hasattr(b, "model_dump") else dict(b)
hops.append((d["from"]["model"], d["to"]["model"]))
return hops
def served_by_fallback(response):
"""True whenever a fallback model served the response, INCLUDING a
sticky-served turn (which carries no fallback block). usage.iterations is
the best way to check whether a turn was served by a fallback model."""
iters = getattr(response.usage, "iterations", None) or []
return any(
(i.get("type") if isinstance(i, dict) else getattr(i, "type", None))
== "fallback_message"
for i in iters
)
response = chat_turn([{"role": "user", "content": "Hello, world"}])
hops = fallback_hops(response)
for from_model, to_model in hops:
print(f"[{from_model} blocked \u2014 continued on {to_model}]")
if not hops and served_by_fallback(response):
print(f"[sticky: served directly by {response.model}]")

Detecting fallback while streaming

Watch for a content_block_start event whose block is {"type": "fallback"} — that marks an in-stream switch point. But for the definitive per-turn answer, check usage.iterations on the final message, exactly as you would for a non-streaming response. That check is reliable in every case, including a stream that was served directly by the fallback model, so use it as your source of truth rather than depending on the in-stream events alone.

with client.beta.messages.stream(
model=PRIMARY_MODEL,
max_tokens=1024,
messages=[{"role": "user", "content": "Hello, world"}],
betas=[SERVER_SIDE_FALLBACK_BETA],
fallbacks=[{"model": FALLBACK_MODEL}],
) as stream:
for event in stream:
if (
getattr(event, "type", None) == "content_block_start"
and getattr(event.content_block, "type", None) == "fallback"
):
fb = event.content_block
fb = fb.model_dump() if hasattr(fb, "model_dump") else dict(fb)
print(f"[switching: {fb['from']['model']} -> {fb['to']['model']}]")
final = stream.get_final_message()
# Definitive per-turn check, same as non-streaming: usage.iterations also
# catches a stream served directly by the fallback model (no in-stream event).
if served_by_fallback(final):
print(f"[fallback model served this stream: {final.model}]")

The fallback response shape

A fallback response contains message.model (the model that eventually answered), a {"type": "fallback"} content block marking each switch point, and per-attempt usage in usage.iterations:

{
"id": "msg_01Ab...",
"type": "message",
"role": "assistant",
"model": "claude-opus-4-8",
"content": [
{ "type": "fallback", "from": { "model": "claude-fable-5" }, "to": { "model": "claude-opus-4-8" } },
{ "type": "text", "text": "..." }
],
"stop_reason": "end_turn",
"stop_details": null,
"usage": {
"input_tokens": 412, "output_tokens": 264,
"cache_read_input_tokens": 0, "cache_creation_input_tokens": 0,
"iterations": [
{ "type": "message", "model": "claude-fable-5", "input_tokens": 408, "output_tokens": 0,
"cache_read_input_tokens": 0, "cache_creation_input_tokens": 0 },
{ "type": "fallback_message", "model": "claude-opus-4-8", "input_tokens": 412, "output_tokens": 264,
"cache_read_input_tokens": 0, "cache_creation_input_tokens": 0 }
]
}
}

Per-attempt overrides. Each fallback entry may override max_tokens, thinking, output_config, and speed for that attempt only (output_config and speed additionally require the same beta headers as the corresponding top-level fields). The request with an entry's overrides merged in must be a correctly formatted direct request to that entry's model.

{
"model": "claude-fable-5",
"max_tokens": 1024,
"fallbacks": [
{ "model": "claude-opus-4-8", "max_tokens": 8192, "thinking": {"type": "disabled"}, "speed": "fast" }
],
"messages": [
{ "role": "user", "content": "Hello, world" }
]
}

Billing. usage.input_tokens is counted once for the turn. usage.output_tokens reflects the answer. Use usage.iterations if you need exact per-model attribution.

3. Streaming

In streaming, fallback is designed to work automatically. If the classifier blocks before any output reaches you, the stream starts with the fallback model's response. This retry is invisible and no fallback SSE event is emitted.

If the classifier blocks mid-stream, the retry happens on the same stream too: the partial output is kept, a {"type": "fallback"} content block marks the boundary, and the fallback model continues from the partial. Nothing streamed is ever discarded.

def stream_turn(messages, max_tokens=1024):
with client.beta.messages.stream(
model=PRIMARY_MODEL,
max_tokens=max_tokens,
messages=messages,
betas=[SERVER_SIDE_FALLBACK_BETA],
fallbacks=[{"model": FALLBACK_MODEL}],
) as stream:
# Nothing streamed is ever discarded: after a mid-stream block, the
# final message is partial + fallback block + continuation.
final = stream.get_final_message()
if final.stop_reason == "refusal":
return final # the whole chain refused
text = "".join(b.text for b in final.content if b.type == "text")
print(f"{final.model}: {text}")
return final

4. Billing changes

This section covers how blocked requests and fallback are billed. These behaviors apply automatically when you use fallback and the Anthropic SDK helpers. Action is only needed to adopt the cache-read billing change, and only when you are not using server-side fallback.

1. Pre-stream blocks are billed in some categories. A request blocked before any output tokens were returned is billed like any other request, at the rates of the model that was requested, when its stop_details.category is "bio", "frontier_llm", or "reasoning_extraction". As of September 23, 2026, pre-stream blocks in any other category, or with no category, are not billed; Refusals and fallback has the current list. Billing applies only to categories whose safeguards have low false-positive rates, where it mainly raises the cost of repeated attempts to get around them. If you fall back after a billed block, the fallback request is billed too, so both are charged, though item 2 below offsets the prompt-cache cost of the retry.

A request blocked mid-stream (after output tokens have started streaming) bills the input tokens and the output already streamed at normal rates, whatever its category.

2. Fable 5 → Opus 4.8 fallback input tokens are billed as a cache hit. Normally, switching to another model is billed as a cache write, which is 1.25× (5-min TTL) or 2× (60-min TTL) higher than the base input-token cost. Instead, we bill these Opus tokens as if they had already been cached — i.e. as a cache read, which is 10% of the base input-token price.

  • Using the server-side fallback feature: this billing change is applied automatically.
  • Not using the server-side fallback feature: see the credit-token flow below.

Redeeming the fallback credit token (client-side fallback only)

Fable requests blocked by safety classifiers include a fallback_credit_token in stop_details. The token is present only when the blocked request had a billable cached prefix, and is null otherwise.

To redeem it:

  1. Send your subsequent Opus 4.8 request with the anthropic-beta: fallback-credit-2026-06-01 header.
  2. Pass the token as a top-level fallback_credit_token parameter.
  3. Keep the prompt-shaping fields identical to the blocked request — the exact same system, messages, and tools.

The prefix that was cached on the Fable request is then billed at the cache-read rate instead of cache-write. The switching cost is refunded, so the retry costs what it would have if the conversation had been on Opus all along.

Validity: the token is valid only on Opus 4.8 requests that occur within 5 minutes of the blocked Fable 5 request and originate from the same org and workspace.

Mid-stream blocks. If the Fable 5 request is blocked in the middle of streaming output tokens, stop_details also includes fallback_has_prefill_claim: true alongside the credit token. This means that in your subsequent Opus 4.8 request you can append that partial output as an assistant prefill and continue from where Fable stopped — something normally not allowed in Opus 4.8 requests.

def redeem_credit_after_block(blocked_response, messages, system=None, tools=None, max_tokens=1024):
"""Retry a classifier-blocked Fable turn on Opus 4.8, redeeming the
fallback credit token so the cached prefix is billed at the cache-read
rate. Use this only when you are NOT using server-side fallback.
Pass the same `system`, `messages`, and `tools` as the blocked request."""
details = blocked_response.stop_details
credit = getattr(details, "fallback_credit_token", None) if details else None
# The system, messages, and tools must be IDENTICAL to the blocked request.
kwargs = {"model": FALLBACK_MODEL, "max_tokens": max_tokens, "messages": messages}
if system is not None:
kwargs["system"] = system
if tools is not None:
kwargs["tools"] = tools
if credit is not None: # present only when the blocked request had a cached prefix
kwargs["betas"] = [FALLBACK_CREDIT_BETA]
kwargs["extra_body"] = {"fallback_credit_token": credit}
return client.beta.messages.create(**kwargs)

5. Client-side fallback with the SDK

Server-side fallback is available on the native Claude API and Claude Platform on AWS, but not currently on Amazon Bedrock, Vertex AI, Microsoft Foundry, or the Message Batches API. For those, or any time you want the fallback logic in your client, the Anthropic SDKs (Python, TypeScript, Go, Java, C#) ship a refusal-fallback middleware.

Configure it once on a client with your fallback model list and a BetaFallbackState, then call client.beta.messages as usual. The middleware:

  • retries a stop_reason: "refusal" turn on the next model in the list (continuing down the chain if a fallback also refuses; if every entry refuses it surfaces the original refusal rather than raising);
  • sends the fallback-credit-2026-06-01 beta header automatically on every request, so you get the cache-read billing change from section 4 without managing tokens yourself;
  • manages the fallback content blocks in conversation history for you;
  • records the accepting model in BetaFallbackState so follow-up turns stay pinned to it.

It is mutually exclusive with the server-side fallbacks parameter; use one or the other. (To send a server-side fallbacks request from an app that installs the middleware, use a separate client instance without it.)

from anthropic import Anthropic, BetaFallbackState, BetaRefusalFallbackMiddleware
# Install the middleware once, with your fallback chain. No per-request betas needed.
client = Anthropic(
middleware=[BetaRefusalFallbackMiddleware([{"model": FALLBACK_MODEL}])],
)
state = BetaFallbackState() # reuse across turns to pin follow-ups to the accepting model
# Non-streaming: a refused Fable turn is retried on Opus 4.8 transparently.
with state:
message = client.beta.messages.create(
model=PRIMARY_MODEL,
max_tokens=1024,
messages=[{"role": "user", "content": "Hello, Claude"}],
)
print(f"served by: {message.model}")
# Streaming: on a refusal the middleware splices the fallback model's events
# onto the same open stream.
with (
state,
client.beta.messages.stream(
model=PRIMARY_MODEL,
max_tokens=1024,
messages=[{"role": "user", "content": "Hello, Claude"}],
) as stream,
):
for event in stream:
if event.type == "text":
print(event.text, end="", flush=True)
final = stream.get_final_message()
print(f"\nserved by: {final.model}")

6. Common anti-patterns

Set the fallback on every request, not once per account. There is no account-level or session-level switch that enables the Opus 4.8 fallback. Each API call must include the fallback configuration. A call that doesn't turn on fallbacks returns a refusal instead of silently retrying on the fallback model.

Audit every code path that builds a request. Features such as retry buttons, message regeneration, and tool-use continuations often construct their own requests, and each one can silently omit the fallback configuration. Set the fallback explicitly at every entry point. (See the migration guide and the claude-api skill to add fallbacks across a codebase quickly.)

Include the fallback on subagent calls, and expect per-agent behavior. If your application runs multiple agents in one session, every agent's calls need the fallback configuration. When a refusal occurs, only the agent that received it moves to the fallback model — the other agents stay on Fable. Do not assume one agent's fallback applies to the whole session. (The same is true of sub-agents in Claude Code: only the sub-agent that hits a refusal falls back to Opus; the rest of the session continues on Fable 5.)

Resubmitting the same request after a refusal just re-refuses. The refused content is still in the conversation history, so resubmitting to the same model re-triggers the block. On stop_reason: "refusal", retry on the fallback model and set a separate indicator so your router knows to stay on the fallback model for the rest of the conversation.

Build serving-model analytics from usage.iterations, not from the model you requested. The response's model field is the model that actually answered, so a fallback-served turn reports Opus 4.8. Analytics recorded against the requested model will be wrong whenever a fallback is used. The reliable per-turn check is usage.iterations in the final usage record.

Handle streaming truncation carefully. When you hit a classifier block mid-stream, omit any thinking, tool_use, or other blocks that appear before the fallback. A truncated tool_use block is unparseable JSON, and another model's thinking blocks will break the next call. If you continue without server-side fallback, use the fallback_has_prefill_claim grant from stop_details rather than pasting the partial response into a completed assistant turn.

Was this page helpful?