Claude Cookbook

Finetuning Claude 3 Haiku on Bedrock

Step-by-step guide to finetuning Claude 3 Haiku on Amazon Bedrock for custom tasks.

David Hershey
David Hershey
@davidhershey
Published on August 19, 2024
Was this page helpful?

Finetuning Claude 3 Haiku on Bedrock

In this notebook, we'll walk you through the process of finetuning Claude 3 Haiku on Amazon Bedrock

What You'll Need

Install Dependencies

%pip install boto3
import boto3

Prep a Dataset

Your dataset for bedrock finetuning needs to be a JSONL file (i.e. a file with a json object on each line).

Each line in the JSONL file should be a JSON object with the following structure:

{
"system": "<optional_system_message>",
"messages": [
{"role": "user", "content": "user message"},
{"role": "assistant", "content": "assistant response"},
...
]
}
  • The system field is optional.
  • There must be at least two messages.
  • The first message must be from the "user".
  • The last message must be from the "assistant".
  • User and assistant messages must alternate.
  • No extraneous keys are allowed.

Sample Dataset - JSON Mode

We've included a sample dataset that teaches a model to respond to all questions with JSON. Here's what that dataset looks like:

import json
sample_dataset = []
dataset_path = "datasets/json_mode_dataset.jsonl"
with open(dataset_path) as f:
for line in f:
sample_dataset.append(json.loads(line))
print(json.dumps(sample_dataset[0], indent=2))

Upload your dataset to S3

Your dataset for finetuning should be available on s3; for this demo we'll write the sample dataset to an s3 bucket you control

bucket_name = "YOUR_BUCKET_NAME"
s3_path = "json_mode_dataset.jsonl"
s3 = boto3.client("s3")
s3.upload_file(dataset_path, bucket_name, s3_path)

Launch Bedrock Finetuning Job

Now that you have your dataset ready, you can launch a finetuning job using boto3. First we'll configure a few parameters for the job:

# Configuration
job_name = "anthropic-finetuning-cookbook-training"
custom_model_name = "anthropic_finetuning_cookbook"
role = "YOUR_AWS_SERVICE_ROLE_ARN"
output_path = f"s3://{bucket_name}/finetuning_example_results/"
base_model_id = (
"arn:aws:bedrock:us-east-1::foundation-model/anthropic.claude-haiku-4-5-20251001-v1:0:200k"
)
# Hyperparameters
epoch_count = 5
batch_size = 4
learning_rate_multiplier = 1.0

Then we can launch the job with boto3

bedrock = boto3.client(service_name="bedrock")
bedrock_runtime = boto3.client(service_name="bedrock-runtime")
bedrock.create_model_customization_job(
customizationType="FINE_TUNING",
jobName=job_name,
customModelName=custom_model_name,
roleArn=role,
baseModelIdentifier=base_model_id,
hyperParameters={
"epochCount": f"{epoch_count}",
"batchSize": f"{batch_size}",
"learningRateMultiplier": f"{learning_rate_multiplier}",
},
trainingDataConfig={"s3Uri": f"s3://{bucket_name}/{s3_path}"},
outputDataConfig={"s3Uri": output_path},
)

You can use this to check the status of your job while its training:

# Check for the job status
status = bedrock.get_model_customization_job(jobIdentifier=job_name)["status"]

Use your finetuned model!

To use your finetuned model, you'll need to host it using Provisioned Throughput in Amazon Bedrock. Once your model is ready with Provisioned Throughput, you can invoked your model via the Bedrock API.

provisioned_throughput_arn = "YOUR_PROVISIONED_THROUGHPUT_ARN"
bedrock = boto3.client("bedrock-runtime", region_name="us-east-1")
body = json.dumps(
{
"anthropic_version": "bedrock-2023-05-31",
"max_tokens": 1000,
"system": "JSON Mode: Enabled",
"messages": [
{
"role": "user",
"content": [{"type": "text", "text": "What is a large language model?"}],
}
],
}
)
response = bedrock_runtime.invoke_model(modelId=provisioned_throughput_arn, body=body)
body = json.loads(response["body"].read().decode("utf-8"))
print(body["content"][0]["text"])
Was this page helpful?