Claude Cookbook

Budgets: cap what a session can spend

Set an enforced list-cost budget on a Managed Agents session, watch spend accumulate through session.usage events, catch the budget_reached pause, and raise, lower, or remove the cap with sessions.update.

CJ Avilla
CJ Avilla
@cj-ant
Published on July 23, 2026
Was this page helpful?

Budgets: cap what a session can spend

An unattended agent has no natural stopping point on cost. A research task with web search can drift into another hundred fetches. A coding loop can retry a flaky test until morning. Without a ceiling you find out from the invoice.

A session budget is an enforced spend cap on a single session. You set a maximum list cost when you create the session. The platform tracks the token cost of every thread in that session at public list prices, and when the running total reaches the cap the session goes idle with the stop reason budget_reached. Its files, tool state, and conversation stay intact. Raise the cap and the work continues from where it stopped.

This notebook walks through:

  • setting a budget on sessions.create
  • reading usage.list_cost and the session.usage snapshot the stream delivers as the turn ends
  • the budget_reached stop and what a paused session keeps
  • raising, lowering, and removing the cap with sessions.update

1. Set up the client

Budgets ride the standard managed-agents-2026-04-01 beta header. The budget parameter and the cost fields on session.usage need anthropic>=0.121.0.

%%capture
%pip install -qU "anthropic>=0.121.0" python-dotenv
import os
import anthropic
from dotenv import load_dotenv
load_dotenv()
BETAS = ["managed-agents-2026-04-01"]
MODEL = os.environ.get("COOKBOOK_MODEL", "claude-sonnet-5-5")
client = anthropic.Anthropic()

2. Build an agent with room to overspend

The agent for this walkthrough writes a competitive landscape brief. It has web search and web fetch, and nothing in its prompt bounds how many sources it reads. That open-endedness is what a budget is for.

env = client.beta.environments.create(
name="budget-demo",
config={"type": "anthropic_cloud", "networking": {"type": "unrestricted"}},
betas=BETAS,
)
analyst = client.beta.agents.create(
name="market_analyst",
description="Writes sourced competitive landscape briefs.",
# Tells Anthropic which cookbook this agent came from. Safe to remove.
metadata={"anthropic_cookbook": "claude-cookbooks/cma-cap-session-spend"},
model={"id": MODEL},
system="""You write competitive landscape briefs for product teams.
Given a market, use web search and web fetch to find the notable vendors, their
positioning, and recent moves. Read primary sources rather than aggregators.
Write the brief to /mnt/session/outputs/brief.md with a Sources section listing every
URL you relied on. Keep researching until you are confident the brief is complete.""",
tools=[
{
"type": "agent_toolset_20260401",
"configs": [{"name": "web_search"}, {"name": "web_fetch"}],
}
],
betas=BETAS,
)
print(f"{analyst.name}: {analyst.id} v{analyst.version}")
market_analyst: agent_staging_014U3BWzuiSNDwfzubN38hnz v1

3. Create the session with a budget

The budget field on sessions.create sets the cap:

{"type": "limit", "max_list_cost": {"currency": "USD", "amount": "10"}}

A few properties worth knowing before you pick a number:

  • amount is an integer string in the currency's minor units: "50" is fifty cents, "2500" is $25.00. It stays a string, and fractional cents are rejected, so no float rounding is ever applied. USD is the only accepted currency, and every cost amount the API returns (usage.list_cost included) uses the same encoding.
  • The cap counts model token cost at public list price, summed across every thread in the session, including subagent threads. List price applies regardless of any negotiated discount, so the cap fires at or before your actual charge, and you can reproduce the number from session.usage plus the public rate card.
  • Every model the session can run needs a public list price. If one does not, create fails with model_not_budgetable.
  • Omit budget and the session is uncapped. A budget can only be attached at creation: a session created without one can never gain one later, so decide up front.

The cap here is ten cents, deliberately low so the stop shows up in a couple of minutes. The usd helper renders minor-unit amounts as dollars for every printout below.

from decimal import Decimal
def usd(money) -> str:
"""Render an integer minor-unit amount ("50" = fifty cents) as dollars."""
return f"${Decimal(money.amount) / 100:.2f}"
session = client.beta.sessions.create(
agent=analyst.id,
environment_id=env.id,
title="Landscape brief: observability platforms",
budget={
"type": "limit",
"max_list_cost": {"currency": "USD", "amount": "10"},
},
initial_events=[
{
"type": "user.message",
"content": [
{
"type": "text",
"text": "Write a competitive landscape brief on the observability "
"platform market: the main vendors, how each positions itself, "
"and any notable moves in the last year.",
}
],
}
],
betas=BETAS,
)
print(session.id, session.status)
print("budget:", usd(session.budget.max_list_cost))
sesn_staging_01ELJgA2vqTR6EmjX8viwHZi running
budget: $0.10

4. Watch spend accumulate

Alongside the usual agent.message and agent.tool_use events, the stream delivers a session.usage snapshot each time the session settles into idle. It holds the cumulative token counts, the tracked list_cost, and the configured budget, so the moment the turn ends you know what it cost without a second call to sessions.retrieve.

The loop exits on session.status_idle. With a budget in play there are two stop reasons that end the turn: end_turn when the agent finishes and budget_reached when the cap fires first.

stop_reason = None
with client.beta.sessions.events.stream(session.id, betas=BETAS) as stream:
for ev in stream:
if ev.type == "agent.tool_use":
print(f"[{ev.name}] {str(ev.input)[:80]}")
elif ev.type == "session.usage":
print(f" usage: {usd(ev.usage.list_cost)} of {usd(ev.budget.max_list_cost)}")
elif ev.type == "session.status_idle":
stop_reason = ev.stop_reason.type
print(f"[idle] stop_reason={stop_reason}")
break
assert stop_reason == "budget_reached", (
f"expected budget_reached, got {stop_reason}: lower the cap in step 3 "
"or give the agent a bigger task"
)
[repl] {'script': '\nlet queries = [\n  "Datadog positioning observability platform 202
[web_search] {'query': 'Datadog positioning observability platform 2025'}
[web_search] {'query': 'New Relic observability platform positioning 2025'}
[web_search] {'query': 'Dynatrace observability platform AI 2025'}
[web_search] {'query': 'Splunk Cisco observability 2025'}
[web_search] {'query': 'Grafana Labs observability platform 2025 announcement'}
[web_search] {'query': 'Elastic observability 2025'}
[web_search] {'query': 'Honeycomb observability 2025'}
[web_search] {'query': 'Chronosphere observability 2025 acquisition'}
[web_search] {'query': 'Datadog acquisition 2024 2025'}
[web_search] {'query': 'Grafana Labs acquisition 2024 2025'}

  usage: $0.12 of $0.10
[idle] stop_reason=budget_reached

5. Inspect the paused session

budget_reached is a pause, not a failure. The session sits in idle, its usage reflects everything spent so far, and the container still holds whatever the agent wrote before the cap. Nothing needs to be rerun.

The cap is enforced between model requests, so the recorded list_cost can land slightly past max_list_cost: the request that crosses the line finishes, then the session pauses. Size your cap with that one-request margin in mind.

paused = client.beta.sessions.retrieve(session.id, betas=BETAS)
print("status: ", paused.status)
print("list cost: ", usd(paused.usage.list_cost))
print("cap: ", usd(paused.budget.max_list_cost))
print("tokens: in", paused.usage.input_tokens, "out", paused.usage.output_tokens)
print("active secs: ", round(paused.usage.active_seconds, 1))
status:       idle
list cost:    $0.12
cap:          $0.10
tokens:       in 471 out 606
active secs:  13.7

The event log shows how far the agent got: the tool calls it made and, if it had begun narrating, its last message. An agent deep in research may have written nothing yet when the cap fires, so treat the message as optional.

events = list(client.beta.sessions.events.list(session.id, limit=1000, betas=BETAS))
tool_calls = [ev for ev in events if ev.type == "agent.tool_use"]
messages = [ev for ev in events if ev.type == "agent.message"]
print(f"tool calls before the cap: {len(tool_calls)}")
if messages:
last = messages[-1]
print("".join(b.text for b in last.content if b.type == "text")[:600])
else:
print("(no agent.message yet: the agent was still gathering sources when the cap fired)")
tool calls before the cap: 11
(no agent.message yet: the agent was still gathering sources when the cap fired)

6. Raise the cap and let it finish

sessions.update accepts the same budget shape. Raising max_list_cost above the consumed cost lifts the pause and the session resumes the interrupted turn on its own, from the state it stopped in.

Lowering the cap to at or below what the session already spent is rejected with a 400: max_list_cost must stay above the consumed list cost, so an update can never wedge a session against its own history. The first call demonstrates the rejection, the second raises the cap for real. No follow-up message is needed after the raise; the session moves back to running and picks up the interrupted turn.

try:
client.beta.sessions.update(
session.id,
budget={"type": "limit", "max_list_cost": {"currency": "USD", "amount": "1"}},
betas=BETAS,
)
except anthropic.BadRequestError as e:
print("lower rejected:", e.message)
client.beta.sessions.update(
session.id,
budget={"type": "limit", "max_list_cost": {"currency": "USD", "amount": "500"}},
betas=BETAS,
)
print("cap raised to $5.00")
lower rejected: Error code: 400 - {'type': 'error', 'error': {'type': 'invalid_request_error', 'message': "`budget.max_list_cost` must be greater than the session's consumed list cost"}, 'request_id': 'req_staging_011CdiPi8iPJKWdiuurZuDkB'}

cap raised to $5.00
with client.beta.sessions.events.stream(session.id, betas=BETAS) as stream:
for ev in stream:
if ev.type == "session.status_running":
print("[resumed]")
elif ev.type == "agent.tool_use":
print(f"[{ev.name}]")
elif ev.type == "session.status_idle":
print(f"[idle] stop_reason={ev.stop_reason.type}")
break
done = client.beta.sessions.retrieve(session.id, betas=BETAS)
print("final list cost:", usd(done.usage.list_cost), "of cap", usd(done.budget.max_list_cost))
[resumed]

[repl]
[web_search]
[web_search]
[web_search]
[web_search]
[web_search]
[web_search]
[web_search]
[web_search]
[web_search]
[web_search]

[repl]
[web_fetch]
[web_fetch]
[web_fetch]
[web_fetch]
[web_fetch]
[web_fetch]
[web_fetch]
[web_fetch]

[repl]
[web_fetch]

[web_fetch]
[web_fetch]

[web_fetch]

[web_fetch]
[web_fetch]

[web_fetch]
[web_fetch]

[repl]
[web_search]

[web_search]

[web_search]

[web_search]

[web_search]

[web_search]

[web_search]

[web_search]

[web_search]

[web_search]

[repl]
[web_search]

[web_search]

[web_search]

[web_search]

[web_search]

[web_search]

[web_search]

[web_search]

[web_search]

[web_search]

[repl]
[web_search]

[web_search]

[repl]
[web_search]

[web_search]

[repl]
[web_search]

[web_search]

[web_search]

[web_search]

[web_search]

[web_search]

[web_search]

[web_search]

[repl]
[web_search]

[web_search]

[web_search]

[web_search]

[web_search]

[repl]
[web_search]

[web_search]

[bash]

[repl]
[web_search]

[repl]
[web_search]

[repl]
[web_search]

[web_search]

[web_search]

[web_search]

[web_search]

[web_search]

[web_search]

[web_search]

[web_search]

[web_search]

[repl]
[web_search]

[web_search]

[web_search]

[web_search]

[web_search]

[web_search]

[web_search]

[web_search]

[web_search]

[web_search]

[repl]
[web_fetch]

[web_fetch]

[web_fetch]

[web_fetch]

[repl]
[web_fetch]

[web_fetch]
[web_fetch]

[write]

[write]

[bash]

[idle] stop_reason=end_turn

final list cost: $1.83 of cap $5.00

7. Read the brief

The agent picked the task back up with its context intact and finished the write. Pull the file it produced from the event log.

brief = ""
for ev in client.beta.sessions.events.list(session.id, limit=1000, betas=BETAS):
if (
ev.type == "agent.tool_use"
and ev.name == "write"
and ev.input.get("file_path", "").endswith("brief.md")
):
brief = ev.input["content"] # keep the last write, in case of revisions
print(brief[:1500] + ("\n..." if len(brief) > 1500 else ""))
# Competitive Landscape Brief: Observability Platform Market

*Scope: commercial platforms for metrics, logs, traces, and related telemetry (APM, infrastructure monitoring, log management, digital experience monitoring) used by engineering, IT operations, and SRE teams. Window for "recent moves": roughly the last twelve months of vendor activity found in primary sources (mid‑2025 through mid‑2026).*

## 1. Market shape

Observability has consolidated into a market with a handful of large, broad "full platform" vendors (Datadog, Splunk/Cisco, Dynatrace, New Relic, Elastic, Grafana Labs), a tier of cost‑ and scale‑focused challengers (Chronosphere, Coralogix, Honeycomb, SolarWinds, LogicMonitor, Sumo Logic), hyperscaler-native tooling bundled into the cloud platforms (AWS CloudWatch, Azure Monitor, Google Cloud Observability), and an open standard — OpenTelemetry — that now sits underneath almost every vendor's ingestion layer and was elevated to CNCF "graduated" status, cementing it as the de facto instrumentation standard (CNCF, announcement). Gartner's 2025 Magic Quadrant for Observability Platforms evaluated 20 vendors (AWS, Apica, BMC Helix, Chronosphere, Coralogix, Datadog, Dynatrace, Elastic, Grafana Labs, Honeycomb, IBM, ITRS, LogicMonitor, Microsoft, New Relic, Oracle, ScienceLogic, SolarWinds, Splunk, Sumo Logic), naming Datadog, Splunk, Dynatrace, New Relic, Elastic, Grafana Labs, Chronosphere, and IBM as Leaders (Gartner, 7 July 2025; corroborated by Datadog, Splunk
...

8. Remove the budget

Passing budget=None on update clears the cap, so the session is uncapped from that point on. Omitting budget entirely leaves the current cap in place. Those are two different requests: None is an explicit removal, absence is a preserve.

Removal is permanent for the same reason attachment is create-only: once a session has no budget, it can't gain one. Raise and lower the cap as often as you like, but treat removing it as a one-way door.

uncapped = client.beta.sessions.update(session.id, budget=None, betas=BETAS)
print("budget:", uncapped.budget)
budget: None

9. Clean up

from utilities import wait_for_idle_status
wait_for_idle_status(client, session.id)
client.beta.sessions.archive(session.id, betas=BETAS)
client.beta.environments.archive(env.id, betas=BETAS)
print("archived")
archived

Where budgets fit

A budget is a per-session control. It bounds one run, not an org, a workspace, or a day of traffic, so it composes with the spend limits you already set at those levels rather than replacing them. Reach for it whenever a session runs without a human watching: cron-driven deployments, webhook-triggered agents, long multiagent jobs where the coordinator's fan-out is data-dependent.

For fleets you are not streaming, subscribe to the session.budget_reached webhook instead of holding a connection open. It fires once when a session hits its cap, and the payload names the session so a supervisor process can decide whether to raise the cap or let the session stay paused. The webhook pattern is covered in CMA_operate_in_production.ipynb.

Was this page helpful?