Claude Cookbook

Advisor: let a working agent consult a stronger model mid-turn

Add an advisor entry to a Managed Agents roster so a mid-tier working model can consult a more capable model inside a turn, read each consultation off the event stream, price it from the advisor thread's usage, and handle the redacted delivery arm.

CJ Avilla
CJ Avilla
@cj-ant
Published on July 23, 2026
Was this page helpful?

Advisor: let a working agent consult a stronger model mid-turn

Running every turn on your most capable model is the safe choice and the expensive one. Running on a mid-tier model is cheap until the agent hits the one decision in the task that needed more judgment, and by then it has committed. The usual fix is to build your own escalation: detect the hard case, package the context, call a bigger model, splice the answer back in.

An advisor does that inside the session. You name a second, more capable model in the agent's multiagent roster as an {"type": "advisor", "model": ...} entry. The primary thread then has an advisor tool it can call mid-turn: the platform puts the conversation so far in front of the advisor model, returns its guidance to the working model, and sampling continues. Each consultation runs as a short-lived platform thread with its own token usage, so you can see when it happened and price exactly what it cost.

This notebook walks through:

  • adding an advisor entry to an agent
  • telling the working model when to consult
  • reading a consultation off the event stream and its cost off the thread
  • what changes when the advisor's output comes back redacted

1. Set up the client

The advisor entry lives in the multiagent block, under the standard managed-agents-2026-04-01 beta header. The typed roster shape needs anthropic>=0.121.0.

%%capture
%pip install -qU "anthropic>=0.121.0" python-dotenv
import os
import anthropic
from dotenv import load_dotenv
load_dotenv()
BETAS = ["managed-agents-2026-04-01"]
WORKER_MODEL = os.environ.get("COOKBOOK_MODEL", "claude-sonnet-5-5")
ADVISOR_MODEL = os.environ.get("COOKBOOK_ADVISOR_MODEL", "claude-opus-5-5")
client = anthropic.Anthropic()

2. Give a Sonnet agent an Opus advisor

You declare the advisor in the roster, not as a tool definition and not as an agent you create separately. The entry goes in multiagent.agents alongside any specialists, and a roster that holds nothing but the advisor entry is valid: the agent consults but spawns no subagents. A few rules the server enforces at save time:

  • At most one advisor entry per roster.
  • The model must be permitted as an advisor, and the pairing of the agent's own model with it must be one the platform allows. An ineligible pairing is a 400 on agents.create, not a runtime surprise.
  • The entry occupies the name anthropic.advisor in the roster, so no specialist can use that name.

At runtime the platform surfaces the entry to the working model as an advisor tool. The tool takes no input, because the advisor reads the whole conversation up to the call rather than a query the working model writes. So the system prompt is where you set the consultation policy: what it controls is when the model reaches for the tool.

SYSTEM = """You are a backend engineer designing HTTP APIs.
You have an advisor: a more capable model that can review your conversation so far and
send back guidance. Consult it with the advisor tool before you commit to any decision
that would be expensive to reverse once clients depend on it: identifier and idempotency
schemes, pagination contracts, error semantics, versioning. Do routine drafting yourself.
When you consult, act on the guidance you get back and say what you changed.
Write your final design to /mnt/session/outputs/design.md."""
designer = client.beta.agents.create(
name="api_designer",
description="Designs HTTP APIs, escalating irreversible decisions to an advisor.",
# Tells Anthropic which cookbook this agent came from. Safe to remove.
metadata={"anthropic_cookbook": "claude-cookbooks/cma-consult-an-advisor"},
model={"id": WORKER_MODEL},
system=SYSTEM,
tools=[{"type": "agent_toolset_20260401"}],
multiagent={
"type": "coordinator",
"agents": [
{"type": "advisor", "model": ADVISOR_MODEL},
],
},
betas=BETAS,
)
print(f"{designer.name}: {designer.id} v{designer.version}")
print("roster:", [entry.to_dict() for entry in designer.multiagent.agents])
api_designer: agent_staging_018FvRjvrM6ASGuXXcDTAvdH v1
roster: [{'model': 'claude-opus-5', 'type': 'advisor'}]

3. Hand it a task with a hard call inside

An idempotency scheme for a money-moving endpoint is the kind of decision the prompt told the agent to escalate: cheap to write, expensive to change after clients ship against it. The rest of the design is routine, so a well-calibrated agent consults on that and drafts the remainder itself.

Consultation spend is bounded only by the consulting turn: advisor tokens bill in addition to the working model's, and there is no per-consultation cap. The session carries a budget so an over-eager escalation habit pauses at a known ceiling instead of running up the bill (the mechanics are in CMA_cap_session_spend.ipynb).

env = client.beta.environments.create(
name="advisor-demo",
config={"type": "anthropic_cloud", "networking": {"type": "unrestricted"}},
betas=BETAS,
)
session = client.beta.sessions.create(
agent=designer.id,
environment_id=env.id,
title="Design: refunds API",
budget={"type": "limit", "max_list_cost": {"currency": "USD", "amount": "500"}},
initial_events=[
{
"type": "user.message",
"content": [
{
"type": "text",
"text": "Design the REST surface for a refunds resource on a payments "
"API: create, retrieve, list. Refund creation is retried by mobile "
"clients on flaky networks, and a double refund costs real money. "
"Cover the request/response shapes, idempotency, pagination on list, "
"and error codes.",
}
],
}
],
betas=BETAS,
)
print(session.id, session.status)
sesn_staging_013TqQwzrbUZDX1KJW2b9KnC running

4. Watch a consultation on the primary stream

A consultation is not an agent.tool_use event. It surfaces as a thread lifecycle on the primary stream, with agent_name set to anthropic.advisor:

session.thread_created agent_name: anthropic.advisor
session.thread_status_running agent_name: anthropic.advisor
agent.thread_message_received from_agent_name: anthropic.advisor, content: [{type: "text", ...}]
session.thread_status_idle agent_name: anthropic.advisor
session.thread_status_terminated agent_name: anthropic.advisor

The consulting thread stays running the whole time. The advice is delivered at the point of the call and sampling continues, so from the outside the primary thread pauses, an advisor thread appears and disappears, and the primary thread resumes with the guidance folded in. Each consultation is a fresh thread that terminates itself when it delivers.

def advice_text(content):
"""Render an advisor delivery: joined text, or a marker for the redacted arm."""
if any(block.type == "redacted" for block in content):
return "[redacted advice: content withheld by the advisor model's policy]"
return "".join(block.text for block in content if block.type == "text")
consultations = 0
with client.beta.sessions.events.stream(session.id, betas=BETAS) as stream:
for ev in stream:
if ev.type == "session.thread_created" and ev.agent_name == "anthropic.advisor":
consultations += 1
print(f"\n--- consulting advisor #{consultations} ({ev.session_thread_id}) ---")
elif (
ev.type == "agent.thread_message_received" and ev.from_agent_name == "anthropic.advisor"
):
print(advice_text(ev.content)[:800])
print("--- advice received, primary thread resumes ---\n")
elif ev.type == "agent.message":
print("".join(b.text for b in ev.content if b.type == "text"), end="")
elif ev.type == "session.status_idle":
print(f"\n[idle] stop_reason={ev.stop_reason.type}")
break
print(f"\nconsultations this turn: {consultations}")
--- consulting advisor #1 (sthr_staging_01PnQEQPc1nLxUK4S2vcVbCL) ---

[redacted advice: content withheld by the advisor model's policy]
--- advice received, primary thread resumes ---


Incorporated the advisor's feedback directly into the design — the most consequential changes were:

- **Idempotency became a stored resource with a claim→execute→finalize lifecycle**, not a simple header check. This closes the "processor succeeded but our server died before recording it" window, which a naive check-then-execute design leaves open.
- **Added a second, independent safety layer**: a server-side invariant (`sum(active refunds) + new_amount <= captured_amount`) enforced under a row lock, so the system is safe even if a client reuses/loses its idempotency key.
- **Made refund creation explicitly asynchronous** (`201` + `status: pending`, terminal states `succeeded|failed|canceled`) instead of implying synchronous success.
- **Added a recovery path** (`GET /refunds?idempotency_key=...`) for clients that lose the response to a request that actually succeeded — critical for flaky mobile networks.
- **Switched list pagination to opaque cursor-based** instead of offset, since refunds are append-heavy and offset pagination skips/duplicates rows under concurrent inserts.
- **Made the retry policy part of the documented contract** (which codes are safe to retry, and that retries must reuse the same idempotency key), not just implicit.
- **Resolved the nesting question**: creation under `/payments/{id}/refunds` for natural scoping and clean 404s; retrieve/list stay top-level at `/refunds`.

Full design written below.
The design is written to `/mnt/session/outputs/design.md`.

**Summary of the approach:**

- **Endpoints:** `POST /v1/payments/{payment_id}/refunds` (create, scoped to parent), `GET /v1/refunds/{id}` (retrieve), `GET /v1/refunds` (list) — top-level for retrieve/list per advisor guidance.
- **Idempotency — the centerpiece:** `Idempotency-Key` header is required and persisted as its own resource with a **claim → execute → finalize** lifecycle (claim written in the same transaction as the pending refund), so a crash after the processor succeeds but before we record it can't produce a silent duplicate on retry. Replay rules are explicit: same key+body replays the original response, same key+different body is a `422`, same key still in-flight is a `409`.
- **Second safety net, independent of the header:** a server-enforced invariant (`sum(active refunds) + new_amount <= captured_amount`) under a row lock, protecting against buggy clients that regenerate keys or omit them.
- **Async-first status model:** `201` means "accepted," not "money moved" — `pending → succeeded|failed|canceled`.
- **Recovery path:** `GET /v1/refunds?idempotency_key=...` so a client that lost the response never needs to guess by retrying a write.
- **Pagination:** opaque cursor on `(created_at DESC, id DESC)`, not offset, since refunds are append-only and growing.
- **Errors:** one envelope (`type`, `code`, `message`, `param`, `request_id`), plus an explicit table of which codes are safe to retry with the same key — documented as part of the API contract, not left to client guesswork.

All of this reflects the advisor's review — the biggest change from my initial draft was moving idempotency from "check a header" to "a durably-claimed resource," and adding the amount-conservation invariant as a belt-and-suspenders check that holds even when the idempotency layer is bypassed.
[idle] stop_reason=end_turn

consultations this turn: 1

5. Price the consultations

Because every consultation is a real session thread, its cost is on the thread rather than folded invisibly into the primary thread's numbers. Pull each advisor thread by the id from its session.thread_created event and read its usage. The token counts are there, and so is usage.list_cost: the thread's tokens priced at the advisor model's public list price, as an integer string in minor units of USD ("131" is $1.31), so the cost comes off the API instead of a rate card you maintain. Those tokens are billed in addition to the primary thread's, and they are already counted in the session-level usage aggregate, which carries a list_cost of its own.

A completed consultation is a terminated thread. It stays retrievable, but its agent is not the usual snapshotted agent: no Agent resource backs a platform advisor, so the thread carries the roster entry itself, {"type": "advisor", "model": ...}. That agent.type of "advisor" is the reliable way to tell a platform advisor thread apart from an ordinary child, more so than the name.

from decimal import Decimal
def usd(money) -> str:
"""Render an integer minor-unit amount ("131" = $1.31) as dollars."""
return f"${Decimal(money.amount) / 100:.2f}"
advisor_thread_ids = [
ev.session_thread_id
for ev in client.beta.sessions.events.list(session.id, limit=1000, betas=BETAS)
if ev.type == "session.thread_created" and ev.agent_name == "anthropic.advisor"
]
advisor_in = advisor_out = 0
advisor_cents = Decimal("0")
for thread_id in advisor_thread_ids:
thread = client.beta.sessions.threads.retrieve(thread_id, session_id=session.id, betas=BETAS)
usage = thread.usage
advisor_in += usage.input_tokens or 0
advisor_out += usage.output_tokens or 0
advisor_cents += Decimal(usage.list_cost.amount)
print(
f"{thread.id} agent.type={thread.agent.type} model={thread.agent.model} "
f"status={thread.status} "
f"in={usage.input_tokens} out={usage.output_tokens} {usd(usage.list_cost)}"
)
total = client.beta.sessions.retrieve(session.id, betas=BETAS).usage
print(f"\nadvisor tokens: in={advisor_in} out={advisor_out} cost=${advisor_cents / 100:.2f}")
print(
f"session total: in={total.input_tokens} out={total.output_tokens} "
f"cost={usd(total.list_cost)} (advisor included)"
)
sthr_staging_01PnQEQPc1nLxUK4S2vcVbCL  agent.type=advisor  model=claude-opus-5  status=terminated  in=603 out=2468  $0.07

advisor tokens: in=603 out=2468  cost=$0.07
session total:  in=15553 out=8491  cost=$0.21  (advisor included)

6. Read the design

The agent wrote the final document with the write tool. Pull it from the event log and look at the idempotency section, which is where the consultation landed.

design = ""
for ev in client.beta.sessions.events.list(session.id, limit=1000, betas=BETAS):
if (
ev.type == "agent.tool_use"
and ev.name == "write"
and ev.input.get("file_path", "").endswith("design.md")
):
design = ev.input["content"] # keep the last write, in case of revisions
for line in design.splitlines():
if line.startswith("#"):
print(line)
print()
print(design[:1200])
# Refunds API Design
## 1. Resources & endpoints
## 2. Idempotency (the core problem: safe retries on flaky mobile networks)
### 2.1 Header contract
### 2.2 Server-side lifecycle (claim → execute → finalize)
### 2.3 Replay semantics (what a retry actually gets back)
### 2.4 Second, independent safety layer: a business invariant
### 2.5 Recovery path for lost responses
## 3. Request / response shapes
### 3.1 Create
### 3.2 Retrieve
### 3.3 List
## 4. Error model

# Refunds API Design

## 1. Resources & endpoints

| Action | Method & path |
|---|---|
| Create a refund | `POST /v1/payments/{payment_id}/refunds` |
| Retrieve a refund | `GET /v1/refunds/{refund_id}` |
| List refunds | `GET /v1/refunds` |
| Look up by idempotency key (recovery) | `GET /v1/refunds?idempotency_key={key}` |

**Why creation is nested but retrieve/list are top-level:** creation under the parent
gives a natural scope for the amount-conservation invariant ("refunds of this payment")
and a clean `404` when `payment_id` doesn't exist or isn't owned by the caller. Retrieve
and list don't need that scope, and clients generally want to fetch/list refunds without
knowing the parent — so they stay at a flat `/refunds` collection. Both resources are
versioned via the URL (`/v1/...`); breaking changes get a new version, not a new header.

Refund IDs: `re_<26-char base32 ulid>` — sortable by creation time, opaque, collision-safe,
visually distinct from payment IDs (`pi_...`). Never expose database auto-increment IDs.

## 2. Idempotency (the core problem: safe retries on flaky mobile networks)

### 2.1 Header contract

- `Idempotency-Key` is **required** on `POST .../refunds`. Cl

7. When the advice comes back redacted

Whether you get to read a consultation is a property of the advisor model, set by the same Anthropic policy that governs the Messages API advisor tool. For a model whose output the policy withholds, the delivery event carries [{"type": "redacted"}] placeholder blocks instead of text, and the advisor thread's own agent.message events are placeholders too.

Redaction changes what you observe, not what the agent uses. The working model reads the advice in full either way, so the design still improves. Everything structural stays visible: the thread, its status transitions, its timing, and its usage, which is why the advice_text helper in step 4 renders a marker rather than crashing. The advisor's own reasoning is never delivered under either policy, only its final text.

Since the policy can change without an API change, treat the text and redacted arms as equally normal in anything that consumes these events.

8. An advisor next to a specialist team

The advisor entry shares the agents array with ordinary roster members, so a coordinator can delegate to specialists and consult a stronger model in the same session. Only the primary thread consults. The specialists it spawns run without an advisor of their own, and advisor threads are exempt from the concurrency bound on child threads, so a coordinator already at its child limit can still consult.

client.beta.agents.create(
name="research_coordinator",
model={"id": WORKER_MODEL},
system="Delegate research to your specialists, then synthesize their reports.",
tools=[{"type": "agent_toolset_20260401"}],
multiagent={
"type": "coordinator",
"agents": [
"agent_01Res...", # a specialist, by id
{"type": "agent", "id": "agent_01Aud...", "version": 3},
{"type": "advisor", "model": ADVISOR_MODEL}, # the advisor
],
},
betas=BETAS,
)

The coordinator pattern itself, per-role tool scoping and the delegation event types, is covered in CMA_coordinate_specialist_team.ipynb. The advisor is fixed for a session at creation: changing it on the agent affects sessions created afterward, not one already running.

9. Clean up

from utilities import wait_for_idle_status
wait_for_idle_status(client, session.id)
client.beta.sessions.archive(session.id, betas=BETAS)
client.beta.environments.archive(env.id, betas=BETAS)
print("archived")
archived
Was this page helpful?