Claude Cookbook

Multiagent: coordinate a specialist team

Heterogeneous team via the multiagent coordinator config — a coordinator runs three specialists (web-search researcher, file-reading librarian, rules-based pricer) with scoped toolsets to assemble a sales proposal, plus an advisor entry the coordinator consults before writing. Covers the multiagent field, the thread_created / thread_message_received event types, and per-role tool scoping.

Mark Nowicki
Mark Nowicki
@markn-ant
Published on May 3, 2026
Was this page helpful?

Multiagent: coordinate a specialist team

We'll use Claude Managed Agents and the multi-agent coordinator pattern to automate sales-proposal writing for a fictional company called Northstar, which sells a workflow-automation platform to mid-market operations teams.

Right now, their reps build a tailored proposal for each prospect: research what companies in the prospect's segment typically prioritize, pull two relevant case studies from a library of a few hundred, model pricing from an internal rules sheet, and assemble it into a two-page document. Each step draws on a different source and a different kind of judgment.

We'll have a coordinator agent run three specialists to do this. A researcher uses web search to find what's typical for the prospect's segment. A librarian reads the case-study library and picks the two best matches. A pricing modeler sees only the rules file and the seat count. The coordinator sequences them and writes the proposal.

1. Set up the client

First, let's install the SDK and set up the Anthropic client. The multiagent config and event types are part of the Managed Agents beta.

%%capture
%pip install -qU "anthropic>=0.121.0" python-dotenv
import os
import anthropic
from dotenv import load_dotenv
load_dotenv()
BETAS = ["managed-agents-2026-04-01"]
MODEL = os.environ.get("COOKBOOK_MODEL", "claude-opus-5")
ADVISOR_MODEL = os.environ.get("COOKBOOK_ADVISOR_MODEL", "claude-opus-5")
client = anthropic.Anthropic()

2. Define three specialist subagents

Next, we'll create the three teammates. Each one gets its own system prompt, its own output shape, and only the tools it needs for its job. The researcher gets web search, the case-study picker can only read the local library, and the pricing modeler just sees pricing_rules.md and the seat count. Scoping tools per role keeps the pricer from pulling a competitor's number off the web and keeps the full case-study library out of the coordinator's context.

def make_agent(name, description, system, tools):
a = client.beta.agents.create(
name=name,
description=description,
model=MODEL,
system=system,
tools=tools,
betas=BETAS,
)
print(f"{name}: {a.id}")
return a.id
prospect_researcher = make_agent(
"prospect_researcher",
"Researches what companies in a given industry segment and size tier typically prioritize.",
"""Given a prospect's industry and size, use web search to find:
- What companies in that segment typically list as strategic priorities
- Recent trends or pressures in that industry
- Common operational pain points at that scale
Return via send_to_parent: {"priorities": [...], "recent_moves": [...], "pain_points": [...], "sources": [...]}""",
[
{
"type": "agent_toolset_20260401",
"configs": [{"name": "web_search"}, {"name": "web_fetch"}],
}
],
)
case_study_picker = make_agent(
"case_study_picker",
"Selects the two most relevant case studies from the library for a given prospect profile.",
"""The case study library is in /mnt/user-data/case_studies/. Each file is one customer story.
You will be given a prospect's industry, size, and top priorities. Read the library, score each study on relevance, and pick the two best matches.
Return via send_to_parent: {"picks": [{"file": ..., "customer": ..., "why_relevant": ...}, ...]}""",
[{"type": "agent_toolset_20260401"}],
)
pricing_modeler = make_agent(
"pricing_modeler",
"Builds two or three pricing options for a prospect based on seat count and expected usage.",
"""Pricing rules are in /mnt/user-data/pricing_rules.md. Given a prospect's estimated seat count and usage tier, build:
- a conservative option (annual commit, lower per-seat)
- a flexible option (monthly, higher per-seat)
- if seat count > 500, an enterprise option with a platform fee
Show the first-year total for each. Return via send_to_parent: {"options": [{"name": ..., "structure": ..., "year_one_total": ...}, ...]}""",
[{"type": "agent_toolset_20260401"}],
)

3. Give the team something to work with

The librarian needs a library to choose from. We'll give it seven short case studies across healthcare, manufacturing, logistics, retail, fintech, and public sector, so you can see it actually pick the two that fit our prospect.

CASE_STUDIES = [
{
"slug": "stclair_health",
"title": "St. Clair Health",
"industry": "regional hospital network",
"employees": 6200,
"summary": """Challenge: credentialing and prior-auth workflows spread across 11 systems.
Result with Northstar: consolidated to 3 automated workflows; prior-auth turnaround down 58%; $1.9M annual labor savings.""",
},
{
"slug": "blueridge_health_plan",
"title": "BlueRidge Health Plan",
"industry": "regional payer",
"employees": 2800,
"summary": """Challenge: claims-adjudication exceptions queued in email; 19% required manual rework.
Result with Northstar: exception routing automated end-to-end; rework rate down to 6%; 11-day faster average claim resolution.""",
},
{
"slug": "calder_mfg",
"title": "Calder Manufacturing",
"industry": "industrial",
"employees": 3100,
"summary": """Challenge: purchase-order approvals averaging 9 days.
Result with Northstar: PO cycle time cut to 2.1 days; 14% reduction in maverick spend.""",
},
{
"slug": "northwind",
"title": "Northwind Logistics",
"industry": "3PL",
"employees": 4400,
"summary": """Challenge: carrier-onboarding paperwork took 3 weeks per carrier.
Result with Northstar: onboarding down to 4 days; 22% more carriers activated in Q1.""",
},
{
"slug": "harborview_retail",
"title": "Harborview Retail Group",
"industry": "specialty retail",
"employees": 5600,
"summary": """Challenge: store-level inventory exceptions handled by regional managers over Slack and spreadsheets.
Result with Northstar: exception triage automated across 140 stores; stockout incidents down 31%.""",
},
{
"slug": "aperture_fintech",
"title": "Aperture Payments",
"industry": "fintech",
"employees": 1900,
"summary": """Challenge: KYC and merchant-onboarding reviews averaging 6 business days.
Result with Northstar: review SLA cut to 36 hours; onboarding throughput up 2.4x with the same team.""",
},
{
"slug": "summit_county",
"title": "Summit County Government",
"industry": "public sector",
"employees": 3700,
"summary": """Challenge: building-permit applications routed through five departments by paper packet.
Result with Northstar: single digital intake with parallel department review; median permit time 41 to 17 days.""",
},
]

Product and pricing collateral

We'll also provide the product one-pager that the coordinator reads when writing the "How we help" section, and the pricing rules file that the modeler uses to build options.

PRODUCT = """# Northstar Platform — One-Pager
Northstar is a workflow automation platform for mid-market operations teams.
Core capabilities: visual process builder, 200+ SaaS connectors, role-based approvals, SOC 2 Type II.
Typical results: 40-60% reduction in manual ticket handling, 3-week time-to-first-workflow."""
PRICING = """# Pricing Rules (internal)
- Per-seat list: $65/mo (monthly) or $52/mo (annual commit).
- Usage tiers: light = 1.0x, standard = 1.15x, heavy = 1.30x multiplier on per-seat.
- Enterprise (>500 seats): add $48,000/yr platform fee, per-seat drops to $44/mo annual.
- All options include onboarding; enterprise includes a named CSM."""

Wire up the coordinator and start a session

Now let's create an environment, upload the nine files, and create the coordinator with its multiagent roster of three specialists. Each entry is a full agent with its own model, prompt, and toolset, so you could mix model tiers per role.

The roster also holds one entry that isn't an agent: {"type": "advisor", "model": ...} names a stronger model the coordinator can consult mid-turn. It has no tools and can't be spawned or messaged. The coordinator calls its advisor tool, the platform shows that model the conversation so far, and the guidance comes back into the turn. Here it sanity-checks the case-study picks and the pricing framing before the write. The full pattern is in CMA_consult_an_advisor.ipynb.

env = client.beta.environments.create(
name="proposal-meridian",
config={"type": "anthropic_cloud", "networking": {"type": "unrestricted"}},
)
resources = []
def mount(path, content):
f = client.beta.files.upload(file=(os.path.basename(path), content.encode(), "text/plain"))
resources.append({"type": "file", "file_id": f.id, "mount_path": path})
for cs in CASE_STUDIES:
body = f"# {cs['title']} ({cs['industry']}, {cs['employees']:,} employees)\n{cs['summary']}"
mount(f"/mnt/user-data/case_studies/{cs['slug']}.md", body)
mount("/mnt/user-data/product_one_pager.md", PRODUCT)
mount("/mnt/user-data/pricing_rules.md", PRICING)
coordinator = client.beta.agents.create(
name="Proposal Writer",
model=MODEL,
system="""You assemble tailored sales proposals.
Given a prospect name and basic profile:
1. Send the prospect's industry and size to prospect_researcher.
2. Send the prospect's industry, size, and (once the researcher reports back) their priorities to case_study_picker.
3. Send the seat count and usage tier to pricing_modeler.
4. Before writing, consult your advisor to check the case-study picks and the pricing framing against the prospect's priorities.
5. Read /mnt/user-data/product_one_pager.md, then write /mnt/session/outputs/proposal.md with sections:
Executive summary (tied to their priorities), How we help (from the one-pager),
Proof (the two case studies), Investment (the pricing options), Next steps.
Keep it to two pages.""",
tools=[{"type": "agent_toolset_20260401"}],
multiagent={
"type": "coordinator",
"agents": [
prospect_researcher,
case_study_picker,
pricing_modeler,
# a stronger model the coordinator can consult mid-turn
{"type": "advisor", "model": ADVISOR_MODEL},
],
},
betas=BETAS,
)
session = client.beta.sessions.create(
agent={"type": "agent", "id": coordinator.id, "version": coordinator.version},
environment_id=env.id,
resources=resources,
title="Proposal: Meridian Health",
betas=BETAS,
)
print(f"Session {session.id} ready with {len(resources)} files mounted")

4. Kick off the proposal

Let's send the prospect profile and watch the coordinator work. It will start the researcher and the pricing modeler in parallel, then run the case-study picker once the researcher's findings come back, since the picker needs those priorities to score relevance. Before the write, it consults its advisor, which appears on the stream as a short-lived anthropic.advisor thread.

PROSPECT = {
"name": "Meridian Health",
"industry": "regional healthcare system",
"employees": 8500,
"estimated_seats": 600,
"usage_tier": "heavy",
}
client.beta.sessions.events.send(
session.id,
betas=BETAS,
events=[
{
"type": "user.message",
"content": [
{
"type": "text",
"text": f"Build a proposal for {PROSPECT['name']}, a {PROSPECT['industry']} with "
f"~{PROSPECT['employees']} employees. Estimate {PROSPECT['estimated_seats']} seats "
f"at {PROSPECT['usage_tier']} usage. Write to /mnt/session/outputs/proposal.md.",
}
],
}
],
)
with client.beta.sessions.events.stream(session.id, betas=BETAS) as stream:
for ev in stream:
if ev.type == "session.thread_created":
print(f"[spawn] {ev.agent_name}")
elif ev.type == "agent.thread_message_received":
if ev.from_agent_name == "anthropic.advisor":
print("[advice] advisor guidance received")
else:
print(f"[report] {ev.from_agent_name} returned")
elif ev.type == "session.status_idle":
print("[done]")
break

What each teammate sent back

Before we look at the assembled proposal, let's print the three raw send_to_parent payloads plus the advisor's guidance. Each subagent ran in its own context with only its own tools, so the three reports look quite different from one another; the advisor's block is the sanity check the coordinator asked for before writing.

def text_of(content):
return "".join(b.text for b in content if b.type == "text")
for ev in client.beta.sessions.events.list(session.id, limit=1000, betas=BETAS):
if ev.type == "agent.thread_message_received":
body = text_of(ev.content) or "[redacted]" # advisor content can be withheld
label = (
"advisor guidance"
if ev.from_agent_name == "anthropic.advisor"
else f"send_to_parent from {ev.from_agent_name}"
)
print(f"━━━ {label} ({len(body)} chars) ━━━")
print(body[:1200] + (f"\n…[{len(body) - 1200} more chars]" if len(body) > 1200 else ""))
print()

5. Read the proposal

Finally, let's pull the assembled proposal. The coordinator wrote it to proposal.md with the write tool, so we'll find that event in the log and look at the sections it produced. Print proposal itself if you want to read the full document.

proposal = ""
for ev in client.beta.sessions.events.list(session.id, limit=1000, betas=BETAS):
if (
ev.type == "agent.tool_use"
and ev.name == "write"
and ev.input["file_path"].endswith("proposal.md")
):
proposal = ev.input["content"]
break
# Show the section structure rather than the full proposal.
for line in proposal.splitlines():
if line.startswith("#"):
print(line)

Why three subagents instead of one

A single agent with all three tools could write this proposal, so why split it up? Scoping each role to its own tools means the pricing modeler can't pull a competitor's list price off the web, because it only has the rules file. The case-study picker reads seven files here, but in production it would read hundreds, and that volume stays in the subagent's context instead of the coordinator's. And the coordinator gets to decide the order and the hand-offs without doing any of the specialist work itself.

For more on multi-agent coordination, see the Managed Agents documentation.

Was this page helpful?