Claude Cookbook

Managed Agents tutorial: iterate on a failing test suite

Entry-point tutorial for the Claude Managed Agents API. Walks through agent / environment / session creation, file mounts, and the streaming event loop by getting an agent to fix three planted bugs in a calc.py package.

Paul Yang
Paul Yang
@pauly-ant
Published on April 8, 2026
Was this page helpful?

Iterate: do → observe → fix

This is the entry-point notebook. You'll learn the Managed Agents API surface by doing the most universal thing an agent does: try something, read what happened, try again. We upload a tiny package with two planted bugs, tell the agent to make the tests pass, and watch it work the loop, run the tests, read the traceback, edit the code, rerun, repeat until green.

Along the way you'll see every API shape the rest of the cookbook builds on: agent / environment / session, the file mount, the event stream, and the archive call. By the end of this notebook you'll have done everything you need to drive an agent end-to-end.

Concepts

Three resources to know about:

  • Agent, a reusable config (model, system prompt, tools)
  • Environment, a container template (packages, networking)
  • Session, binds an agent and an environment, mounts any files the agent needs, and produces an event stream

You create an agent and an environment once and reuse them across many sessions. Each session is one self-contained run.

import os
from pathlib import Path
from anthropic import Anthropic
MODEL = os.environ.get("COOKBOOK_MODEL", "claude-sonnet-5-5")
client = Anthropic()
FIXTURE = Path("example_data") / "iterate"

1. Create the agent

The system prompt is deliberately sparse. We want the agent to figure out the iterate loop for itself rather than follow a step-by-step script, the test output makes the task obvious enough without further hand-holding.

agent_toolset_20260401 is the built-in toolset: bash, read, write, edit, glob, grep, web_fetch, and web_search. Setting permission_policy to always_allow lets the agent run them without round-tripping for confirmation.

agent = client.beta.agents.create(
name="cookbook-iterate",
# Tells Anthropic which cookbook this agent came from. Safe to remove.
metadata={"anthropic_cookbook": "claude-cookbooks/cma-iterate-fix-failing-tests"},
model=MODEL,
system=(
"You are a debugging agent. Your job is to make failing tests pass. "
"Run the tests, read the failures, fix the code, repeat until green. "
"Stop when every assertion passes."
),
tools=[
{
"type": "agent_toolset_20260401",
"default_config": {
"enabled": True,
"permission_policy": {"type": "always_allow"},
},
}
],
)

2. Create the environment

An environment is a container template. type: cloud runs in Anthropic's hosted sandbox. networking: limited blocks arbitrary outbound traffic, this notebook doesn't need network access at all, so we keep it locked down.

env = client.beta.environments.create(
name="cookbook-iterate-env",
config={"type": "cloud", "networking": {"type": "limited"}},
)

3. Upload the failing tests

Upload files through the Files API to get back IDs. We'll mount them on the session in step 4.

calc.py has two planted bugs and test_calc.py has three assertions that catch them. One of the failures (test_mean) is downstream of the other two, which quietly teaches the agent not to over-fix: mean() calls add and divide internally, so once those are fixed test_mean starts passing on its own without any direct edit to mean().

calc_file = client.beta.files.upload(
file=("calc.py", (FIXTURE / "calc.py").read_bytes(), "text/x-python")
)
test_file = client.beta.files.upload(
file=("test_calc.py", (FIXTURE / "test_calc.py").read_bytes(), "text/x-python")
)
print(f"uploaded: {calc_file.id}, {test_file.id}")

4. Create the session

A session binds the agent and the environment, mounts any files the agent needs, and starts a fresh container. resources= is how you put data into the container before the agent starts — the orchestrate notebook shows how to use the same field to clone a GitHub repo instead of mounting individual files.

Files mount under /mnt/session/uploads/<mount_path>, which is read-only. The agent has to copy files into a writable directory like /mnt/user or /tmp before it can edit them, and anything you want to retrieve later goes in /mnt/session/outputs/.

session = client.beta.sessions.create(
environment_id=env.id,
agent={"type": "agent", "id": agent.id, "version": agent.version},
resources=[
{"type": "file", "file_id": calc_file.id, "mount_path": "calc.py"},
{"type": "file", "file_id": test_file.id, "mount_path": "test_calc.py"},
],
title="Get the tests green",
)
print(f"session: {session.id}")

5. Drive the agent and watch it work

Two steps: send a user.message event with the task, then read the event stream until the agent reaches end_turn.

The stream is a server-sent event connection. We use it (rather than polling, see the sidebar at the end) because the agent will spend ~30 seconds iterating and we want to see each round live.

Two patterns to internalize:

  1. Open the stream first, then send. The with block opens the SSE connection; anything you send inside the block is guaranteed to be observable. Sending before opening risks losing events that fire in the race window.
  2. Exit on session.status_idle with stop_reason.type == "end_turn". The session goes idle any time it's waiting for input, both at end of turn AND when a custom tool call needs a response. stop_reason.type disambiguates; end_turn is our exit signal. The gate notebook shows the requires_action side of the same loop.
with client.beta.sessions.events.stream(session.id) as stream:
client.beta.sessions.events.send(
session_id=session.id,
events=[
{
"type": "user.message",
"content": [
{
"type": "text",
"text": (
"The tests in /mnt/session/uploads/test_calc.py are "
"failing. Copy both files into /mnt/user, iterate "
"on calc.py until every test passes, then write the "
"final calc.py to /mnt/session/outputs/calc.py. "
"pytest isn't installed here, run the assertions "
"directly with `python3 -c ...` instead."
),
}
],
}
],
)
print("--- iterate loop ---")
for ev in stream:
match ev.type:
case "agent.message":
for b in ev.content:
if b.type == "text":
print(b.text, end="")
case "agent.tool_use":
print(f"\n[{ev.name}]")
case "session.status_idle" if ev.stop_reason and ev.stop_reason.type == "end_turn":
break
case "session.status_terminated":
break

That match ev.type: block is the canonical streaming pattern. Every other notebook in this cookbook imports it as stream_until_end_turn from utilities.py instead of repeating the loop. We use it for the verify step below.

wait_for_idle_status is the second helper from utilities.py. It absorbs the race described in the callout in step 7: even after a stream has yielded session.status_idle, the server-side status field on the session record can briefly still read running, and an immediate archive() call would 400. The helper just polls sessions.retrieve until the field settles. Code that streams and then archives in the next breath needs it.

from utilities import stream_until_end_turn, wait_for_idle_status

6. Verify

Don't take the agent's word for it. Re-run every assertion one more time independently and print the final calc.py. If the agent over-fixed or regressed something between the last in-loop run and the end of the turn, this catches it.

client.beta.sessions.events.send(
session_id=session.id,
events=[
{
"type": "user.message",
"content": [
{
"type": "text",
"text": (
"Re-run every assertion from "
"/mnt/session/uploads/test_calc.py one more time "
"against your final calc.py with `python3 -c ...` "
"to confirm they all pass, then cat the final "
"/mnt/session/outputs/calc.py."
),
}
],
}
],
)
stream_until_end_turn(client, session.id)

7. Cleanup

Archiving is how you mark a session, environment, or agent as finished. It tears down any live container, stops the resource from counting against your workspace quotas, and hides it from default list views, but it keeps the record, configuration, and event history around for audit and for anyone who wants to retrieve the resource later by ID. If you want to remove the record entirely, most resources also expose a separate delete endpoint (the operate notebook walks through resource lifecycle in detail), but archive is almost always what you want at the end of a run.

wait_for_idle_status(client, session.id)
client.beta.sessions.archive(session.id)
client.beta.environments.archive(env.id)
client.beta.agents.archive(agent.id)
print("archived")

The streaming pattern in step 5 is the right choice when you want live progress on something the agent will spend more than a few seconds on. For shorter tasks, or for production code where you don't want a long-lived HTTP connection, you can do the same thing with events.list polling instead:

client.beta.sessions.events.send(session_id=..., events=[...])
while True:
time.sleep(2)
events = client.beta.sessions.events.list(session.id).data
last = events[-1] if events else None
if last and last.type == "session.status_terminated":
break
if (
last
and last.type == "session.status_idle"
and last.stop_reason
and last.stop_reason.type == "end_turn"
):
break
# walk events to print agent.message text

Tradeoffs:

Streaming wins when you want to watch the agent work. Every tool call, every partial message, every state transition arrives as soon as the server emits it, which is exactly what you want while developing a new workflow. The cost is a long-lived SSE connection: your process has to stay alive for the duration of the turn, it can't pause and resume across gaps, and a network blip at the wrong moment can drop you mid-stream with no clean way to recover where you left off.

Polling wins in the opposite situation. It's stateless, survives process restarts, and composes cleanly with webhook handlers and queue workers that don't want to hold connections open. The cost is latency and hidden progress: you don't see anything until you poll again, so feedback is bounded by your poll interval, and a long turn looks like silence until it's done.

In production setups where the agent might run for minutes and your handler can't hold a connection open, the polling pattern (or its production cousin, the session.status_idled webhook shown in the gate notebook) is what you want.

Where to go next

The iterate loop is the simplest shape an agent loop takes. Four companion notebooks in this directory build on the same API shapes and show other workflows you can drive:

Was this page helpful?