Claude Cookbook

Managed Agents tutorial: production setup

End-to-end production story for Managed Agents — vault-backed MCP credentials, the session.status_idled webhook pattern for human-in-the-loop without long-lived connections, the session.budget_reached webhook, inference_geo pinning for residency, and the resource lifecycle CRUD verbs.

Paul Yang
Paul Yang
@pauly-ant
Published on April 8, 2026
Was this page helpful?

Operate: running Managed Agents in production

Most of the other Managed Agents cookbooks focus on the agent loop itself, getting an agent to do something useful against a fixture. This one is about the machinery around that loop, the pieces you need before you can put a Managed Agents app in front of real users:

  1. MCP toolsets instead of custom tools, when your agent needs to talk to a SaaS API without round-tripping every call through your application.
  2. Vaults to hold per-end-user credentials, so each user's GitHub / Linear / Slack tokens stay separate from everyone else's and your audit trail is clean.
  3. Webhooks to drive human-in-the-loop work without holding a long-lived HTTP connection open the whole time.
  4. Resource lifecycle verbs (list, retrieve, update, archive, delete) for managing what your workspace accumulates over time.
  5. Inference geography pinning (inference_geo) when compliance requires model requests to run in a specific region.

We'll build one end-to-end flow that touches the first four, then close with the geography pin: create a vault for a fictional end user, attach a GitHub MCP credential to it, run an agent session that uses the credential server-side, show the webhook handler you'd register to drive the same session from a real production server, and walk through the management verbs you'd use to clean up afterwards.

This notebook needs GITHUB_TOKEN in your environment.

import os
from anthropic import Anthropic
from utilities import stream_until_end_turn, wait_for_idle_status
MODEL = os.environ.get("COOKBOOK_MODEL", "claude-sonnet-5-5")
client = Anthropic()
GH_TOKEN = os.environ.get("GITHUB_TOKEN")
if not GH_TOKEN:
raise SystemExit("Set GITHUB_TOKEN to run this notebook.")

Concepts: MCP toolsets and vaults

MCP toolsets are the third extension pattern, after custom tools (the gate notebook) and resources= mounts (the orchestrate notebook). An MCP toolset points the agent at an external server that implements the Model Context Protocol. The agent calls tools on that server directly from inside the sandbox, with no round-trip through your application, Anthropic proxies the calls, the server responds, and the agent keeps going. The vast majority of public SaaS APIs (GitHub, Slack, Linear, Stripe, Notion, Salesforce, Asana...) either already have an MCP server or can be wrapped in one in an afternoon, and any of them are good MCP candidates.

Rule of thumb: if the service is reachable over the public internet with a bearer token, an MCP toolset will work. If it's only reachable from inside your own network, use a custom tool instead, which is what the gate notebook covers.

Vaults are the answer to the question "where do I put the tokens?" Hard-coding a single token at session creation time works for a one-tenant setup, but it falls apart the moment you have end users. Each user needs their own GitHub credential, and you need to keep them isolated from each other. A vault is a per-user container of credentials that you register once and then reference by ID on every session you create for that user. You don't run your own secret store, you don't pass tokens on every request, and the audit trail is tied to the vault so you always know which end user an agent was acting for.

1. Create a vault for an end user

A vault has a display_name that shows up in the Console and a metadata dict where you'd typically store your internal user ID, so you can map the vault back to a record in your own database.

vault = client.beta.vaults.create(
display_name="Cookbook demo user",
metadata={"internal_user_id": "u_demo_001", "team": "engineering"},
)
print(f"vault: {vault.id}")

2. Attach an MCP credential

Credentials live under a vault. Each credential pairs an MCP server URL with a token the agent uses when calling that server. For the GitHub Copilot MCP server, a static bearer token (your GitHub PAT) is the simplest form. The API also supports a full OAuth flow with refresh for services that require it, both shapes are handled through auth=.

credential = client.beta.vaults.credentials.create(
vault_id=vault.id,
display_name="GitHub Copilot",
auth={
"type": "static_bearer",
"mcp_server_url": "https://api.githubcopilot.com/mcp/",
"token": GH_TOKEN,
},
)
print(f"credential: {credential.id}")

3. Reference the vault on a session

Pass vault_ids=[vault.id] on sessions.create and the API looks up the matching MCP server URL on every tool call. The agent never sees the token itself, and you don't have to pass it on the request. The agent definition just lists the MCP server as usual, the credential wiring happens at session creation time.

agent = client.beta.agents.create(
name="cookbook-operate",
# Tells Anthropic which cookbook this agent came from. Safe to remove.
metadata={"anthropic_cookbook": "claude-cookbooks/cma-operate-in-production"},
model=MODEL,
system="You navigate GitHub repositories on behalf of the logged-in user.",
mcp_servers=[
{
"type": "url",
"name": "github",
"url": "https://api.githubcopilot.com/mcp/",
}
],
tools=[
{
"type": "mcp_toolset",
"mcp_server_name": "github",
"default_config": {
"enabled": True,
"permission_policy": {"type": "always_allow"},
},
}
],
)
env = client.beta.environments.create(
name="cookbook-operate-env",
config={"type": "cloud", "networking": {"type": "unrestricted"}},
)
session = client.beta.sessions.create(
environment_id=env.id,
agent={"type": "agent", "id": agent.id, "version": agent.version},
vault_ids=[vault.id],
title="Operate demo",
)
print(f"session: {session.id}")

4. Run a turn as the end user

Everything the agent does against GitHub now flows through the vault's credential. Auditing in your own systems is straightforward: you know exactly which end user was acting because the vault is tied to them via the metadata you set in step 1.

client.beta.sessions.events.send(
session_id=session.id,
events=[
{
"type": "user.message",
"content": [
{
"type": "text",
"text": "List the three most recently updated repos in the anthropics org.",
}
],
}
],
)
print("--- vault-backed MCP call ---")
stream_until_end_turn(client, session.id)

5. Webhooks for production HITL

The streaming pattern in the gate notebook is convenient during development because everything happens in one process, but it holds an HTTP connection open while a human reviews, that doesn't scale, and it doesn't survive process restarts. The production pattern instead registers a webhook in the Console that fires on session.status_idled, which is the signal that the agent is either done OR waiting on a tool result.

When the webhook fires, your server inspects the events, puts any pending escalation in front of a reviewer, and POSTs the user.custom_tool_result back whenever the human finishes. The session simply sits idle until you respond, with no long-lived connection on your side.

If your sessions run with a budget (see CMA_cap_session_spend.ipynb), also register for session.budget_reached. It fires once when a session's list cost reaches its cap, and it's the signal a supervisor process needs to decide, per session, whether to raise the cap or leave the work paused. It carries the session id, so the handler is the same shape as the idle one: look up the session, decide, act.

Webhook registration is a one-time Console step under Settings → Webhooks. You'll get a whsec_... signing secret that is shown only once at creation; store it in your secrets manager.

The block below is a reference implementation, not a notebook cell. Copy it into your own server, it depends on FastAPI, which the cookbook doesn't install, and it's not run as part of this notebook's flow. Paired with the agent definition from the gate notebook, it's enough to drive the gate workflow end-to-end from a production server.

import hmac
import hashlib
import json
from fastapi import FastAPI, Header, HTTPException, Request
app = FastAPI()
WEBHOOK_SECRET = "whsec_..." # from Console, load from your secrets manager
def verify(body: bytes, sig: str) -> bool:
expected = hmac.new(WEBHOOK_SECRET.encode(), body, hashlib.sha256).hexdigest()
return hmac.compare_digest(expected, sig)
@app.post("/webhooks/anthropic")
async def receive(req: Request, x_anthropic_signature: str = Header()):
body = await req.body()
if not verify(body, x_anthropic_signature):
raise HTTPException(401)
event = json.loads(body)
session_id = event["resource_id"]
if event["event_type"] == "session.status_idled":
# Agent went idle. Either it's done OR it called escalate()
# and is waiting on a user.custom_tool_result. Look at the
# latest events to decide.
events = client.beta.sessions.events.list(session_id=session_id)
pending = [
e for e in events.data
if e.type == "agent.custom_tool_use" and e.name == "escalate"
and not has_result(events, e.id)
]
if pending:
for tu in pending:
enqueue_for_review(session_id, tu.id, tu.input)
else:
finalize_run(session_id)
elif event["event_type"] == "session.budget_reached":
# Session paused at its spend cap with its work intact. Raise
# the budget to let it continue, or leave it paused and page
# an operator.
review_budget(session_id)
return {"ok": True}
# Called from your review UI once the human decides
def submit_review(session_id: str, custom_tool_use_id: str, decision: str):
client.beta.sessions.events.send(
session_id=session_id,
events=[{
"type": "user.custom_tool_result",
"custom_tool_use_id": custom_tool_use_id,
"content": [{"type": "text",
"text": json.dumps({"human_decision": decision})}],
}],
)

The code that responds to the agent is identical to the Part A loop in the gate notebook. The only thing that changes is how your server learns there's work to do: instead of a local loop pulling events, webhooks push notifications on your schedule.

6. Pin inference geography

When compliance requires model requests to be served from a specific geography, pin it on the agent rather than relying on the workspace default:

agent = client.beta.agents.create(
name="residency-pinned agent",
model={"id": MODEL, "inference_geo": "us"},
...
)

Accepted values are "global" and "us", bounded by the workspace's allowed_inference_geos. Unset, each request resolves to the workspace's default_inference_geo at serving time, so a later change to that default reaches sessions already running. Set, the pin is validated when the agent is saved, when a session is created, and on every turn: narrowing the workspace allowlist blocks new sessions from a now-disallowed agent and refuses the next turn of a running one, rather than grandfathering it. That strictness is what makes the pin usable as a residency control. agent_with_overrides on sessions.create moves a single session to another allowed geography without editing the shared agent. The full walkthrough, including the update semantics that clear the pin, is in CMA_pin_inference_geo.ipynb.

7. Resource lifecycle: list, retrieve, update, archive

Every resource in the API, agents, environments, sessions, vaults, credentials, exposes the same five-verb pattern: list, retrieve, update, archive, and (for some) delete. We'll demonstrate the full set on agents, then list the verbs available on each other resource as a quick reference.

archive vs delete: archive keeps the record around for audit and retrieval but tears down any live container and stops the resource counting against your workspace quotas. delete removes the record entirely. For most workflows archive is the right call; reach for delete only when you specifically need the record gone (e.g. test cleanup).

listed = client.beta.agents.list(limit=5)
print(f"workspace has at least {len(listed.data)} agents")
retrieved = client.beta.agents.retrieve(agent.id)
print(f"retrieved agent: name={retrieved.name} version={retrieved.version}")
# Updating an agent produces a new version. Pass the current
# version to confirm you're updating from a known state, a
# concurrent update from another process will reject yours rather
# than silently overwriting.
updated = client.beta.agents.update(
agent.id,
version=agent.version,
system="You navigate GitHub repositories. Be terse.",
)
print(f"updated to version {updated.version}")
# Every historical version is queryable.
versions = client.beta.agents.versions.list(agent_id=agent.id)
print(f"agent has {len(versions.data)} versions")

8. Cleanup

Credentials and vaults have their own archive endpoints. Archiving a vault does NOT automatically archive its credentials, so do the credentials first if you want a clean sweep.

wait_for_idle_status(client, session.id)
client.beta.sessions.archive(session.id)
client.beta.environments.archive(env.id)
client.beta.agents.archive(agent.id)
client.beta.vaults.credentials.archive(credential.id, vault_id=vault.id)
client.beta.vaults.archive(vault.id)
print("archived")

The other cookbooks

This notebook is the production-shaped bookend. The workflow notebooks it wraps around are worth running first if you haven't already:

Was this page helpful?