Claude Cookbook

Data residency: pin an agent's inference geography

Pin a Managed Agents agent to US-region inference with model.inference_geo, confirm the pin on a session, work with the workspace allowed_inference_geos policy, and override the geography for a single session with agent_with_overrides.

CJ Avilla
CJ Avilla
@cj-ant
Published on July 23, 2026
Was this page helpful?

Data residency: pin an agent's inference geography

An agent that touches regulated data needs an answer to one question before it ships: where do its model requests run. Answering it in a proxy or a runbook leaves the guarantee outside the system that enforces it.

model.inference_geo puts the answer on the agent definition. It pins the geography that serves the agent's model requests, is validated against the workspace's residency policy, and is enforced on every turn, so the constraint travels with the agent and holds even if the policy changes after the agent shipped.

This notebook walks through:

  • pinning an agent to us inference and confirming the pin on a session
  • how the pin resolves against the workspace's allowed_inference_geos and default_inference_geo
  • the update semantics that clear a pin
  • overriding the geography for one session with agent_with_overrides

1. Set up the client

inference_geo rides the standard managed-agents-2026-04-01 beta header and needs anthropic>=0.121.0 for the typed field.

%%capture
%pip install -qU "anthropic>=0.121.0" python-dotenv
import os
import anthropic
from dotenv import load_dotenv
load_dotenv()
BETAS = ["managed-agents-2026-04-01"]
MODEL = os.environ.get("COOKBOOK_MODEL", "claude-sonnet-5-5")
client = anthropic.Anthropic()

2. Pin the agent to US inference

inference_geo sits inside the model config next to effort and speed. The accepted values are "global" and "us". Leave it out and every model request resolves to your workspace's default_inference_geo at the moment that request is served, which means a later change to the workspace default reaches sessions that are already running. Set it and the pin is fixed on the agent.

The pin is validated three times: when the agent is saved, when a session is created from it, and on every turn that session serves. It is enforced strictly rather than grandfathered. If a workspace admin narrows allowed_inference_geos after the fact, new sessions from a now-disallowed agent are rejected, and a session already running refuses its next turn. That strictness is the point: workspaces rely on it for residency, so the pin holds even against a mid-session policy change.

researcher = client.beta.agents.create(
name="us_records_analyst",
description="Answers questions about internal records, pinned to US inference.",
# Tells Anthropic which cookbook this agent came from. Safe to remove.
metadata={"anthropic_cookbook": "claude-cookbooks/cma-pin-inference-geo"},
model={"id": MODEL, "inference_geo": "us"},
system="You answer questions about the records you are given, concisely.",
tools=[{"type": "agent_toolset_20260401"}],
betas=BETAS,
)
print(f"{researcher.name}: {researcher.id} v{researcher.version}")
print("inference_geo:", researcher.model.inference_geo)

3. Confirm the pin on a session

A session snapshots the agent's config at creation, so the pin is visible on session.agent.model. Reading it back there is the check that this session's turns are bound to us, independent of what the workspace default is today.

env = client.beta.environments.create(
name="residency-demo",
config={"type": "anthropic_cloud", "networking": {"type": "unrestricted"}},
betas=BETAS,
)
session = client.beta.sessions.create(
agent=researcher.id,
environment_id=env.id,
title="Records question, US-pinned",
initial_events=[
{
"type": "user.message",
"content": [
{"type": "text", "text": "In one sentence: what is a data residency policy?"}
],
}
],
betas=BETAS,
)
print("session pin:", session.agent.model.inference_geo)
with client.beta.sessions.events.stream(session.id, betas=BETAS) as stream:
for ev in stream:
if ev.type == "agent.message":
print("".join(b.text for b in ev.content if b.type == "text"), end="")
elif ev.type == "session.status_idle":
print(f"\n[idle] stop_reason={ev.stop_reason.type}")
break

4. The workspace decides what the pin can point at

The workspace's residency policy lives on the Admin API, in the workspace's data_residency block: allowed_inference_geos (a list of geos, or the literal "unrestricted") and default_inference_geo. An agent's inference_geo must be a member of allowed_inference_geos unless that field is "unrestricted". Anything else is a 400 at save. In a multiagent roster the pin must agree across the board: the coordinator and every roster member are either all set to the same geo or all unset.

One update subtlety worth pinning down. On agents.update, model is replaced as a whole rather than merged, so sending model without inference_geo clears the pin. To change the model id and keep the geography, restate it.

cleared = client.beta.agents.update(researcher.id, model={"id": MODEL}, betas=BETAS)
print("after model update without geo:", cleared.model.inference_geo)
researcher = client.beta.agents.update(
researcher.id,
model={"id": MODEL, "inference_geo": "us"}, # restate the pin
betas=BETAS,
)
print("restated:", researcher.model.inference_geo)

5. Override the geography for one session

The agent's pin is the default for every session created from it. To run one session in a different geography without editing the shared agent, pass an agent_with_overrides object to sessions.create and override model. The override replaces the model config for that session only, and the agent resource is untouched. The same membership rule applies: the geo you override to must be allowed by the workspace, and a roster's members must still all agree.

override = client.beta.sessions.create(
agent={
"type": "agent_with_overrides",
"id": researcher.id,
"model": {"id": MODEL, "inference_geo": "global"}, # this session only
},
environment_id=env.id,
title="One-off, global geography",
betas=BETAS,
)
print("override session pin:", override.agent.model.inference_geo)
print(
"agent still pinned to:",
client.beta.agents.retrieve(researcher.id, betas=BETAS).model.inference_geo,
)

6. Clean up

from utilities import wait_for_idle_status
wait_for_idle_status(client, session.id)
for s in (session, override):
client.beta.sessions.archive(s.id, betas=BETAS)
client.beta.agents.archive(researcher.id, betas=BETAS)
client.beta.environments.archive(env.id, betas=BETAS)
print("archived")

Where the pin fits

inference_geo is a residency and compliance control. It says nothing about what the agent can read or where its data is stored, only where its tokens are processed. Storage geography is a separate, immutable workspace setting (workspace_geo); the two together answer the questions a compliance review asks.

Because it is enforced on every turn rather than only at creation, the pin is the right control when the guarantee has to survive changes made after the agent ships. For a fleet, set the workspace default_inference_geo so unpinned agents inherit the right geography, and reserve the per-agent pin for the agents whose residency must never depend on that default.

Was this page helpful?