Claude Cookbook

Orchestrator pattern: big models for planning, small models for execution

Two-model team economics via the multiagent config — a frontier orchestrator plans and synthesizes while cheap search workers do the token-heavy web reading in parallel threads, compared against a rigor-matched solo-frontier control with real bills. Covers per-thread usage.list_cost metering, cost attribution, and a session budget as the fan-out guardrail.

Brad Abrams
Brad Abrams
@bradabrams
Published on July 2, 2026
Was this page helpful?

Orchestrator pattern: big models for planning, small models for execution

Introduction

Most agent workloads have two very different jobs inside them: a small amount of planning and judgment, and a large amount of mechanical reading and doing. Web research is the extreme case, and it's the example this notebook uses: verifying twenty facts against their authoritative sources means pulling hundreds of thousands of tokens of web pages through a model, and at frontier rates that reading bill dominates.

The orchestrator pattern splits the two workloads. A frontier model plans the research and synthesizes the answer, but it never touches a raw web page — cheap workers do all the reading in their own parallel context windows and report back distilled findings. This notebook measures the split honestly: it runs the realistic alternative — one frontier agent with the same tools, held to the same verification standard — on the same question, and compares real bills and real wall-clock. On the authors' runs, made before this notebook moved to the multiagent_20261001 type, both arms read about the same amount, with 84-98% of the team's input tokens billed at the worker rate.

By the end of this cookbook, you'll be able to:

  • Configure a two-model team with the multiagent block: a frontier orchestrator and cheap search workers
  • Follow a delegation live through the session event stream (thread_created, thread_message_sent, thread_message_received)
  • Run a rigor-matched solo-frontier control and compare real bills
  • Meter each thread with the typed per-thread cumulative usage

The same economics apply to any workload where a cheap model can do the token-heavy leg: document review, log analysis, codebase sweeps.

Architecture of the orchestrator pattern: the user's question goes to a frontier-model orchestrator with no tools of its own; it sends one brief per park to parallel small-model search workers and gets distilled findings back; only the workers touch the open web, via web search and page fetch; the orchestrator synthesizes the final answer.

Prerequisites

Before following this guide, ensure you have:

Required Knowledge:

Required Tools:

If you haven't seen the multiagent block before, the multiagent orchestration documentation introduces it. This notebook uses the simplest possible team — one worker type — because the point here is the cost structure, not the team design.

Setup

%%capture
%pip install -qU "anthropic>=2.0.0" python-dotenv
import os
import time
import anthropic
from dotenv import load_dotenv
load_dotenv()
BETAS = ["managed-agents-2026-04-01"]
# The frontier model plans and synthesizes; the cheap model reads the web.
# COOKBOOK_COORDINATOR_MODEL is the older name for the same setting, kept for setups that use it.
ORCHESTRATOR_MODEL = os.environ.get("COOKBOOK_ORCHESTRATOR_MODEL") or os.environ.get(
"COOKBOOK_COORDINATOR_MODEL", "claude-fable-5-1"
)
WORKER_MODEL = os.environ.get("COOKBOOK_WORKER_MODEL", "claude-sonnet-5-5")
client = anthropic.Anthropic()

1. The team: cheap readers, expensive thinker

Two agent definitions make the whole team.

The worker is an ordinary agent: a model, a toolset scoped down to web_search + web_fetch, and a system prompt. The docs call it a subagent, and the orchestrator can delegate to it because you list it in subagents.predefined_agents. Each worker instance researches one focused sub-question in its own session thread, so the giant web pages it reads never enter anyone else's context.

The orchestrator has no tools of its own — only a multiagent block listing the worker. That block is what lets it delegate: the server automatically gives it create_agent, send_to_agent, and list_agents, and workers get send_to_parent the same way. You never define any of those tools.

The block also turns off two things that the multiagent_20261001 type enables by default: inline agents, which the orchestrator would define itself, and workflow runs, in which the server executes a program that the orchestrator writes to run many agents and combine what they return. With either left on, the orchestrator could hand work to agents other than the worker you listed, and the setup would no longer guarantee the split this notebook measures. Setting subagents.inline_agents and workflows to {"type": "disabled"} keeps every delegated task on the worker you listed.

Two things to know about how the orchestrator relates to the workers you list. First, the predefined_agents list is snapshotted when the orchestrator is created or updated — if you change the worker's definition, update or recreate the orchestrator. Second, and less obvious: the orchestrator can't see its workers' system prompts. Its create_agent tool takes an agent name and a task string. Everything the orchestrator believes about how its workers behave comes from its own system prompt, so keep that prompt's description of the workers and the workers' actual prompts in agreement — nothing on the server enforces it. (With several worker types, name them explicitly in the orchestrator's prompt.)

worker = client.beta.agents.create(
name="search-worker",
# Tells Anthropic which cookbook this agent came from. Safe to remove.
metadata={"anthropic_cookbook": "claude-cookbooks/cma-plan-big-execute-small"},
model=WORKER_MODEL,
# Everything off except the two web tools: the worker's job is
# reading, and scoping keeps the cheap model from wandering into
# bash or the filesystem. It's also the security boundary: workers
# read arbitrary (untrusted) web pages, so a worker that can only
# search, fetch, and report back is the blast radius you want for
# that input, and the orchestrator reading the reports is given
# no tools of its own.
tools=[
{
"type": "agent_toolset_20260401",
"default_config": {"enabled": False},
"configs": [
{"name": "web_search", "enabled": True},
{"name": "web_fetch", "enabled": True},
],
}
],
system=(
"You are a search worker researching one focused sub-question for "
"an orchestrator. Use web_search and web_fetch to find the answer. "
"Be thorough: try multiple query phrasings, follow promising "
"links, and cross-check facts across sources. Report back with "
"the specific answer you found and the evidence (URLs, quotes) "
"that supports it. If you could not find a definitive answer, say "
"exactly what you did find and what remains uncertain. Always "
"finish by calling send_to_parent with your report."
),
betas=BETAS,
)
orchestrator = client.beta.agents.create(
name="search-orchestrator",
# Tells Anthropic which cookbook this agent came from. Safe to remove.
metadata={"anthropic_cookbook": "claude-cookbooks/cma-plan-big-execute-small"},
model=ORCHESTRATOR_MODEL,
multiagent={
"type": "multiagent_20261001",
"subagents": {
"type": "enabled",
# Delegate only to the worker listed here. Inline agents,
# which the orchestrator would define itself, are on by
# default and would run on the orchestrator's model.
"inline_agents": {"type": "disabled"},
"predefined_agents": [{"type": "agent", "id": worker.id}],
},
# Workflow runs are also on by default with multiagent_20261001.
# Off here, so every delegated task goes to the worker.
"workflows": {"type": "disabled"},
},
system=(
"You are coordinating a team of search workers to answer a hard "
"web-research question. Your workers have web_search and "
"web_fetch; you do not. Break the question into focused "
"sub-questions and delegate each to a worker via create_agent. "
"Run several workers in parallel on independent sub-questions, "
"and do not draw any conclusion until every worker has "
"reported. When a worker reports, decide whether its "
"findings answer the sub-question or whether to send a follow-up "
"with send_to_agent. If a worker returns an infrastructure error "
"(rate limit, timeout) instead of findings, re-assign the same "
"sub-question to a fresh worker. Once every worker has reported "
"and you have enough evidence, synthesize the workers' findings "
"into a single final answer to the original question."
),
betas=BETAS,
)
print(f"worker {worker.id}")
print(f"orchestrator {orchestrator.id}")

2. Run a research question

Create an environment and a session for the orchestrator, send the question as a user.message, and stream. The session-level stream is the orchestrator's primary thread — a condensed view of the whole run. Worker threads show up in it as delegation traffic: session.thread_created when a worker is spawned, agent.thread_message_sent when the orchestrator hands one a sub-question, and agent.thread_message_received when the findings come back.

The question is a coverage task — twenty facts (10 parks x 2 attributes), each of which must be verified against a specific authoritative source. Coverage questions are where the pattern shines, because the reading is mandatory: nobody gets to answer from memory, so the only question is what rate the reading bills at and whether it happens in parallel. (Discovery questions — find one answer hiding in a big search space, in the style of benchmarks like BrowseComp — reward a frontier model's search intuition more, and the gap narrows.)

Fan-out is data-dependent: the orchestrator decides how many workers to spawn, so nothing in the prompt fixes its ceiling. The session below carries a budget, an enforced cap on the whole team's list cost across every thread. The $10 cap is generous enough that a normal run never touches it, but if a bad question ever sent the orchestrator spawning workers without end, the session would pause at the cap instead of running up the bill. The pause mechanics, and raising the cap afterward, are in CMA_cap_session_spend.ipynb.

env = client.beta.environments.create(
name="research-fanout",
config={"type": "anthropic_cloud", "networking": {"type": "unrestricted"}},
)
session = client.beta.sessions.create(
agent=orchestrator.id,
environment_id=env.id,
# guardrail on data-dependent fan-out: cap the whole team's list cost
budget={"type": "limit", "max_list_cost": {"currency": "USD", "amount": "1000"}},
betas=BETAS,
)
QUESTION = (
"For each of the ten largest national parks in the contiguous United "
"States by area, find: the current standard private-vehicle entrance "
"fee, and whether the park currently requires a timed-entry or "
"day-use reservation for peak season. Each fact must be verified "
"against that park's official nps.gov pages (fees page and alerts/"
"reservations page) - not from third-party summaries. Give park, fee, "
"reservation requirement, and the nps.gov URLs you used."
)
t_start = time.monotonic()
client.beta.sessions.events.send(
session.id,
betas=BETAS,
events=[{"type": "user.message", "content": [{"type": "text", "text": QUESTION}]}],
)
def text_of(content):
return "".join(b.text for b in content or [] if b.type == "text")
def clip(s, n=160):
return s[:n] + ("..." if len(s) > n else "")
final_answer = ""
with client.beta.sessions.events.stream(session.id, betas=BETAS) as stream:
for ev in stream:
match ev.type:
case "agent.message":
if text := text_of(ev.content).strip():
final_answer = text
print(f"[orchestrator] {clip(text, 200)}")
case "session.thread_created":
print(f"[spawn] {ev.agent_name} ({ev.session_thread_id})")
case "agent.thread_message_sent":
print(f"[delegate -> {ev.to_agent_name}] {clip(text_of(ev.content))}")
case "agent.thread_message_received":
print(f"[report <- {ev.from_agent_name}] {clip(text_of(ev.content))}")
case "session.status_idle":
break
print(f"\n[team finished in {time.monotonic() - t_start:.0f}s]")
print("=" * 70)
print(final_answer)

The shape to notice: every [delegate ->] line is a small message, and every [report <-] line is a distilled summary. The megabytes of search results and fetched pages that produced those reports never crossed the orchestrator's context. That separation is the entire cost story. To price it fairly, the next section runs the realistic alternative, then we meter both.

3. Run the control: one frontier agent, same verification standard

What would this cost without the pattern? The realistic alternative is a single frontier agent with the same two web tools. One subtlety makes this comparison fair or worthless: the solo agent must be held to the same verification standard. Left to its own judgment, a frontier model is economical — it reads a single source per fact and comes in cheap, but that's a lower-rigor product, not the same work at a different price. So the solo prompt below demands what the team already does: every fact verified from two independent fetches, conflicts re-checked and flagged.

Same question, quiet stream.

solo = client.beta.agents.create(
name="solo-researcher",
# Tells Anthropic which cookbook this agent came from. Safe to remove.
metadata={"anthropic_cookbook": "claude-cookbooks/cma-plan-big-execute-small"},
model=ORCHESTRATOR_MODEL,
tools=[
{
"type": "agent_toolset_20260401",
"default_config": {"enabled": False},
"configs": [
{"name": "web_search", "enabled": True},
{"name": "web_fetch", "enabled": True},
],
}
],
system=(
"You research hard web questions with audit-grade rigor. Use "
"web_search and web_fetch. For EVERY fact you report, verify it "
"from at least two independent fetches (the authoritative page "
"plus one corroborating source), and re-fetch when two sources "
"disagree. Never carry a fact forward on one source or from "
"memory. In your answer, give each fact with both source URLs, "
"and explicitly flag any fact where sources conflicted. Before "
"finishing, audit your own answer: list each claim and check it "
"has two cited sources."
),
betas=BETAS,
)
t_solo = time.monotonic()
solo_session = client.beta.sessions.create(agent=solo.id, environment_id=env.id, betas=BETAS)
client.beta.sessions.events.send(
solo_session.id,
betas=BETAS,
events=[{"type": "user.message", "content": [{"type": "text", "text": QUESTION}]}],
)
solo_answer = ""
with client.beta.sessions.events.stream(solo_session.id, betas=BETAS) as stream:
for ev in stream:
match ev.type:
case "agent.message":
if text := text_of(ev.content).strip():
solo_answer = text
case "session.status_idle":
break
print(f"[solo finished in {time.monotonic() - t_solo:.0f}s]")
print(clip(solo_answer, 300))

4. Meter and price both runs

Cost attribution is built into the API. Every session thread carries a cumulative usage, and both the session and each thread report usage.list_cost: the token cost at public list rates, computed server-side. List the threads, take the primary thread (parent_thread_id is None) as the orchestrator, and the child threads are the workers — the solo session simply has no child threads. The session's own list_cost is the total, so there is no rate table to keep in sync for the headline numbers.

(If you ever need per-request detail instead, it's in each thread's own event feed — the session-level feed only carries the primary thread's span.model_request_end events.)

One number the API can't hand you is a counterfactual: what this exact team workload would have billed at all-frontier rates. That takes a rate table applied to the token counts, so the code keeps the input, output, and cache-read rates from the pricing page for that one what-if — 5-minute cache writes bill at 1.25x the input rate, 1-hour writes at 2x, cache reads at each model's cache-read rate — and uses list_cost for everything real.

# $ / MTok input, output, and cache-read rates from the pricing page,
# used only for the all-frontier counterfactual below; the real bills
# come from the API's server-side list_cost.
PRICES = {
"claude-fable-5-1": {"input": 10.0, "output": 50.0, "cache_read": 0.25},
"claude-sonnet-5-5": {"input": 2.0, "output": 10.0, "cache_read": 0.20},
}
def total_input(u):
cache = u.cache_creation # None on threads with no cache activity
return (
u.input_tokens
+ u.cache_read_input_tokens
+ (cache.ephemeral_5m_input_tokens if cache else 0)
+ (cache.ephemeral_1h_input_tokens if cache else 0)
)
def counterfactual_cost(u, model):
"""Re-price a thread's tokens at another model's rates (the what-if)."""
p = PRICES[model]
cache = u.cache_creation
return (
u.input_tokens * p["input"]
+ (cache.ephemeral_5m_input_tokens if cache else 0) * p["input"] * 1.25
+ (cache.ephemeral_1h_input_tokens if cache else 0) * p["input"] * 2.0
+ u.cache_read_input_tokens * p["cache_read"]
+ u.output_tokens * p["output"]
) / 1e6
def dollars(list_cost):
return float(list_cost.amount) / 100 # amount is an integer string in cents
def report(session_id):
session_usage = client.beta.sessions.retrieve(session_id, betas=BETAS).usage
threads = list(client.beta.sessions.threads.list(session_id, betas=BETAS))
primary = next(t for t in threads if t.parent_thread_id is None)
workers = [t for t in threads if t.parent_thread_id is not None]
workers_in = sum(total_input(t.usage) for t in workers)
print(
f" primary thread ({primary.agent.model.id}): "
f"{total_input(primary.usage):>9,} in / {primary.usage.output_tokens:>6,} out"
f" -> ${dollars(primary.usage.list_cost):.2f}"
)
if workers:
print(
f" {len(workers)} worker(s): {workers_in:>9,} in / "
f"{sum(t.usage.output_tokens for t in workers):>6,} out"
f" -> ${sum(dollars(t.usage.list_cost) for t in workers):.2f}"
)
print(
f" workers' share of input: {workers_in / (workers_in + total_input(primary.usage)):.0%}"
)
total = dollars(session_usage.list_cost)
print(f" total cost (session usage.list_cost): ${total:.2f}")
return total, threads
print("split team (fable orchestrator + sonnet workers):")
split_cost, split_threads = report(session.id)
print("\nsolo frontier agent:")
solo_cost, _ = report(solo_session.id)
# The counterfactual that isolates the rate split: this run's team
# workload with every token billed at the frontier rate.
frontier_team_cost = sum(counterfactual_cost(t.usage, ORCHESTRATOR_MODEL) for t in split_threads)
print(f"\nsolo / split cost ratio on this pair of runs: {solo_cost / split_cost:.1f}x")
print(f"the split team's workload at all-frontier rates: ${frontier_team_cost:.2f}")

The results described below come from the authors' runs, made before this notebook moved to the multiagent_20261001 type. The two runs did nearly the same reading — that's the point of matching the verification standard. What differs is the rate the reading billed at and the shape of the work: the team's twenty lookups ran as parallel worker threads at the cheap rate, while the solo agent ground through them serially in one frontier-priced context. On the authors' runs, 84-98% of the team's input tokens billed at the worker rate. Token volumes vary run to run, so treat any single printed ratio as one sample; the structure is the stable part.

Four honest caveats, all observed while building this notebook:

  • Hold the comparison to matched rigor. A solo frontier agent left to its own judgment reads far less (one source per fact) and comes in cheaper than the team — but that's a different, lower-rigor product. Compare the two arms only with the verification standard held fixed.
  • Delegation has a floor cost. Each worker thread pays a fixed setup overhead. Splitting the same work into more, narrower briefs raised our bill instead of lowering it — brief granularity has an optimum.
  • The verification standard only covers what you put in it. On one of the authors' runs, both arms verified all twenty facts against nps.gov — and both built their list of parks from model memory, which put Kings Canyon in the #10 slot that actually belongs to Great Smoky Mountains (Kings Canyon is #12 by area). The facts were audited; the question decomposition wasn't. If the premise matters, spend one more delegation making a worker verify it.
  • The orchestrator only knows what you tell it. Nothing on the server shows it the workers' prompts (see section 1), so the economics also depend on you describing the workers' behavior accurately in the orchestrator's prompt.

When does the split not pay? On narrow questions there's too little reading to arbitrage. If the orchestrator answers from its own knowledge (no delegation), you paid a frontier round-trip for nothing — watch for runs with no [spawn] lines. And if the task needs frontier judgment on the raw material itself (subtle document analysis rather than fact-finding), a cheap reader may summarize away exactly what mattered.

Recap

In this guide you built the cheapest useful shape of a multi-agent team and measured what it buys:

  • Configured a two-model team — a frontier orchestrator with no tools of its own, only a multiagent block listing the worker, and a cheap worker scoped to the web tools
  • Followed the delegation live through thread_created / thread_message_sent / thread_message_received on the session stream
  • Ran a rigor-matched solo-frontier control and compared real bills and real wall-clock, not estimates
  • Metered each thread with the typed cumulative usage every session thread carries (session.usage is the whole-team total)

To take this further:

  1. Add specialist worker types with scoped toolsets — CMA_coordinate_specialist_team.ipynb shows a three-role team and why per-role scoping matters
  2. Put the per-thread metering into your production telemetry: the thread-level usage is how you attribute spend per delegation, not just per session
  3. Try the same split on your own token-heavy workload — document review and log triage have the same read-heavy, coverage-shaped profile as web research

Reference: multiagent orchestration documentation.

Was this page helpful?