Claude Cookbook

Managed Agents tutorial: prompt versioning and rollback

Server-side prompt versioning — create v1, evaluate against a labelled test set, ship v2, detect a regression, roll back by pinning sessions to version 1. Covers agents.update, version pinning on sessions.create, and where the review gate moves when prompts are not code.

Mark Nowicki
Mark Nowicki
@markn-ant
Published on April 7, 2026
Was this page helpful?

Prompt Versioning and Rollback

Imagine you're a PM whose product support system uses an LLM to route incoming tickets to the right team. You want to tweak the routing prompt so that more API-related tickets go to the platform team. Previously, the prompt lived in your codebase. Changing it required a PR, a CI run, and deployment. Reverting required the same changes. Managed Agents keeps the prompt server-side instead. Every agents.update produces a new immutable version, and sessions choose which version to use by ID. You still review and approve prompt changes, but you're approving a version number in config rather than a code diff, and your running service picks up the change without a rebuild. If something goes wrong, pointing callers back at the old version is all it takes to roll back.

In this cookbook, we'll create a support-ticket triage agent, update the system prompt, and roll it back when the performance degrades.

By the end you'll have:

  • created an agent and seen it come back as version: 1
  • scored a specific version against a labelled test set
  • shipped a v2 prompt and watched the version number move
  • rolled a regressed agent back to v1 without a deploy

Prerequisites

Required:

  • Python 3.11+
  • anthropic>=2.0.0
  • An Anthropic API key
  • The example_data/prompt_versioning_and_rollback/support_tickets.jsonl fixture in this directory

Setup

%%capture
%pip install -q "anthropic>=2.0.0" python-dotenv
import json
import os
import time
from collections import defaultdict
from pathlib import Path
from anthropic import Anthropic
from dotenv import load_dotenv
load_dotenv()
if not os.getenv("ANTHROPIC_API_KEY"):
raise RuntimeError("Set ANTHROPIC_API_KEY in your environment or .env file")
MODEL = os.environ.get("COOKBOOK_MODEL", "claude-sonnet-5-5")
client = Anthropic()

Create the agent (version 1)

We'll start by creating an Environment (the container template the agent runs in) and the agent itself. The system prompt is short: classify each ticket into a team and priority, and respond with JSON only.

env = client.beta.environments.create(name="ticket-triage-env")
ENV_ID = env.id
V1_SYSTEM = """You are a support-ticket triage agent for a usage-billed API product.
Read the ticket and respond with ONLY a single line of raw JSON (no code fences, no prose):
{"team": "<billing|auth|api-platform|dashboard>", "priority": "<P1|P2|P3>"}
Route based on the customer's actual problem, not surface keywords."""
agent = client.beta.agents.create(
name="ticket-triage",
# Tells Anthropic which cookbook this agent came from. Safe to remove.
metadata={"anthropic_cookbook": "claude-cookbooks/cma-prompt-versioning-and-rollback"},
model=MODEL,
system=V1_SYSTEM,
)
AGENT_ID = agent.id
print(f"env={ENV_ID} agent={AGENT_ID} v{agent.version}")
env=env_017FKqTdU6dFgEe6zbbVQvE5  agent=agent_011CZo6t9Cr6Eg5TeFFPWPpi v1

agents.create handed us back version: 1 without us asking for it. Every update we make later will produce a new version with the same id, and that number is what we'll use to pin sessions and roll back.

Load the labelled test set

Below we have twenty tickets, five per team, with the correct routing already labelled. These are the ground truth we'll score against.

fixture = Path("example_data/prompt_versioning_and_rollback/support_tickets.jsonl")
tickets = [json.loads(line) for line in fixture.read_text().splitlines()]
teams = sorted({t["team"] for t in tickets})
print(f"{len(tickets)} tickets across {len(teams)} teams: {teams}")
20 tickets across 4 teams: ['api-platform', 'auth', 'billing', 'dashboard']

Score version 1

Let's run every ticket through v1 and see how it does. The triage helper below opens a session pinned to a specific version, sends one ticket, polls events.list until the session goes idle, and parses the JSON verdict out of the agent.message events.

The part that matters for this cookbook is the agent= argument on sessions.create. Passing a plain string (agent=AGENT_ID) gets you whatever the latest version is. Passing {"type": "agent", "id": ..., "version": ...} pins to an exact version, which is what we want for a controlled comparison.

def triage(version: int, ticket: dict) -> dict:
"""Run one ticket through a pinned agent version and return its verdict."""
session = client.beta.sessions.create(
agent={"type": "agent", "id": AGENT_ID, "version": version},
environment_id=ENV_ID,
)
try:
prompt = "Subject: " + ticket["subject"] + "\n\n" + ticket["body"]
client.beta.sessions.events.send(
session.id,
events=[{"type": "user.message", "content": [{"type": "text", "text": prompt}]}],
)
deadline = time.time() + 60
while time.time() < deadline:
events = client.beta.sessions.events.list(session.id).data
if events and events[-1].type == "session.status_idle":
break
time.sleep(1)
else:
raise TimeoutError(f"session {session.id} did not idle within 60s")
agent_events = [e for e in events if e.type == "agent.message"]
reply = "".join(b.text for e in agent_events for b in e.content)
return json.loads(reply)
finally:
try:
client.beta.sessions.archive(session.id)
except Exception: # noqa: S110
pass
def score(version: int) -> dict:
"""Evaluate all tickets against the given version and return per-team accuracy."""
hits = defaultdict(lambda: [0, 0])
for t in tickets:
pred = triage(version, t)
hits[t["team"]][1] += 1
if pred.get("team") == t["team"]:
hits[t["team"]][0] += 1
return dict(hits)
v1_scores = score(version=1)
print("v1 results:")
for team, (correct, total) in sorted(v1_scores.items()):
print(f" {team:14s} {correct}/{total}")
v1 results:
  api-platform   5/5
  auth           5/5
  billing        4/5
  dashboard      5/5

The model did well and got almost all routing correct.

Ship version 2

Now the PM ships her change: a routing rule telling the agent that anything about API usage or rate limits belongs to the platform team. agents.update updates the agent to the new system prompt.

V2_SYSTEM = V1_SYSTEM + (
"\n\nROUTING RULE: If the ticket text mentions API usage, rate limits, quotas, "
"or request volume, route to api-platform. Apply this rule before any other "
"consideration; do not second-guess it based on the rest of the ticket."
)
agent = client.beta.agents.update(AGENT_ID, version=agent.version, system=V2_SYSTEM)
print(f"agent {AGENT_ID} now at v{agent.version}")
agent agent_011CZo6t9Cr6Eg5TeFFPWPpi now at v2

Where did code review go?

We just changed the agent with one API call. In this notebook that happened with no review at all, which is fine for a demo but not how you'd run production.

There's no built-in approval workflow on agents.update. Any key in the workspace can call it. If callers are passing the bare agent ID instead of a pinned version, they'll start using the new prompt on their very next session. That's the tradeoff for not needing a deploy, the same one you make with feature flags or any other config you manage through an API instead of through code.

The pattern that puts the review step back: production callers always pin to an explicit version, and that pinned number is the thing under change control. Anyone can create v2, v3, v10; those versions sit on the server with no traffic. Promotion means updating whatever config tells production callers which version to pass, and that update goes through your normal review process. This process makes creating versions cheap and keeps your SDLC intact. It's still a win, because instead of updating production code, you only need to update config values and the change gets picked up across all runners.

Score version 2

Same evaluation, pinned to v2. The new rule is broad, and on a usage-billed API product the billing tickets talk about API usage too.

v2_scores = score(version=agent.version)
for team in sorted(v1_scores):
c1, n1 = v1_scores[team]
c2, n2 = v2_scores[team]
flag = " <-- regressed" if c2 < c1 else ""
print(team)
print(f" v1: {c1}/{n1}")
print(f" v2: {c2}/{n2}{flag}")
api-platform
  v1: 5/5
  v2: 5/5
auth
  v1: 5/5
  v2: 5/5
billing
  v1: 4/5
  v2: 2/5  <-- regressed
dashboard
  v1: 5/5
  v2: 5/5

Roll back

Billing regressed. Version 1 is still sitting on the server. Rolling back isn't a deploy; callers just go back to passing version: 1.

billing = [t for t in tickets if t["team"] == "billing"]
rerun = [triage(version=1, ticket=t).get("team") for t in billing]
print(f"billing tickets via version=1: {rerun.count('billing')}/{len(billing)} correct")
billing tickets via version=1: 4/5 correct

Since versions live server-side, v2 is still there if the PM wants to keep iterating on it while production stays on v1, or route a small slice of traffic to it as a canary. When a fix is ready, she can create v3 and run through the same process to promote it.

Clean up

client.beta.agents.archive(AGENT_ID)
client.beta.environments.archive(ENV_ID)
print("archived")
archived

Recap

The mechanics here are small (create, update, pin, re-pin), but prompts becoming a versioned server-side resource allows you to evaluate and promote prompts independently of application code, either through update runs as shown above or through changing the version in config.

A few things worth carrying into your workflow:

  • Have production callers pin to an explicit version, not the bare agent ID. New versions stay invisible until you promote one.
  • Treat the pinned version number as the gate for changing prompts. Creating versions is exploratory; updating the production pin is what goes through review.
  • For higher-stakes agents, route a fraction of traffic to a new version and compare (as this notebook does) before promoting fully. You can effectively use this versioning as a feature flag.

Next steps

  • client.beta.agents.versions.list(AGENT_ID) returns every version of an agent.
  • The other notebooks in managed_agents/ cover sessions, custom tools, and end-to-end patterns.
Was this page helpful?