Claude Cookbook

Build agents that remember your users

Give your Claude Managed Agents a Memory store so they learn and remember your users' preferences across multiple interactions.

Gagan Bhat
Gagan Bhat
@gaganb-ant
Published on April 24, 2026
Was this page helpful?

Build agents that remember your users

Most agents start every conversation from scratch. A customer tells your shopping assistant their size, their budget, and which materials they avoid, and the next time they return, the agent has forgotten everything. They have to repeat themselves, and the experience feels generic rather than personal.

We just introduced Memory in Claude Managed Agents to solve this. Think of it as a shared notebook your agent gets for each customer: Claude jots relevant things down during a session, and those notes are still there the next time the same customer comes back. Setup is a simple API call away.

In this guide you will build an example shopping assistant for a retail brand. The agent will learn a customer's preferences during their first visit, save them to a user-specific memory store, and recall them automatically on the next visit without being told again.

What you will build

  • A memory store that holds one customer's shopping preferences
  • A shopping agent configured to check and update that store
  • Two separate sessions that demonstrate memory carrying across visits
  • A pattern for inspecting and seeding memories from your own application

How memory works

When you attach a memory store to a session, it appears as a directory inside the agent's environment at /mnt/memory/{store-name}, and Claude reads and writes files there using its standard file tools. Your application has full read and write access to the same files through the REST API, so you can seed a store with known facts, audit what the agent has written, or export everything to your own systems.

Beta feature. Memory stores are part of the Claude Managed Agents public beta. The API may change before general availability. The Python SDK adds the required anthropic-beta header automatically for every method under client.beta.

Prerequisites

  • An Anthropic API key with access to the Claude Managed Agents beta. Set it as the ANTHROPIC_API_KEY environment variable.
  • Python 3.11 or later.
  • The Anthropic Python SDK. Memory store methods require a recent release:
uv add anthropic
# or: pip install -U anthropic

Set up the client

%%capture
%pip install -q "anthropic>=0.91.0"
import os
from anthropic import Anthropic
from utilities import wait_for_idle_status
MODEL = os.environ.get("COOKBOOK_MODEL", "claude-sonnet-4-6")
client = Anthropic()

A helper for conversational turns

Managed agent sessions are event-driven: you send a user message, then stream events until the session goes idle. To keep the rest of this guide readable, wrap that loop in a helper that prints the agent's replies and the files it touches under /mnt/memory/.

def run_turn(session_id: str, user_text: str) -> str:
"""Send one user message and stream the agent's response until it goes idle.
Returns the agent's full text reply for callers who want it programmatically.
"""
print(f"\n[user] {user_text}")
reply_parts: list[str] = []
with client.beta.sessions.events.stream(session_id) as stream:
client.beta.sessions.events.send(
session_id,
events=[
{
"type": "user.message",
"content": [{"type": "text", "text": user_text}],
}
],
)
for event in stream:
if event.type == "agent.message":
for block in event.content:
if block.type == "text":
reply_parts.append(block.text)
print(f"[agent] {block.text}")
elif event.type == "agent.tool_use":
# Surface reads and writes to the memory mount so you can see
# the agent checking and updating its memory.
inp = event.input or {}
target = inp.get("file_path") or inp.get("command", "")
if "/mnt/memory/" in str(target):
print(f" [memory] {event.name}: {target}")
elif event.type == "session.status_idle":
# Break on any idle reason so an unexpected stop_reason
# (such as requires_action) cannot hang the loop.
break
elif event.type == "session.status_terminated":
break
wait_for_idle_status(client, session_id)
return "".join(reply_parts)

Step 1: Create a memory store

A memory store is a named container for text files, scoped to your workspace. In a production deployment you would typically create one store per end user and keep a mapping from your user IDs to store IDs in your own database.

The description you set here is rendered into the agent's system prompt whenever the store is attached, so use it to tell Claude what the store is for.

store = client.beta.memory_stores.create(
name="Shopper Preferences",
description=(
"Personal shopping preferences for a single customer: "
"sizes, style, budget, favorite brands, and materials to avoid."
),
)
print(store.id) # memstore_01...
memstore_01NKkumXZXY8mEhoRA3xhBvN

Step 2: Define the shopping agent

Every managed agent session needs an agent (the model, system prompt, and tools) and an environment (the container the agent runs in). You can create these once and reuse them across many customers and sessions.

Give the agent the built-in agent_toolset, which includes the file tools it uses to read and write memory. The agent_toolset_20260401 type string is the toolset's API identifier, not a model alias, so you do not need to update it when newer models ship.

environment = client.beta.environments.create(
name="shopping-demo",
config={"type": "cloud", "networking": {"type": "limited"}},
)
agent = client.beta.agents.create(
name="Personal Shopper",
model=MODEL,
system=(
"You are a personal shopping assistant for a retail brand. "
"Help the customer find products that match their taste and budget, "
"and remember what you learn about them for future visits."
),
tools=[
{
"type": "agent_toolset_20260401",
"default_config": {
"enabled": True,
"permission_policy": {"type": "always_allow"},
},
}
],
)
print(agent.id) # agent_01...
agent_011CaMbJoHMUyR5TjeFDtMG9

Step 3: First visit, where the agent learns preferences

Now start a session and attach the memory store through the resources array. The instructions field is per-attachment guidance that tells Claude how to use this particular store in this particular session.

Because this is the customer's first visit, the store is empty. Watch the [memory] lines in the output: the agent checks the store, finds nothing yet, and then writes a new file capturing what it learned.

memory_resource = {
"type": "memory_store",
"memory_store_id": store.id,
"access": "read_write",
"instructions": (
"This customer's personal preferences: sizes, style, budget, and "
"materials to avoid. Check it at the start of every conversation "
"and update it whenever you learn something new."
),
}
session_one = client.beta.sessions.create(
agent={"type": "agent", "id": agent.id, "version": agent.version},
environment_id=environment.id,
resources=[memory_resource],
)
# The response tells you where the store is mounted inside the agent's environment.
for resource in session_one.resources:
if resource.type == "memory_store":
print(f"Mounted at {resource.mount_path}")
Mounted at /mnt/memory/shopper-preferences
run_turn(
session_one.id,
"Hi! I'm looking for a new jacket. A few things about me: I wear a size "
"medium, I only buy vegan leather (no animal leather please), my budget "
"is usually under $200, and I love earth tones. What would you suggest?",
)
[user]  Hi! I'm looking for a new jacket. A few things about me: I wear a size medium, I only buy vegan leather (no animal leather please), my budget is usually under $200, and I love earth tones. What would you suggest?
[agent] Let me check if I have any info about you on file, and save your preferences right away!
  [memory] bash: cat /mnt/memory/shopper-preferences 2>/dev/null || echo "No file found"
  [memory] write: /mnt/memory/shopper-preferences
  [memory] write: /mnt/memory/shopper-preferences/preferences.md
[agent] I've saved your preferences for future visits! Now, here are some great **vegan leather jacket picks in earth tones under $200** that I'd suggest:

---

### 🌿 Top Picks for You

#### 1. **Olive Moto Jacket** — ~$110–$150
A classic biker silhouette in a deep **olive green** faux leather. Look for styles with zip-detail sleeves and a fitted waist. Great for casual or edgy looks.
- *Why you'll love it:* Earthy tone, very on-trend, versatile for layering.

#### 2. **Camel/Tan Oversized Blazer-Jacket** — ~$80–$160
A structured vegan leather blazer in **camel or tan** gives a polished, sophisticated vibe. Works dressed up or down.
- *Why you'll love it:* Classic earth tone, medium sizing runs well in this style, timeless investment.

#### 3. **Rust/Cognac Bomber Jacket** — ~$90–$170
A **rust or cognac-toned** vegan leather bomber is a bold earth-tone statement piece with a relaxed, comfortable fit.
- *Why you'll love it:* Rich warm color, bomber silhouettes are flattering in medium, cozy feel.

#### 4. **Terracotta Cropped Jacket** — ~$75–$140
A cropped vegan leather jacket in **terracotta** pairs beautifully with high-waisted jeans or wide-leg trousers.
- *Why you'll love it:* Trendy silhouette, stunning earthy hue, well within budget.

---

### 🛍️ Brands to Check Out
Here are some brands known for quality vegan leather within your budget:
- **ASOS** – Wide range of faux leather styles in various earth tones
- **Free People** – Boho-leaning earth tone options
- **H&M** – Affordable vegan leather jackets in seasonal colors
- **Lulus** – Great selection of trendy vegan styles under $100
- **Noize** – A dedicated vegan outerwear brand, often has earthy tones under $200

---

Do any of these styles appeal to you? I can help narrow it down further — for example, do you prefer a **fitted or relaxed fit**, or a particular style like moto, bomber, or blazer? 😊

Step 4: Inspect what the agent saved

Everything the agent writes to the mount is a regular memory document that your application can read, edit, or delete through the API. List the store's contents with view="full" to include file content in the response.

This is how you build a "What we know about you" page in your product, sync memories into your own database, or let a human reviewer correct something the agent got wrong.

page = client.beta.memory_stores.memories.list(
store.id,
view="full",
)
for memory in page.data:
if memory.type == "memory":
print(f"=== {memory.path} ===")
print(memory.content)
print()
=== /preferences.md ===
# Shopper Preferences

## Sizes
- Tops/Jackets: Medium

## Style
- Loves earth tones (browns, tans, olive, terracotta, camel, rust, etc.)
- Interested in jackets

## Budget
- Usually under $200

## Materials
- VEGAN LEATHER ONLY — absolutely no animal leather
- (No other material restrictions noted yet)

## Favorite Brands
- None noted yet

## Other Notes
- First visit; preferences collected 2026-04-23

You should see a file (typically something like /preferences.md) containing the size, budget, material, and color preferences the customer mentioned, organized by topic. Claude chose the filename and structure on its own.

Step 5: Return visit, where the agent recalls on its own

This is the moment that matters. Create a brand new session and attach the same memory store. The customer does not repeat any of their preferences, but the agent reads them from memory and tailors its recommendations accordingly.

session_two = client.beta.sessions.create(
agent={"type": "agent", "id": agent.id, "version": agent.version},
environment_id=environment.id,
resources=[memory_resource], # same store, new session
)
run_turn(
session_two.id,
"Hey, I'm back! I need a bag for work. Any recommendations?",
)
[user]  Hey, I'm back! I need a bag for work. Any recommendations?
[agent] Welcome back! Let me check your preferences before making any recommendations!
  [memory] read: /mnt/memory/shopper-preferences
  [memory] bash: ls /mnt/memory/shopper-preferences/
  [memory] read: /mnt/memory/shopper-preferences/preferences.md
[agent] Great news — I already have your preferences on file! Here's what I kept in mind for you:

- 🎨 **Style:** Earth tones (browns, tans, olive, camel, etc.)
- 💰 **Budget:** Under $200
- 🌱 **Materials:** Vegan leather only — no animal leather

With that in mind, here are some work bag recommendations that would suit you perfectly:

---

### 🛍️ Top Picks for a Work Bag

1. **Structured Tote in Camel Vegan Leather** — A polished, professional look in a warm earth tone. Fits a laptop + daily essentials. Great desk-to-commute bag.

2. **Olive Canvas & Vegan Leather Trim Laptop Bag** — A sleek crossbody/shoulder bag with a relaxed but put-together vibe. The canvas keeps it lightweight.

3. **Tan Vegan Leather Satchel** — A classic work satchel with a top handle and shoulder strap. Timeless silhouette, stays under budget.

4. **Terracotta Faux-Leather Tote** — A bold but grounded earth tone that adds personality to a work outfit without being over the top.

---

Do any of these styles appeal to you? I can also ask a few quick questions to narrow it down further:

- **Do you prefer a tote, backpack, crossbody, or briefcase-style?**
- **Do you need to carry a laptop, and if so, what size?**
- **Do you lean more structured/professional or relaxed/casual for work?**

In the output, notice that the agent reads /mnt/memory/shopper-preferences/ before answering, then recommends bags that are vegan leather, in earth tones, and under $200, even though this message mentioned none of those things. The preferences carried across from the first session.

Going further: patterns for production

Seed a store from your existing data

If you already know things about a customer from their account profile or purchase history, you can write them into the store before the first session so the agent starts informed. In a real application you would run this seeding step before any sessions are created; it appears here, after the demo, only so the main learn-then-recall flow above stays focused.

Note: Run this cell before the cleanup cell at the end of the notebook, since store is deleted there.

# Optional: run before the cleanup cell.
seeded = client.beta.memory_stores.memories.create(
store.id,
path="/purchase-history.md",
content=(
"## Recent purchases\n"
"- Canvas tote, olive, $89 (Jan 2026)\n"
"- Wool beanie, rust, $34 (Dec 2025)\n"
),
)
print(f"Seeded {seeded.path}")
Seeded /purchase-history.md

Combine per-customer and shared stores

A session can attach up to eight memory stores, each with its own access level. A common pattern is one read-write store per customer plus a read-only store of brand-wide knowledge that every session shares.

catalog = client.beta.memory_stores.create(
name="Product Catalog Notes",
description="Current promotions, sizing guidance, and stock notes.",
)
session = client.beta.sessions.create(
agent={"type": "agent", "id": agent.id, "version": agent.version},
environment_id=environment.id,
resources=[
{
"type": "memory_store",
"memory_store_id": store.id,
"access": "read_write",
"instructions": "This customer's personal preferences.",
},
{
"type": "memory_store",
"memory_store_id": catalog.id,
"access": "read_only",
"instructions": "Brand-wide product guidance. Consult before recommending items.",
},
],
)
# Remember to clean up the catalog store when you are done:
# client.beta.memory_stores.delete(catalog.id)

Audit and correct

Every write to a memory store is recorded as an immutable version with the session that made it. Use client.beta.memory_stores.memory_versions.list(...) to review history, and client.beta.memory_stores.memories.update(...) to correct a file that the agent got wrong. See the Memory API reference for the full surface.

Clean up

Delete the resources you created while following this guide.

wait_for_idle_status(client, session_one.id)
wait_for_idle_status(client, session_two.id)
client.beta.sessions.archive(session_one.id)
client.beta.sessions.archive(session_two.id)
client.beta.memory_stores.delete(store.id)
client.beta.agents.archive(agent.id)
client.beta.environments.archive(environment.id)

Summary

You built a shopping agent that remembers its customers across visits by:

  1. Creating a memory store for the customer
  2. Attaching it to each session through resources
  3. Letting Claude read and write files under /mnt/memory/ as it learned new preferences
  4. Inspecting those files from your own application through the Memory API

From here you can map your own user IDs to memory store IDs, seed stores from your existing customer data, and layer shared read-only stores on top for brand-wide knowledge.

Other notebooks in this series

Learn more

Was this page helpful?