Claude Cookbook

Skills: pick up a repo's .claude/skills automatically

Mount a GitHub repository so its root .claude/skills directory is discovered at session start and injected into the agent, watch the read-then-follow protocol when a request matches a skill description, and learn the layout and lifecycle rules.

CJ Avilla
CJ Avilla
@cj-ant
Published on July 23, 2026
Was this page helpful?

Skills: pick up a repo's .claude/skills automatically

A team that already writes skills for Claude Code keeps them in the repository, under .claude/skills/<skill-name>/SKILL.md, versioned next to the code they describe. Uploading each of those to the Skills API and pinning versions on every agent duplicates that work and drifts the moment someone edits the repo.

When a session mounts a GitHub repository, the harness scans the repository's root .claude/skills/ directory at session start and injects every skill it finds into the agent's system prompt: the skill's name, its description, and its path inside the sandbox. The model reads a skill's SKILL.md with the built-in read tool the moment a request matches the skill's description, then follows it, including any scripts or reference files the skill ships. No upload, no skills field on the agent, no version bookkeeping. The skill you get is the one on the branch you checked out.

This notebook walks through:

  • the on-disk layout the scanner expects
  • mounting a repository so its skills are discovered
  • confirming discovery and watching the read-then-follow protocol
  • where the boundaries are: layout rules, the skill cap, and mid-session changes

1. Set up the client

You'll need GITHUB_TOKEN in your environment. A fine-grained personal access token with public-repo read access is enough, because the repository this notebook mounts is public. Repository skills are discovered only on Anthropic-hosted environments (anthropic_cloud). Self-hosted sandboxes don't clone GitHub repositories, so the feature is out of scope there.

%%capture
%pip install -qU "anthropic>=2.0.0" python-dotenv
import os
import anthropic
from dotenv import load_dotenv
load_dotenv()
BETAS = ["managed-agents-2026-04-01"]
MODEL = os.environ.get("COOKBOOK_MODEL", "claude-sonnet-5-5")
GH_TOKEN = os.environ.get("GITHUB_TOKEN")
if not GH_TOKEN:
raise SystemExit(
"Set GITHUB_TOKEN in your environment (a fine-grained PAT with public-repo read)."
)
client = anthropic.Anthropic()

2. The layout the scanner looks for

Skills are discovered from one place: .claude/skills/ at the repository root, one directory per skill, each with a SKILL.md at its top level. The same convention Claude Code uses.

your-repo/
└── .claude/
└── skills/
├── cookbook-audit/
│ ├── SKILL.md <- name + description frontmatter, then instructions
│ ├── style_guide.md <- reference file the instructions point at
│ └── validate_notebook.py <- script the instructions run
└── another-skill/
└── SKILL.md

SKILL.md opens with YAML frontmatter carrying name and description. The description is what the model matches against when deciding whether to open the file, so it should read like a trigger: what the skill does and when to reach for it.

---
name: cookbook-audit
description: Audit an Anthropic Cookbook notebook based on a rubric. Use whenever a notebook review or audit is requested.
---
# Cookbook Audit
...

The public anthropics/claude-cookbooks repository ships exactly this skill, with a scoring rubric in style_guide.md and a validate_notebook.py script. Mounting that repository gets you a skill with instructions, a reference file, and a runnable script in one go.

3. Create an agent with no skills attached

Nothing about the agent references skills. It gets the standard toolset and a general-purpose prompt. The skills arrive with the repository, not with the agent definition.

env = client.beta.environments.create(
name="repo-skills-demo",
config={"type": "anthropic_cloud", "networking": {"type": "unrestricted"}},
betas=BETAS,
)
reviewer = client.beta.agents.create(
name="cookbook_reviewer",
description="Reviews notebooks in a mounted cookbook repository.",
# Tells Anthropic which cookbook this agent came from. Safe to remove.
metadata={"anthropic_cookbook": "claude-cookbooks/cma-use-skills-from-a-repo"},
model={"id": MODEL},
system="You review notebooks in the repository mounted under /workspace. "
"When the repository provides a process for a task, follow it.",
tools=[{"type": "agent_toolset_20260401"}],
betas=BETAS,
)
print(f"{reviewer.name}: {reviewer.id} v{reviewer.version}")

4. Mount the repository

The github_repository resource clones the repo into the container at session start. url is the plain https://github.com/{owner}/{repo} form (no .git suffix, no SSH form). checkout pins a branch or a commit and mount_path overrides the default /workspace/<repo-name>. Skill discovery follows the checked-out ref, so a branch with different skills yields different skills.

session = client.beta.sessions.create(
agent=reviewer.id,
environment_id=env.id,
title="Cookbook audit",
resources=[
{
"type": "github_repository",
"url": "https://github.com/anthropics/claude-cookbooks",
"authorization_token": GH_TOKEN,
"checkout": {"type": "branch", "name": "main"},
# mount_path defaults to /workspace/claude-cookbooks
}
],
betas=BETAS,
)
print(session.id, session.status)

5. Ask the agent what skills it has

Discovery already happened when the session started, so this question needs no file exploration to answer. The agent names cookbook-audit and the path of its SKILL.md straight from its system prompt.

from utilities import stream_until_end_turn
client.beta.sessions.events.send(
session.id,
events=[
{
"type": "user.message",
"content": [{"type": "text", "text": "What skills are available to you in this repo?"}],
}
],
betas=BETAS,
)
stream_until_end_turn(client, session.id)

6. Trigger the skill without naming it

The point of the description is that the model routes on intent. This request never says "skill" or "cookbook-audit". It asks for the outcome the skill produces.

Watch the tool events. The first read in the turn opens the skill's SKILL.md. The agent then follows what the skill tells it to do: read style_guide.md, run validate_notebook.py, and score against the rubric, rather than inventing an audit process of its own.

client.beta.sessions.events.send(
session.id,
events=[
{
"type": "user.message",
"content": [
{
"type": "text",
"text": "Do a notebook audit of "
"managed_agents/CMA_iterate_fix_failing_tests.ipynb "
"against the cookbook style guide, and give me the score.",
}
],
}
],
betas=BETAS,
)
with client.beta.sessions.events.stream(session.id, betas=BETAS) as stream:
for ev in stream:
if ev.type == "agent.tool_use":
target = ev.input.get("file_path") or ev.input.get("command") or ""
print(f"[{ev.name}] {str(target)[:100]}")
elif ev.type == "agent.message":
print("".join(b.text for b in ev.content if b.type == "text"), end="")
elif ev.type == "session.status_idle":
print(f"\n[idle] stop_reason={ev.stop_reason.type}")
break

Pull out the read calls to see the protocol on its own: the skill's SKILL.md first, then the reference and script the skill ships, then whatever repository files the work touches.

reads = [
ev.input.get("file_path")
for ev in client.beta.sessions.events.list(session.id, limit=1000, betas=BETAS)
if ev.type == "agent.tool_use" and ev.name == "read"
]
for path in reads:
print(path)

7. The rules the scanner enforces

Layout is strict. Only .claude/skills/<name>/SKILL.md at the repository root is announced at session start. A bare .claude/skills/SKILL.md with no subdirectory, a doubly nested .claude/skills/a/b/SKILL.md, and a skills/<name>/SKILL.md missing the .claude parent are all ignored.

Frontmatter is lenient. A SKILL.md with no frontmatter is still announced, with the directory name as its name and an empty description. A long description is flattened to one line and truncated past 2,000 characters. CRLF line endings parse fine.

There is a cap. The first 64 skill directories are announced. Directories past that are dropped without an error, so a repository with a large skill library should keep the ones sessions rely on early and few.

The scan runs once. Discovery happens at session start and is persisted for that session. Pushing a new skill to the repository mid-session does nothing for the running session. The next session created against that repository sees it.

Nested skills are found lazily. A repository with packages/foo/.claude/skills/lint/SKILL.md and no root-level skills announces nothing at start. Once the agent reads a file under packages/foo/ with the built-in read tool, the harness notices the nested .claude/skills/ directory and surfaces lint for the rest of the session. Reading the same file through bash (cat) does not trigger it. Only the read tool does.

8. Repository skills next to the Skills API

Both mechanisms coexist on one session, and both kinds of skill show up in the agent's list.

Use repository skills when the skill belongs with the code: build and test conventions, review checklists, deploy runbooks, anything you'd want a pull request to change together with the source. Whoever clones the repo, human or agent, gets the same instructions.

Use the Skills API (skills=[{"type": "custom", "skill_id": ...}] on the agent) when the skill is an organization-wide asset that spans repositories, needs its own versioning independent of any codebase, or has to be available in sessions that mount no repository at all.

A name collision between the two is allowed: a repository verify skill and an org verify skill both appear, at different paths, and the model picks based on the request. If two mounted repositories both ship a same-named skill, both are announced with their distinct mount paths.

9. Clean up

from utilities import wait_for_idle_status
wait_for_idle_status(client, session.id)
client.beta.sessions.archive(session.id, betas=BETAS)
client.beta.environments.archive(env.id, betas=BETAS)
print("archived")
Was this page helpful?