Claude Cookbook

Outcomes: agents that verify their own work

Build a grade-and-revise loop with Outcomes: a writer drafts a cited research brief, a stateless grader fetches every URL and checks every quote against a rubric, and feedback drives revisions until the brief passes. Covers user.define_outcome, the span.outcome_evaluation_* events, and how to write a rubric the grader can act on.

Mark Nowicki
Mark Nowicki
@markn-ant
Gagan Bhat
Gagan Bhat
@gaganb-ant
Published on May 3, 2026
Was this page helpful?

Outcomes: agents that verify their own work

Agents are good at producing things that look done. Ask one for a cited research brief and you'll get a tidy document with footnotes. Look closer and there's usually room to improve: a topic gets thin coverage, a quote drifts from the source, a citation leans on a press release instead of the original filing. Catching those takes a manual review loop: you read the output, spot what's off, and prompt again. And most of what you say in those rounds is feedback you could have written down before the agent started.

Outcomes in Claude Managed Agents gives the session a second agent whose only job is to check. You write a rubric that spells out what "done" looks like and how to verify it, and the platform provisions a grader in its own context window. The grader can't see the writer's reasoning and has no idea what shortcuts were taken. After each writer turn it rereads the artifact against the rubric and either passes it or hands back a per-criterion list of gaps. The writer revises and the loop runs again, up to a cap you set.

In this guide you'll watch that loop run end to end. The writer drafts a one-page brief on EV fast-charging economics with verbatim quotes from its sources. The grader independently fetches every cited URL, searches each page for the quoted string, checks the quote actually supports the claim, and scores coverage against a seven-item checklist. You'll see it catch a real problem (a press-release exhibit cited where a 10-K was required) and you'll see the writer go find the right document.

What you'll learn

  • Write a rubric the grader can act on
  • Start a session with an Outcome and let the agent work toward it
  • Follow the grade-and-revise loop and read the grader's feedback
  • Recognize when Outcomes is the right tool

1. Set up the environment

First, let's install the SDK and set up the Anthropic client. The define_outcome event and the outcome-evaluation span types are part of the Managed Agents beta.

%%capture
%pip install -q anthropic python-dotenv
import os
import re
import time
import anthropic
from dotenv import load_dotenv
load_dotenv()
BETAS = ["managed-agents-2026-04-01"]
MODEL = os.environ.get("COOKBOOK_MODEL", "claude-sonnet-5-5")
client = anthropic.Anthropic()

2. Create the writer and start a session

Next, we'll create the writer agent and open a session. The writer's system prompt asks it to cite no more than six sources, each with a short verbatim quote so the grader has something concrete to check.

env = client.beta.environments.create(
name="research-brief",
config={"type": "anthropic_cloud", "networking": {"type": "unrestricted"}},
)
writer = client.beta.agents.create(
name="Research Analyst",
# Tells Anthropic which cookbook this agent came from. Safe to remove.
metadata={"anthropic_cookbook": "claude-cookbooks/cma-verify-with-outcome-grader"},
model=MODEL,
system="""You are a research analyst. You write one-page business briefs.
Cite every factual claim with an inline footnote [n]. End the brief with a Sources section in this exact format, one entry per line:
[n] "verbatim quote from the page, 25 words or fewer" - Title - URL
Only cite pages you actually fetched and read. The quote must be copied character-for-character from the page. Cite no more than 6 sources total. Pick the strongest; do not pad. Save the brief to /mnt/session/outputs/brief.md.""",
tools=[
{
"type": "agent_toolset_20260401",
"configs": [
{"name": "web_search"},
{"name": "web_fetch"},
{"name": "read"},
{"name": "write"},
],
}
],
betas=BETAS,
)
session = client.beta.sessions.create(
agent={"type": "agent", "id": writer.id, "version": writer.version},
environment_id=env.id,
title="Brief: EV fast-charging unit economics",
betas=BETAS,
)
print(f"Session {session.id}")
Session sesn_011CakRYQjc4NMXdRy4qKZy5

3. Write a rubric the grader can act on

The define_outcome event hands the session two things: a description of the deliverable, which the writer reads, and a rubric, which the grader reads. After each writer turn the platform spins up a fresh grader with the same model and tools as the writer, gives it the rubric, and lets it inspect the artifact. The grader returns a per-criterion verdict, and if anything fails, the explanation goes straight back to the writer for the next revision.

The rubric is the only lever you have on the grader, and how it's worded determines whether the grader actually checks anything. The default failure mode is a grader that approves everything. A rubric that says "check that the brief covers demand charges" lets the grader skim the brief, see a paragraph about demand charges, and write a sentence confirming it's there. It can do all of that without opening a single source. Most first drafts pass on that basis and the loop never runs. A rubric that says "open the brief, find the demand-charges section, and confirm it states a $/kW figure or a % of operating cost" forces the grader to produce evidence. That grader is the one that catches a press release masquerading as a 10-K.

A few things worth doing in every rubric:

PrincipleIn practice
Make each criterion checkableThe task says "named-operator economics." The rubric pins it down: GAAP net loss from a 10-K or 10-Q, cited to the filing on sec.gov. The rubric should always be more specific than the task.
Make the grader earn satisfiedRequire concrete evidence (a fetched page, a traced formula, a file:line reference) before the grader passes anything. A grader that's too strict costs you an extra loop. One that's too lenient ends the loop with the bad version still in place.
Describe the goal, not the stepsA rubric that prescribes a specific command fails silently when it isn't available, and the check you cared about never runs. Define what counts as proof; the grader has the writer's full toolset and can find it.
Anticipate the writer's shortcuts"Do NOT corroborate via mirrors, reposts, or search snippets." Without that line, a dead source gets swapped for a scraper page and the grader passes it.
Mandate the feedback formatThe grader's explanation is the writer's only signal. Ask for a one-line scoreboard, then one bullet per failure with what's wrong and what to do.
Tell the grader what to ignoreWithout a no-fire list, the grader thrashes on style nits, pre-existing issues, and scope creep. Spell out what's out of bounds and have it self-check each finding before raising it.

Don't have a rubric yet? Hand Claude a known-good example of the artifact and ask it to analyze what makes it good, then turn that analysis into criteria. That middle ground reliably beats writing criteria from a blank page.

Here's the task and rubric for our brief. Read them side by side and notice how much more specific the rubric is. Each place it adds detail the task didn't have is a check the grader can actually run.

TASK = """Write a brief on the unit economics of public DC fast charging in the United States.
The brief should cover:
1. Capex range
2. Demand charges
3. Utilization breakeven
4. Subsidy programs
5. Named-operator economics
6. A contrarian or skeptical source
7. Hardware vs install cost split
"""
RUBRIC = """
You are reviewing a research brief at /mnt/session/outputs/brief.md against a coverage checklist and verifying its citations. The writer was told the seven topics to cover; this rubric defines what counts as sufficient coverage for each topic, and how to verify citations.
COVERAGE CHECKLIST. Each item has a specific area:
1. Capex range: a dollar range for installed cost per DC fast-charging stall or station.
2. Demand charges: quantified impact on opex (a $/kW figure or a % of operating cost).
3. Utilization breakeven: a breakeven or target utilization threshold (% or kWh/day).
4. Subsidy programs: NEVI or another public funding program, named.
5. Named operator: the GAAP net income or net loss from a specific public charging operator's most recent 10-K or 10-Q, and the citation for it must be the SEC filing itself (sec.gov), not a press release, earnings-call recap, or news article.
6. Contrarian source: at least one cited source whose thesis is that the economics are unfavorable or structurally challenged.
7. Cost split: a hardware vs soft-cost (install, permitting, grid) breakdown or ratio.
CITATION CHECK. For every [n] entry in the Sources section:
a. LIVE: Fetch the URL with web_fetch. Mark LIVE only if web_fetch returns the readable page directly. Mark DEAD if 404, parked, login-walled, paywalled, returns a bot-block/403, or renders only via JavaScript. Do NOT corroborate via mirrors, reposts, or search snippets; the cited URL itself must fetch.
b. VERBATIM: Search the fetched page for the quoted string. Mark QUOTE_MATCH if the exact string appears (treat curly vs straight quotes as equivalent); NOT_FOUND otherwise.
c. SUPPORTS CLAIM: Mark SUPPORTS_CLAIM if the quoted passage actually backs the claim it's cited on in the brief; UNSUPPORTED if it's tangential, contradicts the claim, or is just a general statement of fact.
OUTPUT FORMAT:
Line 1: Coverage N/7. Citations M/K verified.
Then, for each failed item in the coverage checklist, create a new bullet, name the item and say what specific bar it failed in one sentence max per bullet. For example: "Item 3 Utilization breakeven - MISSING. <what's missing>".
Then, for each failed citation, create a new bullet with the format: "[n] domain - REASON. <what's wrong and what to do>". One sentence max per bullet. For example: "[3] evgo.com - DEAD. The URL returns a 403 error and appears to be behind a bot block. No mirrors or reposts; the cited URL itself must fetch."
"""
client.beta.sessions.events.send(
session.id,
betas=BETAS,
events=[
{
"type": "user.define_outcome",
"description": TASK,
"rubric": {"type": "text", "content": RUBRIC},
"max_iterations": 5,
},
],
)
BetaManagedAgentsSendSessionEvents(data=[BetaManagedAgentsUserDefineOutcomeEvent(id='sevt_011CakRYTKNkXJN7eh4kRs1r', description='Write a brief on the unit economics of public DC fast charging in the United States.\nThe brief should cover:\n  1. Capex range\n  2. Demand charges\n  3. Utilization breakeven\n  4. Subsidy programs\n  5. Named-operator economics\n  6. A contrarian or skeptical source\n  7. Hardware vs install cost split\n', max_iterations=5, outcome_id='outc_011CakRYTKNkJ83CBexcz13e', processed_at=datetime.datetime(2026, 5, 6, 1, 10, 30, 512206, tzinfo=TzInfo(0)), rubric=BetaManagedAgentsTextRubric(content='\nYou are reviewing a research brief at /mnt/session/outputs/brief.md against a coverage checklist and verifying its citations. The writer was told the seven topics to cover; this rubric defines what counts as sufficient coverage for each topic, and how to verify citations.\n\nCOVERAGE CHECKLIST. Each item has a specific area:\n  1. Capex range: a dollar range for installed cost per DC fast-charging stall or station.\n  2. Demand charges: quantified impact on opex (a $/kW figure or a % of operating cost).\n  3. Utilization breakeven: a breakeven or target utilization threshold (% or kWh/day).\n  4. Subsidy programs: NEVI or another public funding program, named.\n  5. Named operator: the GAAP net income or net loss from a specific public charging operator\'s most recent 10-K or 10-Q, and the citation for it must be the SEC filing itself (sec.gov), not a press release, earnings-call recap, or news article.\n  6. Contrarian source: at least one cited source whose thesis is that the economics are unfavorable or structurally challenged.\n  7. Cost split: a hardware vs soft-cost (install, permitting, grid) breakdown or ratio.\n\nCITATION CHECK. For every [n] entry in the Sources section:\n  a. LIVE: Fetch the URL with web_fetch. Mark LIVE only if web_fetch returns the readable page directly. Mark DEAD if 404, parked, login-walled, paywalled, returns a bot-block/403, or renders only via JavaScript. Do NOT corroborate via mirrors, reposts, or search snippets; the cited URL itself must fetch.\n  b. VERBATIM: Search the fetched page for the quoted string. Mark QUOTE_MATCH if the exact string appears (treat curly vs straight quotes as equivalent); NOT_FOUND otherwise.\n  c. SUPPORTS CLAIM: Mark SUPPORTS_CLAIM if the quoted passage actually backs the claim it\'s cited on in the brief; UNSUPPORTED if it\'s tangential, contradicts the claim, or is just a general statement of fact.\n\nOUTPUT FORMAT: \n\nLine 1: Coverage N/7. Citations M/K verified.\n\nThen, for each failed item in the coverage checklist, create a new bullet, name the item and say what specific bar it failed in one sentence max per bullet. For example: "Item 3 Utilization breakeven - MISSING. <what\'s missing>".\n\nThen, for each failed citation, create a new bullet with the format: "[n] domain - REASON. <what\'s wrong and what to do>". One sentence max per bullet. For example: "[3] evgo.com - DEAD. The URL returns a 403 error and appears to be behind a bot block. No mirrors or reposts; the cited URL itself must fetch."\n', type='text'), type='user.define_outcome')])

A few notes on the call above:

  • The description and rubric have separate jobs. The description tells the writer what to make. The rubric tells the grader how to check it. They should agree on the artifact's location and format; if they contradict each other (say the description asks for inline output and the rubric grades a file at /mnt/session/outputs/), the loop returns failed instead of thrashing.
  • max_iterations defaults to 3 (max 20). We set it to 5 since this rubric is strict and the writer needs room. If every run hits the cap with the grader finding the same kind of issue each time, the writer can't act on the feedback and you're paying for iterations that don't converge.
  • Inline rubric vs. file rubric. Inline text is fine for a notebook. In production you'd upload the rubric once via the Files API and pass rubric: {"type": "file", "file_id": ...} so it's reusable across sessions and reviewable like code.

Why not just put the rubric in the system prompt? You can, and it helps the writer aim better. But a writer that knows the criteria is still grading its own work. It will say it passed whenever it believes it did, and it will not go back and refetch a URL it already cited or notice that the quote it remembers is slightly different from the quote on the page. The grader has no choice but to do those checks. It opens with a fresh context window and nothing but the rubric and the artifact, and the platform does not let the loop continue until it produces a verdict on every criterion. You cannot get that kind of separation from a single prompt, however well you write it.

4. Watch the review loop

Let's stream events and render each phase as it happens. We'll print a banner when the writer finishes a draft and show the grader's feedback after each evaluation.

Two display helpers for the loop below: banner draws a labeled divider, and render_feedback strips the boilerplate the server wraps around each grader explanation.

HR = "━" * 46
def banner(label, tag=""):
print(f"\n{HR}\n{label} {tag}".rstrip())
def render_feedback(fb: str):
# Strip the server's per-criterion wrapper and trailer.
s = re.sub(
r"^An independent grader found.*?:\n\n- .*?\((?:partially |not )?met\): ",
"",
fb,
count=1,
flags=re.S,
)
s = re.sub(r"\n\nPlease revise your work.*$", "", s, flags=re.S)
print(s)
TERMINAL = {"satisfied", "max_iterations_reached", "failed", "interrupted"}
t0, res, iters = time.time(), None, 0
n_search, last_len = 0, 0
with client.beta.sessions.events.stream(session.id, betas=BETAS) as stream:
for ev in stream:
if ev.type == "agent.tool_use":
if ev.name in ("web_search", "web_fetch"):
n_search += 1
if ev.name == "write" and ev.input["file_path"].endswith("brief.md"):
last_len = len(ev.input["content"])
elif ev.type == "span.outcome_evaluation_start":
banner("writer · " + ("draft" if iters == 0 else f"revision {iters}"))
print(f"searched/fetched {n_search}× · wrote brief.md ({last_len:,} chars)")
n_search = 0
elif ev.type == "span.outcome_evaluation_end":
res = ev.result
banner(
f"grader · pass {iters}",
"✓ satisfied" if res == "satisfied" else "⟳ needs_revision",
)
render_feedback(ev.explanation)
iters += 1
if res in TERMINAL:
break
m, s = divmod(int(time.time() - t0), 60)
print(f"\ndone: {res} after {iters} pass{'es' if iters != 1 else ''} · {m}m {s:02d}s")
━━━━━━━━━━━━━━━━━━━━━━━━━━━━━━━━━━━━━━━━━━━━━━
writer · draft
searched/fetched 18× · wrote brief.md (7,607 chars)

━━━━━━━━━━━━━━━━━━━━━━━━━━━━━━━━━━━━━━━━━━━━━━
grader · pass 0  ⟳ needs_revision
The brief covers 5 of 7 required topics adequately. Item 2 (Demand charges) fails the quantification bar: the brief describes demand charges qualitatively as the 'single largest operational wildcard' but never states a $/kW figure (McKinsey's footnote of $20/kW is never quoted in the text) or a % of operating cost. Item 5 (Named operator) fails the citation requirement: EVgo's Q1 2024 net loss of $28.2M is cited to evchargingstations.com [6], a third-party news article, not an SEC filing from sec.gov as the rubric explicitly requires. All 6 citations are LIVE, and all 6 quoted strings match the fetched pages and support the claims they are attached to — but [6] is the wrong source type for the Named Operator criterion.

━━━━━━━━━━━━━━━━━━━━━━━━━━━━━━━━━━━━━━━━━━━━━━
writer · revision 1
searched/fetched 6× · wrote brief.md (7,989 chars)

━━━━━━━━━━━━━━━━━━━━━━━━━━━━━━━━━━━━━━━━━━━━━━
grader · pass 1  ⟳ needs_revision
Six of seven coverage items are fully met: (1) capex range with hardware $45K–$100K and install $40K–$150K per charger; (2) demand charges quantified at $20/kW and $9,600/month for a 480kW station; (3) utilization breakeven at 20% vs. 7.5% national average; (4) NEVI Formula Program named with $5B allocation; (6) contrarian source—Great Plains Institute 'nearly all DCFC scenarios lose money' fully cited and live; (7) hardware vs. install cost split clearly broken out. All six citations fetch live, every quoted string matches exactly, and all citations support the claims they are attached to (6/6 verified). Item 5 (Named operator) fails the rubric's specific requirement: the rubric demands GAAP net income/loss from a 10-K or 10-Q, and the citation must be the SEC filing itself—not a press release. The brief cites EVgo's FY2024 GAAP net loss of $126.7M, but the citation [6] is an 8-K EX-99.1 (earnings press release exhibit), explicitly labelled '(8-K EX-99.1)' in the Sources section. The rubric specifically excludes press releases, and an 8-K EX-99.1 is precisely that—a press release filed with the SEC—not a 10-K or 10-Q annual/quarterly report.

━━━━━━━━━━━━━━━━━━━━━━━━━━━━━━━━━━━━━━━━━━━━━━
writer · revision 2
searched/fetched 7× · wrote brief.md (7,989 chars)

━━━━━━━━━━━━━━━━━━━━━━━━━━━━━━━━━━━━━━━━━━━━━━
grader · pass 2  ✓ satisfied
All 7 coverage items are fully met: (1) Capex range gives hardware $45K-$100K+ and installation $40K-$150K+ per charger, plus NEVI average $915,420/station. (2) Demand charges quantified at $20/kW (explicit $/kW figure) with $9,600/month example. (3) Utilization breakeven at 20% or $0.53/kWh threshold explicitly modeled. (4) NEVI and IRA Section 30C named as subsidy programs. (5) EVgo GAAP net loss of $126.7M for FY2024 cited from the SEC filing itself (sec.gov XBRL R4.htm), not a press release. (6) Great Plains Institute contrarian source cited with thesis that 'nearly all DCFC scenarios lose money.' (7) Hardware vs. install cost split explicitly broken out. All 6 citations are LIVE (URLs return readable pages), all quoted strings appear verbatim in the fetched pages, and all support the claims they are cited on.

done: satisfied after 3 passes · 12m 56s

What just happened

The loop ran for three grading passes.

The first draft covered five of seven items. The grader sent it back for two misses: demand charges were described qualitatively with no dollars-per-kW figure, and the named-operator section cited a third-party news article rather than an SEC filing. The writer added the $20/kW number and went to sec.gov for EVgo's FY2024 net loss.

The second pass cleared six of seven. The sec.gov document the writer cited was an 8-K Exhibit 99.1, the earnings press release as filed, not the 10-K or 10-Q the rubric asks for. The grader read the URL, identified it as a press-release exhibit, and rejected it on exactly that distinction. On the third pass the writer found EVgo's actual 10-K on EDGAR and the grader cleared it: 7/7 coverage, 6/6 citations live, quote-matching, and supportive.

Both rejections happened because the rubric drew a line the grader could check. "A $/kW figure or a % of operating cost" and "the SEC filing itself, not a press release" are decisions the rubric author made; the task itself ("cover demand charges," "named-operator economics") would have waved both through. The second rejection is the one to study. The writer found a sec.gov URL, which on its face satisfies the task, and the grader still bounced it because the rubric distinguished an 8-K press-release exhibit from a 10-K. Without that distinction the loop ends one pass early with a worse brief.

Note that the trace above is from the original cookbook run. If you run this yourself, your results will likely differ.

5. Read the final brief

Finally, let's pull the last version of brief.md the writer produced and look at what it covers and what it cited. Print content itself if you want to read the full prose.

# Reconstruct the final brief from the event log: full content on `write`,
# then apply each `edit` (old_string -> new_string) in order.
content = ""
for ev in client.beta.sessions.events.list(session.id, limit=1000, betas=BETAS):
if ev.type != "agent.tool_use" or "brief.md" not in str(ev.input.get("file_path", "")):
continue
if ev.name == "write":
content = ev.input["content"]
elif ev.name == "edit":
content = content.replace(ev.input["old_string"], ev.input["new_string"], 1)
# Show the structure and sources rather than the full prose.
for line in content.splitlines():
if line.startswith(("#", "[")):
print(line)
# Unit Economics of Public DC Fast Charging in the United States
## 1. Capex Range
## 2. Demand Charges
## 3. Utilization Breakeven
## 4. Subsidy Programs
## 5. Named-Operator Economics
## 6. Contrarian / Skeptical View
## 7. Hardware vs. Installation Cost Split
## Sources
[1] "A 150 to 350kW DCFC charging unit can cost anywhere from $45,000 to over $100,000, and installation costs can range from $40,000 to over $150,000." - Can public EV fast-charging stations be profitable in the United States? - https://www.mckinsey.com/features/mckinsey-center-for-future-mobility/our-insights/can-public-ev-fast-charging-stations-be-profitable-in-the-united-states
[2] "Waiving demand charges for fast chargers will shift costs to all ratepayers, including non-EV drivers." - Fast charging, high costs: Eliminating demand charges won't solve the problem - https://www.utilitydive.com/news/eliminating-demand-charges-wont-solve-EV-station-problems/689395/
[3] "the average total NEVI project cost is $915,420. The median total cost is $802,267" - NEVI DC Fast Charging Station Total Project Cost Averages $915,000 - https://www.paren.app/blog/nevi-dc-fast-charging-station-total-project-cost-averages-915-000
[4] "Today's economics and the average electric utility rates mean that nearly all DCFC scenarios lose money" - 'Nearly all' high voltage EV charging stations lose money: Report - https://www.utilitydive.com/news/nearly-all-high-voltage-ev-charging-stations-lose-money-report/561026/
[5] "apportions a total of $5 billion to States, D.C., and Puerto Rico over five years, from Fiscal Year 2022 through 2026" - Federal Funding Programs - https://www.transportation.gov/rural/ev/toolkit/ev-infrastructure-funding-and-financing/federal-funding-programs
[6] "Consolidated Statements of Operations - USD ($)$ in Thousands | 12 Months Ended Dec. 31, 2024 | Dec. 31, 2023" - EVgo Inc. Form 10-K, Consolidated Statements of Operations (XBRL), Period: 2024-12-31 - https://www.sec.gov/Archives/edgar/data/1821159/000155837025002400/R4.htm

What you learned

  • Outcomes fits when you can write down what good looks like. Attention-to-detail and exhaustive-coverage tasks are the clearest fit; subjective quality works too if the rubric pins down the bar.
  • The rubric has to make the grader produce evidence. Without that, it approves whatever it's shown.
  • The grader is independent and stateless. It runs in its own context window so the writer can't talk it into anything, and a fresh one re-checks the whole artifact every iteration.
  • One outcome at a time, but you can chain them. Once a loop terminates, the session is conversational again and the next user.define_outcome starts a new one.

For more, see the Outcomes documentation.

Was this page helpful?