Claude Cookbook

Multiagent: watch a curriculum team work in real time

Stream a coordinator and its subagents live with per-thread event deltas, seed the session with initial_events, set model effort per agent, and update agents without the version round trip.

CJ Avilla
CJ Avilla
@cj-ant
Published on July 15, 2026
Was this page helpful?

Multiagent: watch a curriculum team work in real time

A coordinator that delegates to subagents has an observability gap. The session-level stream previews the primary thread's text as the model generates it, but a subagent's output only becomes visible after its whole turn is buffered. If the researcher runs for two minutes, you watch nothing for two minutes.

This notebook closes that gap, using four Managed Agents API features together:

  • Per-thread delta streaming. Each session thread's stream accepts the same event_deltas parameter as the session-level stream, so a subagent's text previews live on its own stream.
  • Initial events on session create. sessions.create accepts initial_events, so a session starts working in the same call that creates it.
  • Effort on the agent's model. model.effort sets how hard Claude works on each inference call, per agent. In a team, that's a per-role cost lever.
  • Optional version on agent update. agents.update treats the current version as an optional concurrency key rather than a required one.

The team you'll build plans a one-week 7th-grade science unit: a coordinator delegates to a standards researcher (web search, high effort) and a lesson writer (no web access), then assembles the unit plan. If the multiagent coordinator pattern is new to you, start with CMA_coordinate_specialist_team.ipynb. This notebook builds on those shapes.

1. Set up the client

These features ride the standard managed-agents-2026-04-01 beta header. The SDK calls in this notebook (initial_events on sessions.create, event_deltas on thread streams, model.effort) need anthropic>=0.118.0.

%%capture
%pip install -qU "anthropic>=2.0.0" python-dotenv
import os
import anthropic
from dotenv import load_dotenv
load_dotenv()
BETAS = ["managed-agents-2026-04-01"]
MODEL = os.environ.get("COOKBOOK_MODEL", "claude-sonnet-5-5")
client = anthropic.Anthropic()

2. Create the two specialists

The researcher gets web search and a high effort level, because standards alignment is judgment-heavy work: it has to weigh which performance expectations actually fit the unit rather than list everything it finds. effort goes inside the model object and accepts low, medium, high, xhigh, or max (as a bare string or {"type": "high"}). Not every model accepts every level, and an invalid combination is rejected at create time.

Effort is also the team's main cost lever: higher levels let Claude spend more tokens per inference call, lower levels cap that spend. Because it's set per agent, you buy depth only for the roles that need it. In a larger team, a formatting or triage role could drop to low without touching the researcher's budget.

Set effort on the agent, not per session: an effort level inside a per-session model override isn't applied.

The web tools' configuration also accepts allowed- and blocked-domain lists, so a production deployment can fence this researcher to the standards sites it should trust. See Configuring the toolset for the config shape.

RESEARCHER_SYSTEM = """You research US middle school science standards.
Given a unit topic and grade level, use web search to find:
- The two or three NGSS performance expectations the unit should target
- What students are expected to already know, and where the topic leads next
- Two or three documented student misconceptions for the topic
Return via send_to_parent:
{"standards": [...], "prior_knowledge": ..., "leads_to": ...,
"misconceptions": [...], "sources": [...]}"""
standards_researcher = client.beta.agents.create(
name="standards_researcher",
description="Finds the NGSS standards and documented misconceptions for a science topic.",
# Tells Anthropic which cookbook this agent came from. Safe to remove.
metadata={"anthropic_cookbook": "claude-cookbooks/cma-watch-subagents-live"},
model={"id": MODEL, "effort": "high"},
system=RESEARCHER_SYSTEM,
tools=[
{
"type": "agent_toolset_20260401",
"configs": [{"name": "web_search"}, {"name": "web_fetch"}],
}
],
betas=BETAS,
)

The lesson writer works only from what the coordinator hands it. Disabling the web tools keeps its lessons grounded in the researcher's vetted findings instead of whatever a fresh search returns.

WRITER_SYSTEM = """You write middle school lesson plans.
You will be given a topic, grade level, target standards, and known misconceptions.
Draft five 45-minute lessons, one per day. For each day give:
- Objective (tied to a target standard)
- Warm-up (5 min)
- Main activity (30 min)
- Exit ticket (one question that probes a misconception where possible)
Return via send_to_parent: {"days": [{"day": 1, "objective": ..., "warm_up": ...,
"main_activity": ..., "exit_ticket": ...}, ...]}"""
lesson_writer = client.beta.agents.create(
name="lesson_writer",
description="Drafts a day-by-day lesson sequence from standards and misconceptions.",
# Tells Anthropic which cookbook this agent came from. Safe to remove.
metadata={"anthropic_cookbook": "claude-cookbooks/cma-watch-subagents-live"},
model={"id": MODEL},
system=WRITER_SYSTEM,
tools=[
{
"type": "agent_toolset_20260401",
"configs": [
{"name": "web_search", "enabled": False},
{"name": "web_fetch", "enabled": False},
],
}
],
betas=BETAS,
)

The create response echoes the resolved model configuration, including fields you omitted. The researcher shows the high you set, and the writer shows the model's default effort. If effort comes back None, your organization's beta header doesn't carry the feature yet: the field is dropped, not rejected, so this echo is the place to catch it.

for agent in (standards_researcher, lesson_writer):
effort = getattr(agent.model, "effort", None)
print(f"{agent.name}: {agent.id} v{agent.version} effort={effort and effort.type}")

3. Create the coordinator

The coordinator carries the multiagent roster. The spawn and delegation tools are injected from the roster automatically, and the roster pins each child to the version that's current right now. That pinning matters later, when you update the researcher.

COORDINATOR_SYSTEM = """You plan one-week teaching units.
Given a topic and grade level:
1. Send the topic and grade to standards_researcher.
2. When the researcher reports back, send the topic, grade, target standards, and
misconceptions to lesson_writer.
3. Write /mnt/session/outputs/unit_plan.md with sections: Overview, Standards alignment,
Day-by-day plan (from the writer), Misconceptions to watch for, Materials.
Keep it under three pages. To revise the plan, rewrite the whole file with the write
tool rather than patching it with edit. While a subagent is working, wait silently: no
status commentary until its report arrives."""
coordinator = client.beta.agents.create(
name="unit_planner",
description="Plans one-week teaching units by delegating research and drafting.",
# Tells Anthropic which cookbook this agent came from. Safe to remove.
metadata={"anthropic_cookbook": "claude-cookbooks/cma-watch-subagents-live"},
model={"id": MODEL},
system=COORDINATOR_SYSTEM,
tools=[{"type": "agent_toolset_20260401"}],
multiagent={
"type": "coordinator",
"agents": [standards_researcher.id, lesson_writer.id],
},
betas=BETAS,
)
print(f"{coordinator.name}: {coordinator.id} v{coordinator.version}")

4. Start the session with its first message inline

Without initial_events, starting a session takes two calls: create it, then post a user.message. Seeding the first message at create time collapses that into one. The array accepts up to 50 user.message and user.define_outcome events, processed in order, and validation is all-or-nothing: if any event fails, no session is created. A non-empty list starts the agent loop in the same call, so the session comes back already moving toward running.

If you want the unit plan graded against a rubric, add a single user.define_outcome event here (it must include a rubric, and only one is allowed per create). CMA_verify_with_outcome_grader.ipynb covers that loop.

import time
env = client.beta.environments.create(
name="curriculum-studio",
config={"type": "anthropic_cloud", "networking": {"type": "unrestricted"}},
betas=BETAS,
)
session = client.beta.sessions.create(
agent=coordinator.id,
environment_id=env.id,
title="Unit plan: water cycle, grade 7",
initial_events=[
{
"type": "user.message",
"content": [
{
"type": "text",
"text": "Plan a one-week unit on the water cycle for 7th grade science. "
"Classes are 45 minutes. Write the plan to /mnt/session/outputs/unit_plan.md.",
}
],
}
],
betas=BETAS,
)
deadline = time.monotonic() + 60
while session.status == "idle" and time.monotonic() < deadline:
time.sleep(1)
session = client.beta.sessions.retrieve(session.id, betas=BETAS)
print(f"{session.id}: {session.status}")
if session.status == "idle":
events = client.beta.sessions.events.list(session.id, limit=1, betas=BETAS)
if next(iter(events), None) is None:
raise RuntimeError(
"The session has no events: your organization's beta header does not carry "
"initial_events yet. The field is dropped at the gateway, not rejected."
)
raise RuntimeError(
"The seeded message is in the event log but the session is still idle after 60s. "
"Re-run this cell to keep waiting."
)

5. Watch the whole team live

Previews are thread-scoped by design. A connection previews only the thread it reads: the session-level stream previews the primary thread, and a child's previews appear only on that child's own stream at GET /v1/sessions/{session_id}/threads/{thread_id}/stream. So the pattern is one stream per thread: read the session-level stream for the coordinator, and every time a session.thread_created event announces a child (it carries session_thread_id and agent_name), attach a watcher to that thread's stream in a background thread.

Two rules shape the code:

  • The preview is a scratch buffer, the buffered event is the record. Deltas are best-effort and may stop under load. The buffered agent.message that follows carries the complete content. The SDK's accumulate_managed_agents_event helper folds event_start, event_delta, and the buffered event into one snapshot, replacing the preview when the record arrives. Run one accumulator per stream connection.
  • No replay. A connection opened after a model request started receives no deltas for that in-flight request, and a reconnect never replays missed deltas. Attaching the watcher as soon as session.thread_created arrives catches the child's work from its first response onward.

Each watcher exits on session.thread_status_idle, the event emitted when the child's turn finishes.

import threading
from anthropic.lib.sessions import accumulate_managed_agents_event
print_lock = threading.Lock()
current_speaker = None
reconciliations = []
def say(speaker, text):
"""Print streamed text, labeling it whenever the speaker changes."""
global current_speaker
with print_lock:
if speaker != current_speaker:
print(f"\n\n=== {speaker} ===")
current_speaker = speaker
print(text, end="", flush=True)
def text_of(event):
if event is None:
return ""
return "".join(block.text for block in event.content if block.type == "text")
def fold_preview(snapshot, ev, speaker):
"""Fold one preview event into the speaker's snapshot and return the new snapshot.
Prints delta text as it arrives. When the buffered record lands, logs a
reconciliation row comparing it against the accumulated preview. The id
check guards the case where every delta for a message was shed: the
snapshot then still holds the previous message, not a preview of this one.
"""
if ev.type == "event_delta":
say(speaker, ev.delta.content.text)
elif ev.type == "agent.message":
preview = text_of(snapshot) if snapshot and snapshot.id == ev.id else ""
final = text_of(ev)
reconciliations.append((speaker, len(preview), len(final), final.startswith(preview)))
return accumulate_managed_agents_event(snapshot, ev)
def watch_child(thread_id, agent_name):
"""Stream one child thread, previewing its text as the model generates it."""
snapshot = None
with client.beta.sessions.threads.events.stream(
thread_id,
session_id=session.id,
event_deltas=["agent.message"],
betas=BETAS,
) as thread_stream:
for ev in thread_stream:
if ev.type in ("event_start", "event_delta", "agent.message"):
snapshot = fold_preview(snapshot, ev, agent_name)
elif ev.type == "agent.tool_use":
detail = ev.input.get("query", "") if ev.name == "web_search" else ""
say(agent_name, f"\n[{ev.name}] {detail}")
elif ev.type in ("session.thread_status_idle", "session.thread_status_terminated"):
break

The main loop feeds the same fold_preview for the coordinator's text, plus the coordination events that only appear on the primary thread: session.thread_created when a child spawns, agent.thread_message_sent when the coordinator hands off a task, and agent.thread_message_received when a child reports back. A tool call cross-posted from a child thread carries session_thread_id, so the loop skips those: the child's own watcher shows them.

The loop ends on any session.status_idle, printing the stop reason when it isn't end_turn: a session waiting on a tool confirmation or out of retries should end the cell, not hang it. Both loops also break on the terminated status events, so an unrecoverable session error ends the cell instead of leaving the stream open.

watchers = []
snapshot = None
with client.beta.sessions.events.stream(
session.id, event_deltas=["agent.message"], betas=BETAS
) as stream:
for ev in stream:
if ev.type in ("event_start", "event_delta", "agent.message"):
snapshot = fold_preview(snapshot, ev, "unit_planner")
elif ev.type == "session.thread_created":
say("unit_planner", f"\n[spawned {ev.agent_name}]")
watcher = threading.Thread(
target=watch_child,
args=(ev.session_thread_id, ev.agent_name),
daemon=True,
)
watcher.start()
watchers.append(watcher)
elif ev.type == "agent.thread_message_sent":
say("unit_planner", f"\n[task sent to {ev.to_agent_name}]")
elif ev.type == "agent.thread_message_received":
say("unit_planner", f"\n[{ev.from_agent_name} reported back]")
elif ev.type == "agent.tool_use" and not ev.session_thread_id:
# session_thread_id marks a call cross-posted from a child thread;
# that child's watcher already shows it
say("unit_planner", f"\n[{ev.name}]")
elif ev.type == "session.status_terminated":
break
elif ev.type == "session.status_idle":
if ev.stop_reason.type != "end_turn":
say("unit_planner", f"\n[idle without end_turn: {ev.stop_reason.type}]")
break
for watcher in watchers:
watcher.join(timeout=60)
if any(watcher.is_alive() for watcher in watchers):
print("\n[a child stream is still open after the join timeout]")

If a stream connects but only ever delivers buffered events, the event_deltas parameter was stripped rather than rejected: that's the signature of a beta header that doesn't carry the feature. A 404 on the thread stream URL means a wrong path or a missing managed-agents beta header (the thread endpoints are beta-gated). The path is /threads/{thread_id}/stream, not /threads/{thread_id}/events/stream.

The streaming contract in full (delta shapes, the reconciliation guarantees, and the troubleshooting table) is in events and streaming.

6. Check the preview against the record

Concatenating a preview's deltas gives a prefix of the buffered event's text: a prefix, not necessarily the whole text, because deltas may be shed under load. That guarantee is what makes reconciliation a single replace. Each row below is one buffered agent.message, compared against the preview the accumulator had built when the record arrived.

for agent_name, preview_chars, final_chars, is_prefix in reconciliations:
print(
f"{agent_name:22s} preview {preview_chars:5d} chars | "
f"final {final_chars:5d} chars | preview is prefix: {is_prefix}"
)

7. Read the unit plan

The coordinator's prompt says to write the plan with whole-file write calls, so the full document is in the event log and the last write to the file is the final version. If your own agent patches files with edit, read the file itself instead of replaying writes.

unit_plan = ""
for ev in client.beta.sessions.events.list(session.id, limit=1000, betas=BETAS):
if (
ev.type == "agent.tool_use"
and ev.name == "write"
and ev.input.get("file_path", "").endswith("unit_plan.md")
):
unit_plan = ev.input["content"] # keep the last write, in case of revisions
# Show the structure rather than the full plan. Print unit_plan to read it all.
for line in unit_plan.splitlines():
if line.startswith("#"):
print(line)

8. Ship a prompt change without the version round trip

Suppose review feedback says every alignment claim needs the standard's code next to it. agents.update treats the agent's current version as an optional concurrency key: omit it and the update applies unconditionally, with the server incrementing the version for you. A provisioning script doesn't have to read the agent just to write it back.

Supply version when concurrent writers are possible (a mismatch returns a 409, so you always update from a known state). Omit it when a single flow owns the agent, like a CI job that syncs checked-in agent definitions.

updated = client.beta.agents.update(
standards_researcher.id,
system=RESEARCHER_SYSTEM
+ "\nCite the performance expectation code (for example MS-ESS2-4) next to every "
"alignment claim.",
betas=BETAS,
)
print(f"standards_researcher v{standards_researcher.version} -> v{updated.version}")

One caveat for multiagent setups: the coordinator's roster pinned the researcher's version at coordinator create time, so existing coordinators keep delegating to the old version. Update the coordinator (its multiagent field, or any field) to re-resolve the roster against the latest child versions.

9. Clean up

from utilities import wait_for_idle_status
wait_for_idle_status(client, session.id)
client.beta.sessions.archive(session.id, betas=BETAS)
client.beta.environments.archive(env.id, betas=BETAS)
print("archived")
Was this page helpful?