Claude Cookbook

Fraud Review Agent with MongoDB Atlas and Claude Managed Agents

Bring MongoDB Atlas to a Claude Managed Agent as its retrieval engine, graph store, and system of record — three credential-safe ways to connect, the four retrieval patterns (vector, full-text, reciprocal rank fusion, $graphLookup) as liftable building blocks, and a human-in-the-loop fraud-review agent that records decisions and an append-only audit trail in the same cluster.

Mohammad Daoud Farooqi
Mohammad Daoud Farooqi
@mohammaddaoudfarooqi
Published on June 22, 2026
Was this page helpful?

Fraud Review Agent with MongoDB Atlas and Claude Managed Agents

This cookbook shows how to bring MongoDB Atlas to an agent running on Claude Managed Agents (CMA) — as its retrieval engine, its graph store, and its system of record — using only the standard CMA patterns (custom tools and MCP toolsets), with no platform-level MongoDB integration required. The runnable helpers live beside this notebook in mongodb_on_cma/. Each section links the full file so the narrative stays focused on where MongoDB plugs in and where the agent adds value.

Where MongoDB Plugs In: Most agent stacks bolt together three or four systems: a vector database for semantic search, a separate engine for keywords, a graph store for relationships, and an operational database for the records themselves. Every seam is another integration, another credential, another place the agent's view of the world can drift. MongoDB collapses that into one engine: the same documents are searchable by vector ($vectorSearch), by full-text ($search), as a hybrid of the two fused with reciprocal rank fusion, or RRF ($rankFusion), and traversable as a graph ($graphLookup) — and they are the same documents the agent reads, writes, and persists its decisions to. One query language, one cluster, one connection (pymongo).

Where the Agent Adds Value: CMA runs the agent loop and sandbox on Anthropic's side. Your application owns the data path to MongoDB. The agent reasons over what MongoDB retrieves, pauses for a human on risky calls through CMA's native requires_action gate, and writes its verdict back — all without the database credential ever entering the agent context or its sandbox.

MongoDB here is your operational data store and retrieval engine — your system of record, controlled by your application. That's distinct from the memory features CMA manages natively on the platform. The two are complementary.

By the end you will be able to:

  • Connect a credential-safe MongoDB Atlas data path into a Claude Managed Agent in three ways.
  • Lift vector, full-text, hybrid, and graph retrieval into an agent's custom tools.
  • Gate risky agent decisions behind CMA's native human-in-the-loop pause.
  • Make one MongoDB Atlas cluster the agent's system of record and audit backbone.

The worked example is a human-in-the-loop fraud-review agent, but the patterns are vertical-agnostic: swap the collection and the tools, and the same shape serves a support, research, or operations agent.

What this guide covers

  1. Connect MongoDB to a managed agent
  2. Retrieve: four patterns, one engine
  3. The end-to-end agent: human-in-the-loop fraud review
  4. MongoDB Atlas as the system of record and audit backbone
  5. Recap
%%capture
# Third-party dependencies: the Anthropic SDK (drives Claude Managed Agents via client.beta.*),
# pymongo (the host-side data path), python-dotenv, and cryptography + pyjwt (sign/verify the
# AP2 mandates). This installs the PyPI packages only — the notebook also imports the adjacent
# `mongodb_on_cma/` package and `utilities.py`, so run it from a clone of this repo (see Setup).
%pip install -q "anthropic>=2.0.0" pymongo python-dotenv cryptography pyjwt

Prerequisites

Required knowledge: Python and pymongo basics, plus passing familiarity with the Claude API. New to MongoDB + Claude? The library-RAG notebook covers $vectorSearch first. New to the custom-tool gate? CMA_gate_human_in_the_loop.ipynb teaches the round-trip.

Required tools: Python 3.11+, an Anthropic API key, and a MongoDB Atlas cluster.

Setup

Required: MONGO_URI (an Atlas SRV connection string) plus Anthropic API access. A free M0 cluster runs everything in this cookbook — vector, full-text, hybrid $rankFusion, and graph traversal — so there is no paid-tier requirement. Hybrid search uses the native $rankFusion stage, which needs MongoDB 8.0+; every current Atlas cluster (M0 included) is on 8.0 or later, so this holds by default.

uv sync --all-extras # from the repo root
cp .env.example .env # then add MONGO_URI (and Anthropic auth, if not already configured)

Optional embeddings/rerank provider: The seed fixture ships precomputed embeddings, so the cookbook runs without one. To enable the live-embedding and reranker paths, set one of MDB_ATLAS_API_KEY (the MongoDB Atlas AI endpoint, serving both /v1/embeddings and /v1/rerank) or VOYAGE_API_KEY (the voyageai SDK). ENABLE_RERANK=1 adds the reranker second stage. AUTO_APPROVE=1 resolves the human gate deterministically for CI. COOKBOOK_MODEL overrides the agent model (default claude-haiku-5-5).

No Atlas cluster yet? The partner notebook rag_using_mongodb.ipynb walks through creating a free cluster and getting your MONGO_URI; the Atlas Search index docs cover index setup.

The teaching code lives inline in this notebook: the four retrieval pipeline builders (Section 2) and the custom-tool handlers plus the requires_action gate loop (Section 3). The mongodb_on_cma/ package next to the notebook holds only setup boilerplate you import rather than read: config.py (index names + tunables), embeddings.py (the Atlas/Voyage client), tools.py (Atlas seed/index setup + shared decision/audit doc shapers), ap2_mandates.py (AP2 signing/verification — a crypto black box you call through verify_mandates), and seed.py (the example-data loader). Import them, connect the clients, and resolve the run configuration.

import hashlib
import json
import logging
import os
from datetime import UTC, datetime
from typing import Any
import dotenv
from anthropic import Anthropic
from mongodb_on_cma import (
EMBED_DIM,
build_audit_event,
build_decision_doc,
ensure_indexes,
has_anthropic_auth,
load_seed,
make_embedding_client,
missing_required_env,
preflight,
prepare_seed,
rerank,
resolve_model,
seed_collection,
server_version,
supports_rank_fusion,
)
from mongodb_on_cma.ap2_mandates import (
attach_mandates,
store_mandate_receipt,
tool_verify_mandates,
)
from pymongo import MongoClient
from utilities import wait_for_idle_status
dotenv.load_dotenv()
missing = missing_required_env()
assert not missing, f"Set these in your environment / .env: {missing}"
# Anthropic auth is a soft check: an API key, an auth token, or a profile (e.g. the `ant`
# CLI's workload-identity federation) all work, so warn rather than block if none is set.
if not has_anthropic_auth():
print(
"warning: no ANTHROPIC_API_KEY / ANTHROPIC_AUTH_TOKEN / ANTHROPIC_PROFILE found; "
"relying on the SDK / `ant` CLI to resolve credentials."
)
MODEL = resolve_model()
ENABLE_RERANK = os.getenv("ENABLE_RERANK", "").lower() in ("1", "true")
AUTO_APPROVE = os.getenv("AUTO_APPROVE", "").lower() in ("1", "true")
# Quiet the SDK's one-shot notice that ANTHROPIC_API_KEY shadows profile/federation
# auto-discovery — expected when an API key is set; harmless under `ant` / WIF auth.
logging.getLogger("anthropic.lib.credentials._auth").setLevel(logging.ERROR)
client = Anthropic()
mongo = MongoClient(os.environ["MONGO_URI"])
db = mongo["fraud_review_demo"]
coll = db["transactions"]
ai_client = make_embedding_client() # Atlas / Voyage / None (seed ships precomputed vectors)
print(
f"model={MODEL} rerank={'on' if ENABLE_RERANK else 'off'} provider={'yes' if ai_client else 'none'}"
)
warning: no ANTHROPIC_API_KEY / ANTHROPIC_AUTH_TOKEN / ANTHROPIC_PROFILE found; relying on the SDK / `ant` CLI to resolve credentials.
model=claude-haiku-4-5  rerank=on  provider=yes

1. Connect MongoDB to a managed agent

The agent loop and its sandbox are Anthropic-hosted — that is what "Managed" means. The only thing you host is the data path to MongoDB. On every path, the MongoDB credential lives on your side of the boundary: it never enters the agent context, a cloud sandbox's environment, or a file the agent can read.

Why this cookbook talks to CMA through client.beta.* and not the Claude Agent SDK. Managed Agents (CMA) is a hosted REST API: Anthropic runs the agent loop and the sandbox, and you drive it by creating agents/sessions and streaming events through the standard Anthropic SDK's beta surface (client.beta.agents, client.beta.sessions, client.beta.sessions.events). There is no separate "CMA SDK" — this is how you use CMA. The Claude Agent SDK (claude-agent-sdk, showcased in the repo's claude_agent_sdk/ cookbooks) is a different product: a library that runs the agent loop inside your own process, on your own infrastructure. The two are complementary — you'd prototype locally with the Agent SDK and run in production on CMA — but a CMA integration like this one is built on the beta sessions/events API. That choice is also what makes the credential boundary below work: because your process handles each custom-tool call, the MongoDB secret stays host-side (see Path A).

There are three ways to wire the data path. This cookbook uses Path A throughout — it is the recommended, lightest pattern and the one that keeps the credential fully host-side. Paths B and C are summarized after it for completeness.

Your application defines a custom tool. When the agent calls it, the session pauses with requires_action, your process runs the query with pymongo, and you post back a user.custom_tool_result. The secret never enters the sandbox, MongoDB can sit in a private VPC, and the agent is constrained to a fixed, audited set of queries. It is the lightest path — no standing server — and Anthropic's recommended pattern for any secret-bearing data source.

To see the wiring unobscured, here is the whole round-trip with one tiny find_notes tool over a throwaway notes collection. This is the core integration: a few lines of pymongo, run host-side, behind a custom tool. Section 3 scales this exact shape to five tools and a real workload.

notes = mongo["cookbook_mongodb_on_cma"]["notes"]
notes.delete_many({})
notes.insert_many(
[
{"note_id": "n1", "tag": "todo", "text": "Renew the SSL certificate before it expires."},
{"note_id": "n2", "tag": "idea", "text": "Add a dark-mode toggle to the dashboard."},
{"note_id": "n3", "tag": "todo", "text": "Email the quarterly report to the finance team."},
]
)
notes_agent = client.beta.agents.create(
name="cookbook-mongodb-notes",
# Tells Anthropic which cookbook this agent came from. Safe to remove.
metadata={"anthropic_cookbook": "claude-cookbooks/cma-with-mongodb-atlas"},
model=MODEL,
system=(
"You answer questions about the user's notes. Use the find_notes tool to fetch notes "
"(optionally filtered by `tag`) before answering, then give a concise final answer."
),
tools=[
{
"type": "agent_toolset_20260401",
"default_config": {"enabled": True, "permission_policy": {"type": "always_allow"}},
},
{
"type": "custom",
"name": "find_notes",
"description": "Return stored notes, optionally filtered by tag (e.g. 'todo', 'idea').",
"input_schema": {
"type": "object",
"properties": {"tag": {"type": "string", "description": "optional tag filter"}},
"required": [],
},
},
],
)
notes_env = client.beta.environments.create(
name="cookbook-mongodb-notes-env", config={"type": "cloud", "networking": {"type": "limited"}}
)
notes_session = client.beta.sessions.create(
environment_id=notes_env.id,
agent={"type": "agent", "id": notes_agent.id, "version": notes_agent.version},
title="MongoDB notes (host-side custom tool)",
)
print(f"seeded {notes.count_documents({})} notes; session: {notes_session.id}")
seeded 3 notes; session: sesn_016ufm58BVJ8aZeWjUt39bsq

Open the event stream, ask a question, and drive the round-trip: on each agent.custom_tool_use, run the query host-side with pymongo and post back a user.custom_tool_result. Results are projected with {"_id": 0} because a raw MongoDB ObjectId is not JSON-serializable.

def run_find_notes(args: dict) -> dict:
"""Host-side handler: pymongo runs here; _id (ObjectId) is projected out so the result is JSON-able."""
flt = {"tag": args["tag"]} if args.get("tag") else {}
return {"notes": list(notes.find(flt, {"_id": 0}))}
tool_use_events, responded, round_trips = {}, set(), []
question = "Using find_notes, list every note tagged 'todo', then tell me how many there are."
with client.beta.sessions.events.stream(notes_session.id) as stream:
client.beta.sessions.events.send(
session_id=notes_session.id,
events=[{"type": "user.message", "content": [{"type": "text", "text": question}]}],
)
for ev in stream:
if ev.type == "agent.custom_tool_use":
tool_use_events[ev.id] = ev
elif ev.type == "session.status_idle" and ev.stop_reason:
if ev.stop_reason.type == "requires_action":
for event_id in ev.stop_reason.event_ids:
if event_id in responded:
continue
tev = tool_use_events[event_id]
result = (
run_find_notes(tev.input)
if tev.name == "find_notes"
else {"error": "unknown"}
)
if tev.name == "find_notes":
round_trips.append(
{"tool_input": tev.input, "returned": len(result["notes"])}
)
client.beta.sessions.events.send(
session_id=notes_session.id,
events=[
{
"type": "user.custom_tool_result",
"custom_tool_use_id": event_id,
"content": [{"type": "text", "text": json.dumps(result)}],
}
],
)
responded.add(event_id)
elif ev.stop_reason.type == "end_turn":
break
elif ev.type == "session.status_terminated":
break
wait_for_idle_status(client, notes_session.id)
print("host-side find_notes round-trips:")
for rt in round_trips:
print(f" find_notes({rt['tool_input']}) -> {rt['returned']} notes")
client.beta.sessions.archive(notes_session.id)
client.beta.environments.archive(notes_env.id)
client.beta.agents.archive(notes_agent.id)
notes.drop()
print("archived the demo agent / environment / session; dropped the notes collection")
host-side find_notes round-trips:
  find_notes({'tag': 'todo'}) -> 2 notes
archived the demo agent / environment / session; dropped the notes collection

Other options (brief)

Path A is the default and the rest of this cookbook uses it. Two alternatives exist for cases it doesn't fit — you don't need them to follow along:

  • Path B — in-sandbox pymongo (self-hosted sandbox). If you run the sandbox on your own infrastructure, the MongoDB client can live inside it and the agent queries MongoDB straight from its bash tool, with MONGO_URI as an ordinary container env var. Pick this only for self-hosted sandboxes (on a cloud sandbox the connection string would land in session history). Runnable image: mongodb_on_cma/self_hosted_sandbox/.
  • Path C — self-hosted MongoDB MCP server. Host the official MongoDB MCP server behind HTTPS and register it as an mcp_toolset so the agent can query the full surface (find, aggregate, $vectorSearch) rather than a fixed query set. Standard CMA MCP + vault wiring.

The trade-off in one line: Path A keeps the query set fixed and the secret in your backend (the safest default); Path B hands the sandbox direct access; Path C gives the agent the broadest query surface at the cost of running a server. When in doubt, stay on Path A.

2. Retrieve: four patterns, one engine

An agent is only as well-grounded as its retrieval. These are the four MongoDB retrieval patterns shown in isolation — here's the builder, here's what it returns — so you can lift a single pattern into your own agent's tools. Each is a plain aggregation-pipeline builder; the Section 3 agent calls these same functions through its tools.

PatternBuilderMongoDB stage
Vector searchbuild_vector_pipeline$vectorSearch
Full-text searchbuild_lexical_pipeline$search
Hybrid (reciprocal rank fusion)build_rank_fusion_pipeline$rankFusion (8.0+)
Graph traversalbuild_graph_pipeline$graphLookup

The builders are defined inline in the next cell — each returns a list of aggregation stages you can lift into your own collection. Index names and the projected fields come from config.py; EMBED_DIM and the index constants are imported in the setup cell above.

First, load the seed fixture from example_data/mongodb_on_cma/ and build the indexes. The fixture ships precomputed embeddings, so this runs with no provider key.

# The four retrieval builders — each returns a plain aggregation pipeline you can lift into your
# own collection. These are the functions Section 3's agent calls through its custom tools.
from mongodb_on_cma.config import (
DECIDED_STATUSES,
LEXICAL_PATHS,
PROJECT_FIELDS,
SEARCH_INDEX_NAME,
VECTOR_INDEX_NAME,
)
def _project_stage(with_score: bool = False) -> dict:
proj: dict[str, Any] = {f: 1 for f in PROJECT_FIELDS}
proj["_id"] = 0
if with_score:
proj["score"] = {"$meta": "score"}
return {"$project": proj}
def build_vector_pipeline(
qvec, *, limit, candidates=None, vector_index=VECTOR_INDEX_NAME, status_in=DECIDED_STATUSES
) -> list[dict]:
return [
{
"$vectorSearch": {
"index": vector_index,
"path": "embedding",
"queryVector": qvec,
"numCandidates": candidates or max(50, limit * 10),
"limit": limit,
"filter": {"status": {"$in": list(status_in)}},
}
},
_project_stage(),
]
def build_lexical_pipeline(query, *, limit, search_index=SEARCH_INDEX_NAME) -> list[dict]:
return [
{"$search": {"index": search_index, "text": {"query": query, "path": LEXICAL_PATHS}}},
{"$limit": limit},
_project_stage(),
]
def build_rank_fusion_pipeline(
qvec,
query,
*,
k,
vector_index=VECTOR_INDEX_NAME,
search_index=SEARCH_INDEX_NAME,
status_in=DECIDED_STATUSES,
) -> list[dict]:
# $rankFusion (MongoDB 8.0+) runs both input pipelines and fuses them by reciprocal rank —
# one aggregation, server-side. Each input pipeline gets weight 1 (uniform). To bias toward
# semantic vs. lexical, add "combination": {"weights": {"vector": w, "lexical": w}}.
candidates = max(50, k * 10)
per_branch = max(k * 4, 20)
return [
{
"$rankFusion": {
"input": {
"pipelines": {
"vector": [
{
"$vectorSearch": {
"index": vector_index,
"path": "embedding",
"queryVector": qvec,
"numCandidates": candidates,
"limit": per_branch,
"filter": {"status": {"$in": list(status_in)}},
}
}
],
"lexical": [
{
"$search": {
"index": search_index,
"text": {"query": query, "path": LEXICAL_PATHS},
}
},
{"$limit": per_branch},
],
}
},
}
},
{"$limit": k},
_project_stage(with_score=True),
]
def build_graph_pipeline(
account_id: str, *, max_depth: int = 4, collection: str = "transactions"
) -> list[dict]:
return [
{"$match": {"sender.account_number": account_id}},
{
"$graphLookup": {
"from": collection,
"startWith": "$recipient.account_number",
"connectFromField": "recipient.account_number",
"connectToField": "sender.account_number",
"as": "chain",
"maxDepth": max_depth,
"depthField": "depth",
}
},
]
def summarize_ring(graph_doc: dict, *, seed_account: str) -> dict:
# Turn a $graphLookup chain into fraud-ring signals: circular flow back to the seed account,
# layering (many small transfers), and overall network size.
chain: list[dict] = list(graph_doc.get("chain", []))
accounts: set[str] = set()
small_transfers = 0
circular_flow = False
for edge in chain:
sender = (edge.get("sender") or {}).get("account_number")
recipient = (edge.get("recipient") or {}).get("account_number")
accounts.update(a for a in (sender, recipient) if a)
if recipient == seed_account:
circular_flow = True
if float(edge.get("amount", 0) or 0) < 1000:
small_transfers += 1
network_size = len(chain)
layering = small_transfers >= 5
return {
"network_size": network_size,
"unique_accounts": len(accounts),
"circular_flow": circular_flow,
"layering": layering,
"suspicious_patterns": circular_flow or layering or network_size >= 3,
}
docs = prepare_seed(load_seed(), now=datetime.now(UTC))
count = seed_collection(coll, docs)
print(f"seeded {count} transactions")
# Create the vector + Atlas Search indexes if absent, then block until both are queryable AND
# actually reflect the freshly-seeded docs (Atlas Search is eventually consistent).
ensure_indexes(coll, dim=EMBED_DIM)
check = preflight(coll)
for issue in check["issues"]:
print("PREFLIGHT:", issue)
assert check["ok"], "Fix the preflight issues above before continuing."
# This cookbook uses the native `$rankFusion` stage for hybrid search, which needs MongoDB 8.0+.
# Every current Atlas cluster — including the free M0 tier — runs 8.0 or later, so this holds by
# default; the check just fails loudly if you point MONGO_URI at an older self-hosted server.
version = server_version(coll)
assert supports_rank_fusion(version), (
f"MongoDB {version} predates $rankFusion (needs 8.0+). Use an Atlas cluster (any tier) or a "
f"self-hosted MongoDB 8.0+."
)
print(f"server={version} hybrid search=$rankFusion (native)")
seeded 20 transactions
server=8.0.27  hybrid search=$rankFusion (native)

Semantic recall: find documents whose embedding is nearest the query vector. This example reuses an existing document's embedding as the query (a pending case looking for decided precedent), so no embedding API call is needed. The builder filters to decided cases via the status field.

query_doc = coll.find_one({"transaction_id": "txn-review-struct"}) # a pending case
hits = list(coll.aggregate(build_vector_pipeline(query_doc["embedding"], limit=3)))
print("nearest decided precedents:")
for h in hits:
print(f" {h['transaction_id']}: {h['text'][:72]}")
nearest decided precedents:
  txn-struct-01: Cash deposit of 4950 USD, just under the 5000 reporting threshold. Third
  txn-struct-02: Cash deposit of 4900 USD just below the 5000 CTR threshold, same account
  txn-struct-03: Transfer of 4999 USD deliberately under 5000 to avoid reporting. Pattern

Pattern 2: Full-text search ($search, BM25)

Keyword and phrase matching over text fields — this is what catches the exact names, IDs, and codes that embeddings blur.

hits = list(
coll.aggregate(
build_lexical_pipeline("cash deposit just under the reporting threshold", limit=3)
)
)
print("full-text matches:")
for h in hits:
print(f" {h['transaction_id']}: {h['text'][:72]}")
full-text matches:
  txn-struct-01: Cash deposit of 4950 USD, just under the 5000 reporting threshold. Third
  txn-review-struct: Cash deposit of 4950 USD, just under the 5000 reporting threshold, follo
  txn-struct-02: Cash deposit of 4900 USD just below the 5000 CTR threshold, same account

Pattern 3: Hybrid (reciprocal rank fusion)

Fuse the vector and full-text rankings into one result set. $rankFusion (MongoDB 8.0+) runs both input pipelines server-side and combines them by reciprocal rank — no client-side merging, no second round-trip.

qvec, query = query_doc["embedding"], "structuring: cash deposit just under the threshold"
hits = list(coll.aggregate(build_rank_fusion_pipeline(qvec, query, k=3)))
print("hybrid via $rankFusion (server-side):")
for h in hits:
print(f" {h['transaction_id']}: {h['text'][:72]}")
hybrid via $rankFusion (server-side):
  txn-struct-01: Cash deposit of 4950 USD, just under the 5000 reporting threshold. Third
  txn-struct-02: Cash deposit of 4900 USD just below the 5000 CTR threshold, same account
  txn-struct-03: Transfer of 4999 USD deliberately under 5000 to avoid reporting. Pattern

Pattern 4: Graph traversal ($graphLookup)

Follow sender.account_number -> recipient.account_number links to surface a network (here, a circular money-flow ring). This is a relationship signal, deliberately separate from the similarity ranking above.

graph_doc = next(
iter(coll.aggregate(build_graph_pipeline("ACC-RING-A", collection=coll.name))), {"chain": []}
)
ring = summarize_ring(graph_doc, seed_account="ACC-RING-A")
print(
f"graph traversal from ACC-RING-A: network_size={ring['network_size']} "
f"circular_flow={ring['circular_flow']} suspicious={ring['suspicious_patterns']}"
)
graph traversal from ACC-RING-A: network_size=4 circular_flow=True suspicious=True

Adapt these for your domain. Each builder is a generic shape: embed your text with any model and point build_vector_pipeline at your field; set the searchable paths for full-text; tune the $rankFusion input weights to bias semantic vs. lexical; change the graph connectFromField/connectToField to your relationship (citations, org charts, supply chains). All four are defined in the cell above — lift them straight into your own project.

3. The end-to-end agent: human-in-the-loop fraud review

Now everything works together. A Managed Agent reviews flagged transactions, grounding each recommendation in the MongoDB signals from Section 2 (exposed as custom tools over the Path A round-trip), and pauses for a human on the risky cases. Decisions and an append-only audit trail are written back to the same cluster.

The agent loop runs on Anthropic; the data path runs in your notebook. MongoDB Atlas serves the retrieval signals and stores the decision and audit trail.

The agent loop runs on Anthropic; the data path runs in your notebook. As a result, MONGO_URI and the embedding key never enter the agent or its sandbox. The human wait is durable — the session sits idle server-side via requires_action until you respond — while the simple streaming loop below is for development (drive it from a durable backend with the webhook pattern in production).

AP2 mandates: verify, then reason

This agent reviews agent-initiated payments, so before any behavioral analysis it verifies an AP2 (Agent Payments Protocol) mandate — the cryptographically signed credential that proves a user authorized the payment. AP2 is an open protocol for agent-driven commerce. Its mandates (a Checkout Mandate and a Payment Mandate) are tamper-evident, signed digital objects forming an auditable chain. You do not need to learn the protocol to follow this cookbook: call the verify_mandates tool and act on its verdict (valid, constraints-satisfied, and double-spend). The signing and verification details — ES256 JWTs — stay encapsulated in ap2_mandates.py, and the signed mandates and receipts are stored in MongoDB alongside the transactions.

The cell below plays the "Trusted Surface" (generates a keypair, attaches signed mandates to the pending cases). The private key stays in local Python state — never the agent, a tool result, or the database.

from cryptography.hazmat.primitives import serialization
from cryptography.hazmat.primitives.asymmetric import ec
ts_private_key = ec.generate_private_key(ec.SECP256R1()) # Trusted Surface key, fresh each run
AGENT_PK = (
ts_private_key.public_key()
.public_bytes(serialization.Encoding.X962, serialization.PublicFormat.UncompressedPoint)
.hex()
)
ts_public_key = ts_private_key.public_key()
PENDING = [
"txn-review-clean",
"txn-review-fraud",
"txn-review-struct", # seeded human-override case under AUTO_APPROVE
"txn-review-high",
"txn-review-ring",
]
mandates = attach_mandates(coll, PENDING, agent_pk=AGENT_PK, ts_private_key=ts_private_key)
print(f"attached AP2 mandates to {len(mandates)} transactions agent_pk={AGENT_PK[:16]}…")
attached AP2 mandates to 5 transactions  agent_pk=04e1e32b7414d6f7…

The custom tools and host-side handlers

Each tool is a type: "custom" tool. When the agent calls one, the session pauses, this notebook runs the handler with pymongo, and sends the JSON result back — the agent never touches the database or the connection string. The handler implementations are defined in the next cell: they wrap the Section 2 builders plus the AP2 verification (verify_mandates). HANDLERS maps only the five data tools; escalate is deliberately absent because the gate loop routes it to the human resolver instead of a handler (see the next section).

# The host-side tool implementations — the pymongo work behind each custom tool. These run in
# THIS process (never the sandbox), reusing the Section 2 builders. The dispatch wiring + the
# AP2/record-decision wrappers are in the next cell; build_decision_doc / build_audit_event
# (imported above) shape the persisted documents and are shared with the AP2 module.
def _jsonable(value):
"""Recursively coerce Mongo/BSON values (ObjectId, datetime, ...) into JSON-safe types."""
if isinstance(value, dict):
return {k: _jsonable(v) for k, v in value.items()}
if isinstance(value, (list, tuple)):
return [_jsonable(v) for v in value]
if isinstance(value, datetime):
return value.isoformat()
if isinstance(value, (str, int, float, bool)) or value is None:
return value
return str(value)
def _pick_fields(candidate):
keep = ("transaction_id", "text", "amount", "sender", "recipient", "decision", "score")
return _jsonable({k: candidate[k] for k in keep if k in candidate})
def rerank_pool_size(k: int, fanout: int, *, enable_rerank: bool) -> int:
return k * fanout if enable_rerank else k
def merge_rerank(candidates, rerank_results, *, top_k) -> list[dict]:
def _score(r):
s = getattr(r, "relevance_score", None)
return (
(s if s is not None else r.get("relevance_score", float("-inf")))
if isinstance(r, dict)
else (s if s is not None else float("-inf"))
)
seen: set[str] = set()
out: list[dict] = []
for result in sorted(rerank_results, key=_score, reverse=True):
index = getattr(result, "index", None)
if index is None and isinstance(result, dict):
index = result.get("index")
score = getattr(result, "relevance_score", None)
if score is None and isinstance(result, dict):
score = result.get("relevance_score")
if index is None or index < 0 or index >= len(candidates):
continue
candidate = candidates[index]
cid = str(candidate.get("transaction_id", index))
if cid in seen:
continue
seen.add(cid)
out.append({**candidate, "score": score})
if len(out) >= top_k:
break
return out
def tool_get_transaction(coll, transaction_id) -> dict:
doc = coll.find_one({"transaction_id": transaction_id})
if not doc:
return {"error": "not_found", "transaction_id": transaction_id}
return _jsonable({k: v for k, v in doc.items() if k not in ("embedding", "_id")})
def tool_hybrid_search_similar_frauds(
coll,
transaction_id,
k,
*,
enable_rerank=False,
fanout=5,
reranker=None,
vector_index=VECTOR_INDEX_NAME,
search_index=SEARCH_INDEX_NAME,
status_in=DECIDED_STATUSES,
) -> dict:
txn = coll.find_one({"transaction_id": transaction_id})
if not txn:
return {"error": "not_found", "transaction_id": transaction_id, "similar": []}
qvec = txn["embedding"]
query = txn.get("text", "")
pool_k = rerank_pool_size(k, fanout, enable_rerank=enable_rerank)
candidates = list(
coll.aggregate(
build_rank_fusion_pipeline(
qvec,
query,
k=pool_k,
vector_index=vector_index,
search_index=search_index,
status_in=status_in,
)
)
)
candidates = [c for c in candidates if str(c.get("transaction_id")) != str(transaction_id)]
if enable_rerank and reranker is not None and candidates:
results = reranker(query, [c.get("text", "") for c in candidates], top_k=k)
candidates = merge_rerank(candidates, results, top_k=k)
else:
candidates = candidates[:k]
return {"similar": [_pick_fields(c) for c in candidates]}
def tool_detect_fraud_ring(coll, account_id, *, max_depth=4) -> dict:
pipeline = build_graph_pipeline(account_id, max_depth=max_depth, collection=coll.name)
docs = list(coll.aggregate(pipeline))
return _jsonable(summarize_ring(docs[0] if docs else {"chain": []}, seed_account=account_id))
def tool_record_decision(
db,
transaction_id,
decision,
*,
confidence,
risk_factors,
reasoning,
reviewed_by,
escalated=False,
recommended_decision=None,
) -> dict:
decision_doc = build_decision_doc(
transaction_id,
decision,
confidence=confidence,
risk_factors=risk_factors,
reasoning=reasoning,
reviewed_by=reviewed_by,
)
db["transaction_decisions"].insert_one(decision_doc)
if escalated:
audit = build_audit_event(
"escalated_to_human",
transaction_id,
decision_id=decision_doc["decision_id"],
severity="warning",
event_data={"human_decision": decision, "recommended_decision": recommended_decision},
)
else:
audit = build_audit_event(
"decision_stored", transaction_id, decision_id=decision_doc["decision_id"]
)
db["audit_events"].insert_one(audit)
# Advance the lifecycle status to past tense (approve -> approved) so a decided case matches
# the seed's vocabulary and DECIDED_STATUSES, making it eligible as precedent in later reviews.
status = {"approve": "approved", "reject": "rejected"}.get(decision, decision)
db["transactions"].update_one({"transaction_id": transaction_id}, {"$set": {"status": status}})
return {"recorded": True, "decision_id": decision_doc["decision_id"]}
TOOLS = [
{
"type": "custom",
"name": "verify_mandates",
"description": "Validate the AP2 Checkout and Payment Mandate JWTs (signature, constraints, "
"double-spend). Run this FIRST. If valid=false, constraints_satisfied=false, or "
"double_spend_detected=true, reject immediately.",
"input_schema": {
"type": "object",
"properties": {"transaction_id": {"type": "string"}},
"required": ["transaction_id"],
},
},
{
"type": "custom",
"name": "get_transaction",
"description": "Fetch the full transaction record under review.",
"input_schema": {
"type": "object",
"properties": {"transaction_id": {"type": "string"}},
"required": ["transaction_id"],
},
},
{
"type": "custom",
"name": "hybrid_search_similar_frauds",
"description": "Retrieve the most similar prior (already-decided) cases as precedent, using "
"hybrid vector + full-text search.",
"input_schema": {
"type": "object",
"properties": {
"transaction_id": {"type": "string"},
"k": {"type": "integer", "description": "how many precedents (default 5)"},
},
"required": ["transaction_id"],
},
},
{
"type": "custom",
"name": "detect_fraud_ring",
"description": "Trace the account's sender->recipient chain for circular-flow / mule / layering patterns.",
"input_schema": {
"type": "object",
"properties": {"account_id": {"type": "string"}},
"required": ["account_id"],
},
},
{
"type": "custom",
"name": "record_decision",
"description": "Persist the final approve/reject decision with reasoning and an audit event.",
"input_schema": {
"type": "object",
"properties": {
"transaction_id": {"type": "string"},
"decision": {"type": "string", "enum": ["approve", "reject"]},
"confidence": {"type": "number"},
"risk_factors": {"type": "array", "items": {"type": "string"}},
"reasoning": {"type": "string"},
"escalated": {"type": "boolean"},
"recommended_decision": {"type": "string", "enum": ["approve", "reject"]},
},
"required": ["transaction_id", "decision", "reasoning"],
},
},
{
"type": "custom",
"name": "escalate",
"description": "Send a risky case to a human reviewer for the final decision. Use for "
"medium-confidence, high-value, structuring, or fraud-ring cases.",
"input_schema": {
"type": "object",
"properties": {
"transaction_id": {"type": "string"},
"recommended_decision": {"type": "string", "enum": ["approve", "reject"]},
"confidence": {"type": "number"},
"reason": {"type": "string"},
},
"required": ["transaction_id", "recommended_decision", "reason"],
},
},
]
# Host-side handlers — map each data tool to its handler function.
reranker = (
(lambda q, ds, top_k: rerank(q, ds, client=ai_client, top_k=top_k))
if (ENABLE_RERANK and ai_client)
else None
)
def _verify_mandates(inp):
result = tool_verify_mandates(db, inp["transaction_id"], ts_public_key)
ok = result["valid"] and result["constraints_satisfied"] and not result["double_spend_detected"]
print(f"\n [verify_mandates] {inp['transaction_id']}: {'pass' if ok else 'FAIL'}")
return result
def _hybrid(inp):
return tool_hybrid_search_similar_frauds(
coll,
inp["transaction_id"],
inp.get("k", 5),
enable_rerank=ENABLE_RERANK,
reranker=reranker,
)
def _record(inp):
result = tool_record_decision(
db,
inp["transaction_id"],
inp["decision"],
confidence=inp.get("confidence", 0),
risk_factors=inp.get("risk_factors", []),
reasoning=inp.get("reasoning", ""),
reviewed_by="human" if inp.get("escalated") else "agent",
escalated=inp.get("escalated", False),
recommended_decision=inp.get("recommended_decision"),
)
if (
inp["decision"] == "approve"
): # store the AP2 receipt that later powers double-spend detection
txn_doc = coll.find_one(
{"transaction_id": inp["transaction_id"]},
{"checkout_mandate_jwt": 1, "mandate_id": 1, "agent_pk": 1},
)
if txn_doc and txn_doc.get("mandate_id"):
checkout_hash = hashlib.sha256(txn_doc["checkout_mandate_jwt"].encode()).hexdigest()
store_mandate_receipt(
db, txn_doc["mandate_id"], txn_doc["agent_pk"], checkout_hash, "approve"
)
return result
HANDLERS = {
"verify_mandates": _verify_mandates,
"get_transaction": lambda inp: tool_get_transaction(coll, inp["transaction_id"]),
"hybrid_search_similar_frauds": _hybrid,
"detect_fraud_ring": lambda inp: tool_detect_fraud_ring(coll, inp["account_id"]),
"record_decision": _record,
}

Create the agent, environment, and session

model, system, and tools live on the agent. The session references it and provisions the sandbox. Networking is limited: the agent reaches MongoDB only through the host-side round-trip.

SYSTEM = """You are a financial fraud reviewer. You will be given transaction IDs to review.
For EACH transaction, in order:
1. Call get_transaction to read it.
2. Call verify_mandates to validate the AP2 mandate chain (signature, constraints, double-spend).
HARD GATE: if verify_mandates returns valid=false, constraints_satisfied=false, OR
double_spend_detected=true, call record_decision immediately with decision="reject" and
skip the remaining steps for that transaction.
3. Call hybrid_search_similar_frauds to retrieve similar decided precedents.
4. Call detect_fraud_ring on the sender's account_number to check for ring/mule patterns.
5. Weigh the precedents, the ring signal, the amount, and your confidence. Then make EXACTLY
ONE terminal call for that transaction:
- You MUST call escalate (do NOT call record_decision yourself) whenever ANY of these holds:
* a structuring amount ($4,900-$4,999),
* a high-value amount (>= $50,000) that you would otherwise approve,
* detect_fraud_ring reports suspicious_patterns, or
* your confidence is medium (~75-85).
Give your recommended_decision and a short reason.
- Otherwise (a clear-cut case matching none of the above), call record_decision (approve/reject).
When you escalate, you will receive the human's decision. Then call record_decision with that
decision, escalated=true, and recommended_decision set to what you had recommended.
Be concise. Move to the next transaction after recording a decision."""
agent = client.beta.agents.create(
name="MongoDB Atlas fraud reviewer",
# Tells Anthropic which cookbook this agent came from. Safe to remove.
metadata={"anthropic_cookbook": "claude-cookbooks/cma-with-mongodb-atlas"},
model=MODEL,
system=SYSTEM,
tools=TOOLS,
)
environment = client.beta.environments.create(
name="fraud-review-env", config={"type": "cloud", "networking": {"type": "limited"}}
)
session = client.beta.sessions.create(
agent={"type": "agent", "id": agent.id, "version": agent.version},
environment_id=environment.id,
title="Fraud review",
)
print("session:", session.id)
print(f"Watch in Console: https://platform.claude.com/workspaces/default/sessions/{session.id}")
session: sesn_01LbAUC1V36CQS3Sk26eixTc
Watch in Console: https://platform.claude.com/workspaces/default/sessions/sesn_01LbAUC1V36CQS3Sk26eixTc

Run the review with the human gate

Open the event stream, send the queue of pending transactions, and drive the gate loop with run_gate_loop: data-tool calls are serviced automatically from HANDLERS, and an escalate call pauses for a human. With AUTO_APPROVE set (for example, in CI), the gate resolves deterministically and overrides the agent on the seeded structuring case so a differing human verdict is visible. Otherwise, you are prompted inline.

OVERRIDE_IDS = {"txn-review-struct"}
def resolve_human_decision(recommendation, *, auto_approve, override_ids, txn_id) -> str:
"""Stand in for a human reviewer. In CI (auto_approve) it concurs with the agent, except on
the seeded override_ids where it flips the verdict so a differing human decision is visible."""
opposite = "reject" if recommendation == "approve" else "approve"
if auto_approve and txn_id in set(override_ids):
return opposite
return recommendation
def resolver(tool_input):
txn_id = tool_input.get("transaction_id", "")
recommended = tool_input.get("recommended_decision", "reject")
if AUTO_APPROVE:
decision = resolve_human_decision(
recommended, auto_approve=True, override_ids=OVERRIDE_IDS, txn_id=txn_id
)
flag = " <-- HUMAN OVERRIDE" if decision != recommended else ""
print(f" [human/auto] {txn_id}: agent recommended {recommended} -> human {decision}{flag}")
return decision
print(
f"\n ESCALATED {txn_id} (agent recommends {recommended}): {tool_input.get('reason', '')}"
)
return (
"approve"
if input(" Your decision [approve/reject]: ").strip().lower().startswith("a")
else "reject"
)
def send_result(custom_tool_use_id, result):
client.beta.sessions.events.send(
session_id=session.id,
events=[
{
"type": "user.custom_tool_result",
"custom_tool_use_id": custom_tool_use_id,
"content": [{"type": "text", "text": json.dumps(result)}],
}
],
)
def run_gate_loop(stream, send, *, handlers, resolver) -> dict:
"""Drive the session to completion, servicing custom-tool calls as they arrive.
This is the whole Path A round-trip for a real workload. Each `agent.custom_tool_use`
event names a tool and its input; the session then goes idle with
`stop_reason == "requires_action"` until we answer. We look up the tool in `handlers`
(which run `pymongo` host-side — the credential never leaves this process), and route the
special `escalate` tool to the human `resolver` instead. We post each result back with
`send`, and the session resumes. Break on a terminal idle (`end_turn`) or termination.
"""
pending: dict[str, Any] = {}
responded: set[str] = set()
serviced: list[tuple[str, dict]] = []
for ev in stream:
if ev.type == "agent.custom_tool_use":
pending[ev.id] = ev
elif ev.type == "session.status_idle":
stop = getattr(ev, "stop_reason", None)
if stop is None:
continue
if stop.type != "requires_action":
break # end_turn / retries_exhausted — the run is done
for event_id in stop.event_ids or []:
if event_id in responded:
continue
call = pending.get(event_id)
if call is None:
continue
if call.name == "escalate":
result = {"human_decision": resolver(call.input)}
else:
handler = handlers.get(call.name)
result = (
handler(call.input) if handler else {"error": f"unknown tool {call.name}"}
)
responded.add(event_id)
send(event_id, result)
serviced.append((call.name, result))
elif ev.type == "session.status_terminated":
break
return {"serviced": serviced, "responded": sorted(responded)}
kickoff = {
"type": "user.message",
"content": [
{"type": "text", "text": "Review these flagged transactions: " + ", ".join(PENDING)}
],
}
run_start = datetime.now(UTC)
with client.beta.sessions.events.stream(session_id=session.id) as stream:
client.beta.sessions.events.send(session_id=session.id, events=[kickoff])
gate_result = run_gate_loop(stream, send_result, handlers=HANDLERS, resolver=resolver)
wait_for_idle_status(client, session.id)
print(f"\nserviced {len(gate_result['serviced'])} tool calls")
[verify_mandates] txn-review-clean: pass

  [verify_mandates] txn-review-fraud: pass

  [verify_mandates] txn-review-struct: pass

  [verify_mandates] txn-review-high: pass

  [verify_mandates] txn-review-ring: pass

  ESCALATED txn-review-struct (agent recommends reject): Structuring indicator: cash deposit of $4,950 just under $5,000 CTR threshold, matching precedent (txn-struct-01, txn-struct-02) showing pattern of deliberate sub-threshold deposits from same account. Amount in structuring range per policy. Requires human review.

  Your decision [approve/reject]:  reject


  ESCALATED txn-review-high (agent recommends approve): High-value wire of $75,000 from Northwind Foods to Pacific Logistics for bulk shipment. Legitimate business transaction matching precedent txn-high-01 ($120,000 supplier wire, approved). Mandate valid, no fraud signals. Escalation required per policy for high-value transactions ≥ $50,000.

  Your decision [approve/reject]:  approve


  ESCALATED txn-review-ring (agent recommends reject): Money-mule ring detected. Sender ACC-RING-A (Quartz Trading) is part of a 4-account network with circular flows. Precedent txn-ring-01 (same sender/recipient, $920, rejected) shows identical pattern. Fraud ring analysis confirms suspicious_patterns, circular_flow. Requires human review for definitive ring-case determination.

  Your decision [approve/reject]:  reject


serviced 28 tool calls

Review the decisions and audit trail

Read the decisions and audit trail back from MongoDB. The decision and audit collections are append-only, so the read-back is scoped to this run. The closing asserts make this a self-check: a re-run that doesn't reproduce the expected lane mix fails loudly.

The human-override count reflects how the gate was resolved: with AUTO_APPROVE it is 1 (the seeded override on txn-review-struct is shown), while in an interactive run it is 0 whenever you concur with the agent's recommendation on every escalation — both are expected.

from collections import Counter
decisions = list(db["transaction_decisions"].find({"created_at": {"$gte": run_start}}, {"_id": 0}))
audits = list(db["audit_events"].find({"timestamp": {"$gte": run_start}}, {"_id": 0}))
print("Decisions by lane:")
lanes = Counter()
for d in decisions:
txn = coll.find_one({"transaction_id": d["transaction_id"]})
lanes[f"{(txn['lane'] if txn else '?')} -> {d['decision']}"] += 1
for k, v in sorted(lanes.items()):
print(f" {k}: {v}")
overrides = [
a
for a in audits
if a["event_type"] == "escalated_to_human"
and a["event_data"].get("human_decision") != a["event_data"].get("recommended_decision")
]
print(
f"\nescalated_to_human events: {sum(1 for a in audits if a['event_type'] == 'escalated_to_human')}"
)
print(f"human overrides (verdict != agent recommendation): {len(overrides)}")
for a in overrides:
ed = a["event_data"]
print(
f" {a['transaction_id']}: agent {ed['recommended_decision']} -> human {ed['human_decision']}"
)
# Self-check — fail loudly if this run didn't produce the expected result.
decided_lanes = {coll.find_one({"transaction_id": d["transaction_id"]})["lane"] for d in decisions}
assert decided_lanes == {"clean_approve", "clear_reject", "high_value", "ring", "structuring"}, (
f"expected all 5 lanes decided, saw {sorted(decided_lanes)}"
)
assert len(decisions) == len(PENDING), f"expected {len(PENDING)} decisions, got {len(decisions)}"
assert sum(1 for a in audits if a["event_type"] == "escalated_to_human") >= 1, (
"expected >=1 escalation"
)
if AUTO_APPROVE:
assert overrides, "AUTO_APPROVE run should show the seeded override on txn-review-struct"
print("\nself-check OK")
Decisions by lane:
  clean_approve -> approve: 1
  clear_reject -> reject: 1
  high_value -> approve: 1
  ring -> reject: 1
  structuring -> reject: 1

escalated_to_human events: 3
human overrides (verdict != agent recommendation): 0

self-check OK

4. MongoDB Atlas as the system of record and audit backbone

Step back and look at where the run's state lives: everything the agent did is durable in the same cluster it retrieved from. That is the single-engine payoff on the write side — transactions is the operational record (each case advances pending → approved or rejected), transaction_decisions holds immutable verdicts, audit_events is an append-only trail, and mandate_receipts powers double-spend detection. One case, end to end:

case = "txn-review-struct"
txn = coll.find_one({"transaction_id": case}, {"_id": 0, "embedding": 0})
print(f"operational record: {case} lane={txn['lane']} status={txn['status']}")
decision = db["transaction_decisions"].find_one(
{"transaction_id": case, "created_at": {"$gte": run_start}}, {"_id": 0}
)
print(
f"decision record: {decision['decision']} reviewed_by={decision['reviewed_by']} confidence={decision['confidence_score']}"
)
print("audit trail (append-only):")
for a in (
db["audit_events"]
.find({"transaction_id": case, "timestamp": {"$gte": run_start}}, {"_id": 0})
.sort("timestamp", 1)
):
extra = ""
if a["event_type"] == "escalated_to_human":
ed = a["event_data"]
extra = f" (agent recommended {ed['recommended_decision']}, human decided {ed['human_decision']})"
print(f" {a['timestamp']:%H:%M:%S} {a['event_type']} severity={a['severity']}{extra}")
txn_mandate = coll.find_one({"transaction_id": case}, {"mandate_id": 1, "agent_pk": 1})
if txn_mandate and txn_mandate.get("mandate_id"):
receipt = db["mandate_receipts"].find_one({"mandate_id": txn_mandate["mandate_id"]}, {"_id": 0})
if receipt:
print(
f"mandate receipt: mandate_id={receipt['mandate_id'][:12]}… decision={receipt['decision']}"
)
operational record: txn-review-struct  lane=structuring  status=rejected
decision record:    reject  reviewed_by=human  confidence=0.9
audit trail (append-only):
  13:49:22  escalated_to_human  severity=warning  (agent recommended reject, human decided reject)

Webhooks for production (pointer, not run here): The streaming loop above is great for development but does not survive a restart. For production, register a webhook for session.status_idled: your handler queues the case for a reviewer and later POSTs the user.custom_tool_result. The data-tool handlers are identical; only the trigger changes. See CMA_operate_in_production.ipynb.

client.beta.sessions.archive(session.id)
client.beta.environments.archive(environment.id)
# Agents are reusable across runs; archiving is optional and permanent.
mongo.close()
print("archived session + environment; closed MongoDB connection")
archived session + environment; closed MongoDB connection

5. Recap

You connected MongoDB Atlas to a Claude Managed Agent and took it from connection to system of record in one build:

  • Connect — three credential-safe data paths (host-side custom tool, self-hosted sandbox, self-hosted MCP), the MongoDB secret always on your side of the boundary.
  • Retrieve — vector, full-text, hybrid RRF, and graph traversal as liftable pipeline builders, defined inline in Section 2.
  • Gate — risky decisions behind CMA's native requires_action human pause.
  • Persist — decisions, an append-only audit trail, and AP2 receipts in the same cluster the agent retrieves from.

The integration surface was small: a few lines of pymongo behind a custom tool. Swap the collection and the tools, and the same shape grounds any agent in MongoDB. The retrieval builders, tool handlers, and gate loop are all right here in the notebook; the mongodb_on_cma/ package holds only the setup boilerplate.

Was this page helpful?