Claude Cookbook

Build a data analyst agent with Claude Managed Agents

Build an analyst that turns a CSV into a narrative HTML report with interactive charts, using a sandboxed environment and file mounting.

Charmaine Lee
Charmaine Lee
@charmaine
Jess Yan
Jess Yan
@jyan-anthropic
Published on April 8, 2026
Was this page helpful?

Build a data analyst agent with Claude Managed Agents

Introduction

Every team has someone who gets handed a CSV and asked "what's interesting in here?" In this cookbook you'll build an agent that answers for them: upload a CSV, get back a narrative HTML report with interactive charts.

You'll run it on Claude Managed Agents, Anthropic's hosted runtime for stateful, tool-using agents, built on four core concepts:

  • Agent: the model, system prompt, tools, MCP servers, and skills
  • Environment: a configured container template (packages, network access)
  • Session: a running agent instance within an environment, performing a specific task and generating outputs
  • Events: messages exchanged between your application and the agent (user turns, tool results, status updates)

An agent plus an environment gives you a session. You attach your data to it as resources, then drive it by sending events and reading back the stream.

Anthropic handles the sandbox, tool execution, and context management for you. If you need full control over the agent loop and deployment, try the Claude Agent SDK instead.

What you'll learn

By the end of this cookbook you'll be able to:

  • Set up a reusable environment and agent for data analysis
  • Hand the agent a dataset to work with
  • Watch the agent's progress as it runs
  • Download the report and any other files it produced

Prerequisites

Install dependencies:

%%capture
%pip install -q "anthropic>=2.0.0" python-dotenv
from pathlib import Path
from anthropic import Anthropic
from dotenv import load_dotenv, set_key
load_dotenv()
client = Anthropic()
MODEL = "claude-sonnet-5-5"

1. Create an environment

An environment is a reusable container spec. Declaring pandas and plotly here means every session starts with them preinstalled, so the agent can begin analyzing immediately instead of running pip install first.

Networking is unrestricted here so the agent can load plotly from its CDN – but that lets it reach anywhere on the internet, so for production use a host allowlist instead.

env = client.beta.environments.create(
name="cookbook-data-analyst-env",
config={
"type": "cloud",
"networking": {"type": "unrestricted"},
"packages": {
"type": "packages",
"pip": ["pandas", "plotly"],
},
},
)

2. Create the agent

An agent pairs a model with a system prompt and a set of tools. Most of the output quality comes from the system prompt; this one pushes for narrative structure, findings backed by specific figures, and the right pattern for embedding multiple plotly charts in one HTML file.

agent_toolset_20260401 provides eight tools: bash, read, write, edit, glob, grep, web_fetch, and web_search. Here they all run under always_allow, with the two web tools disabled because this analysis is offline.

ANALYST_SYSTEM_PROMPT = """\
You are a senior data analyst producing a publication-quality report.
## Style
- Professional and precise. Let the data speak with concrete numbers.
- Short paragraphs (2-3 sentences) between charts.
- Lead with the most actionable finding.
## Execution
- Write .py scripts and run them with `python3 script.py`.
- Sample large tables (`nrows=` / `.sample()`) instead of loading everything.
- Sanity-check key metrics before building narrative around them.
## Charts
- Build each chart as its own `go.Figure()`, embed with
`fig.to_html(include_plotlyjs=False, full_html=False)`, and load plotly
from the CDN once in <head>.
- Always set `marker_color` and `template='simple_white'`.
## Output
Write a single self-contained `report.html` to /mnt/session/outputs/
with inline CSS, 3+ embedded plotly charts, and a closing section of
actionable recommendations. Confirm "Saved: report.html" when done.
"""
agent = client.beta.agents.create(
name="cookbook-data-analyst",
# Tells Anthropic which cookbook this agent came from. Safe to remove.
metadata={"anthropic_cookbook": "claude-cookbooks/data-analyst-agent"},
model=MODEL,
system=ANALYST_SYSTEM_PROMPT,
tools=[
{
"type": "agent_toolset_20260401",
# default_config applies to every tool in the set;
# entries in configs override specific tools.
"default_config": {
"enabled": True,
"permission_policy": {"type": "always_allow"},
},
"configs": [
{"name": "web_search", "enabled": False},
{"name": "web_fetch", "enabled": False},
],
}
],
)

3. Upload the dataset

The included sample CSV has 50 rows, so the analysis completes in a few minutes. Swap in any CSV (or a zip of CSVs) here; the rest of the flow is identical.

DATA_PATH = Path("example_data/data_analyst_agent/sales_data.csv")
with DATA_PATH.open("rb") as f:
dataset = client.beta.files.upload(file=(DATA_PATH.name, f, "text/csv"))
print(f"Uploaded {DATA_PATH.name} ({dataset.size_bytes} bytes) as {dataset.id}")
Uploaded sales_data.csv (2833 bytes) as file_011CZqKKomgL45BLo2J8K5X9

4. Create a session and send the task

A session binds the agent to the environment and any mounted files. Passing {"type": "agent", "id": ..., "version": ...} reuses the versioned agent you created above. resources mounts the uploaded file at the given absolute path inside the container.

After creating the session, send a user.message event with the task. The agent will start working immediately.

MOUNT_PATH = f"/mnt/session/uploads/{DATA_PATH.name}"
session = client.beta.sessions.create(
environment_id=env.id,
agent={"type": "agent", "id": agent.id, "version": agent.version},
resources=[{"type": "file", "file_id": dataset.id, "mount_path": MOUNT_PATH}],
title="Sales analysis",
)
ANALYSIS_PROMPT = f"""\
Analyze the e-commerce orders in {MOUNT_PATH}.
Columns: order_id, customer_id, product, category, price, quantity,
order_date, region.
Focus on revenue by category and region, repeat-customer behavior, and
one surprising pattern. Produce report.html per your system instructions.
"""
client.beta.sessions.events.send(
session.id,
events=[
{"type": "user.message", "content": [{"type": "text", "text": ANALYSIS_PROMPT}]},
],
)
print(f"Session {session.id} running")
Session sesn_011CZqKKqyPRph9J5khKLn6u running

5. Stream the run

Open the session in the Console under Sessions to watch every event, tool call, and token count live:

Session trace in the Console

The helper below tails the same event stream, printing agent.message text and agent.tool_use calls as they arrive, and returns on session.status_idle.

def wait_for_idle(session_id: str) -> None:
for ev in client.beta.sessions.events.stream(session_id):
t = ev.type
if t == "agent.message":
for block in ev.content:
if block.type == "text":
text = block.text
print(text[:300] + ("..." if len(text) > 300 else ""))
elif t in ("agent.tool_use", "agent.mcp_tool_use"):
print(f" [{ev.name}]")
elif t == "session.status_idle":
return
elif t == "session.status_terminated":
raise RuntimeError(
"Session terminated before going idle. "
f"Trace: https://platform.claude.com/sessions/{session_id}"
)
wait_for_idle(session.id)

6. Retrieve the report

Anything the agent writes to /mnt/session/outputs/ is persisted and surfaced via the Files API with scope_id=<session_id>. Files written elsewhere in the container are not persisted.

The Files API is a separate feature in beta, so to use scope_id here you also need to pass the Managed Agents beta header.

outputs = client.beta.files.list(scope_id=session.id, betas=["managed-agents-2026-04-01"])
for f in outputs.data:
print(f.filename, f.size_bytes)
# The list also includes the mounted input CSV; pick out the report.
report = next((f for f in outputs.data if f.filename == "report.html"), None)
if report is None:
raise RuntimeError(f"report.html not found. Files: {[f.filename for f in outputs.data]}")
content = client.beta.files.download(report.id)
Path("report.html").write_bytes(content.read())
print("Downloaded report.html")
report.html 53728
sales_data.csv 2833
Downloaded report.html

7. Clean up and next steps

You create the agent and environment once and reuse them across runs; you create a new session for each conversation. Now that you have the report, archive this session to release its container. The lines below save the agent and environment IDs to .env so slack_data_bot.ipynb can start new sessions with them.

Warning: make sure .env is listed in .gitignore before running the next cell – never commit it.

client.beta.sessions.archive(session.id)
set_key(".env", "ANALYST_ENV_ID", env.id)
set_key(".env", "ANALYST_AGENT_ID", agent.id)
set_key(".env", "ANALYST_AGENT_VERSION", str(agent.version))
print("Saved ANALYST_ENV_ID, ANALYST_AGENT_ID, ANALYST_AGENT_VERSION to .env")
Saved ANALYST_ENV_ID, ANALYST_AGENT_ID, ANALYST_AGENT_VERSION to .env

You've built and run a data analyst agent end to end: a reusable environment and agent, a session that mounted your CSV, a live event stream, and a downloaded HTML report.

From here:

Was this page helpful?