Claude Cookbook

Build a Slack data analyst bot with Claude Managed Agents

Mention the bot with a CSV to get an analysis report in-thread, with multi-turn follow-ups on the same session.

Charmaine Lee
Charmaine Lee
@charmaine
Published on April 8, 2026
Was this page helpful?

Build a Slack data analyst bot with Claude Managed Agents

Introduction

You'll wrap the agent from data_analyst_agent.ipynb in a Slack bot built with Bolt for Python, Slack's official framework for building apps. Mention the bot with a question and a CSV attachment to get a narrative report posted back to the thread. Follow-up messages continue the same session.

user: @databot what's driving Q1 revenue? [sales.csv]
│
▼
bot uploads the CSV and starts an agent session
│
▼
bot streams the agent's progress back to the thread
│
▼
bot posts the finished report to the thread

What you'll learn

  • Kick off an agent run from a Slack mention
  • Show the agent's progress as thread updates
  • Post the finished report back to the thread
  • Keep the conversation going with follow-up replies

Prerequisites

  1. Run the install cell below.

  2. Create a Slack app: choose Create New App → From a manifest, paste slack_app_manifest.yaml, and install it to your workspace. The manifest enables Socket Mode (Slack delivers events over a WebSocket, so you don't need a public URL) and the required scopes. Then grab two tokens:

    • OAuth & Permissions → copy the Bot User OAuth Token (xoxb-...)
    • Basic Information → App-Level Tokens → generate one with scope connections:write (xapp-...)

    In a channel you want the bot in, run /invite @databot.

  3. Run data_analyst_agent.ipynb, which saves ANALYST_ENV_ID, ANALYST_AGENT_ID, and ANALYST_AGENT_VERSION to .env.

The setup cell below prompts for your Slack tokens and saves them to .env so you don't re-enter them on restart (or add them to .env beforehand to skip the prompt). .env is already in .gitignore – never commit it to version control. If you don't have a Slack workspace handy you can still read through the code – each section explains what it does – but you'll need one to run the bot.

%%capture
%pip install -q "anthropic>=2.0.0" python-dotenv slack_bolt requests markdown-to-mrkdwn
import io
import os
import threading
from getpass import getpass
import requests
from anthropic import Anthropic
from dotenv import load_dotenv, set_key
from markdown_to_mrkdwn import SlackMarkdownConverter
from slack_bolt import App
from slack_bolt.adapter.socket_mode import SocketModeHandler
load_dotenv(override=True)
# Prompt for Slack tokens on first run and save them to .env.
for key in ("SLACK_BOT_TOKEN", "SLACK_APP_TOKEN"):
if not os.environ.get(key):
os.environ[key] = getpass(f"{key}: ")
set_key(".env", key, os.environ[key])
client = Anthropic()
app = App(token=os.environ["SLACK_BOT_TOKEN"])
for key in ("ANALYST_ENV_ID", "ANALYST_AGENT_ID", "ANALYST_AGENT_VERSION"):
if not os.environ.get(key):
raise RuntimeError(f"{key} not set. Run data_analyst_agent.ipynb first.")
# Set these from the IDs saved by the data analyst notebook. Reusing
# the agent and environment avoids re-provisioning on every bot restart.
ANALYST_AGENT = {
"id": os.environ["ANALYST_AGENT_ID"],
"version": int(os.environ["ANALYST_AGENT_VERSION"]),
}
ANALYST_ENV_ID = os.environ["ANALYST_ENV_ID"]
# thread_ts -> session_id, so follow-ups land in the same session.
# Sessions stay open for replies. In production, persist this and
# archive sessions when threads go stale.
thread_sessions: dict[str, str] = {}
mrkdwn = SlackMarkdownConverter()

1. Start a session when the bot is mentioned

Bolt passes an ack callback into every handler; calling it tells Slack the event was received. Slack retries anything not acknowledged within three seconds, so on_mention calls ack() immediately and hands the slow work (file upload, session creation, streaming) to start_analysis on a background thread.

Each mention creates a session you can open in the Console under Sessions to watch the full trace.

@app.event("app_mention")
def on_mention(event, say, ack):
ack()
channel = event["channel"]
thread_ts = event.get("thread_ts") or event["ts"]
# Mention text arrives as "<@BOTID> question"; drop the mention prefix.
question = event["text"].split(">", 1)[-1].strip()
slack_file = (event.get("files") or [None])[0]
say(text="On it. Analyzing now.", thread_ts=thread_ts)
# Run the slow work in a background thread so this handler
# returns within Slack's 3s limit.
threading.Thread(target=start_analysis, args=(channel, thread_ts, question, slack_file)).start()
def start_analysis(channel: str, thread_ts: str, question: str, slack_file: dict | None) -> None:
try:
# If the mention had a file attached, pull it from Slack and
# re-upload to the Anthropic Files API so the session can mount it.
resources = []
if slack_file:
resp = requests.get(
slack_file["url_private"],
headers={"Authorization": f"Bearer {app.client.token}"},
timeout=30,
)
resp.raise_for_status()
mime = slack_file.get("mimetype", "text/csv")
uploaded = client.beta.files.upload(
file=(slack_file["name"], io.BytesIO(resp.content), mime)
)
mount = "/mnt/session/uploads/data.csv"
resources.append({"type": "file", "file_id": uploaded.id, "mount_path": mount})
question += f"\n\nThe data is mounted at {mount}."
# One session per Slack thread. Store the thread coordinates in
# metadata so anyone reading the event stream knows where to reply.
session = client.beta.sessions.create(
environment_id=ANALYST_ENV_ID,
agent={"type": "agent", **ANALYST_AGENT},
resources=resources,
# Titles are capped at 80 chars and can't contain Unicode
# control/format characters (Slack sometimes inserts them).
title="".join(c for c in question if c.isprintable())[:80],
metadata={"slack_channel": channel, "slack_thread_ts": thread_ts},
)
thread_sessions[thread_ts] = session.id
# Send the question as a user.message event. The agent starts
# working immediately; relay_stream posts its progress to the thread.
client.beta.sessions.events.send(
session.id,
events=[{"type": "user.message", "content": [{"type": "text", "text": question}]}],
)
relay_stream(session.id, channel, thread_ts)
except Exception as e:
app.client.chat_postMessage(
channel=channel, thread_ts=thread_ts, text=f"Analysis failed: {type(e).__name__}: {e}"
)

2. Relay progress and results to the thread

The relay_stream function defined below is the bridge between the two APIs: it reads from the Anthropic session event stream and posts to Slack. It loops until the agent goes idle, then posts the final summary and uploads any files the agent wrote.

files.list(scope_id=...) returns every file in the session – both the CSV we uploaded and anything the agent wrote. We filter to downloadable == True so only agent-generated outputs (the report, charts) get posted back to Slack, not the user's own input.

def relay_stream(session_id: str, channel: str, thread_ts: str) -> None:
summary = ""
posted_progress = False
for ev in client.beta.sessions.events.stream(session_id):
t = ev.type
if t == "agent.message":
# Keep the latest text block; it becomes the final summary.
for b in ev.content:
if b.type == "text" and b.text.strip():
summary = b.text
elif t == "agent.tool_use" and not posted_progress:
# Post a one-time progress update when the agent starts
# running commands.
app.client.chat_postMessage(
channel=channel, thread_ts=thread_ts, text="Running analysis..."
)
posted_progress = True
elif t == "session.status_idle":
break
elif t == "session.status_terminated":
trace = f"https://platform.claude.com/sessions/{session_id}"
app.client.chat_postMessage(
channel=channel,
thread_ts=thread_ts,
text=f"Session terminated unexpectedly. Trace: {trace}",
)
return
# Turn is done. Post the summary, then upload any generated files.
if summary:
text = mrkdwn.convert(summary)
if len(text) > 3900: # Slack text limit ~4000 chars
text = text[:3900] + "\n_(truncated)_"
app.client.chat_postMessage(channel=channel, thread_ts=thread_ts, text=text)
outputs = client.beta.files.list(scope_id=session_id, betas=["managed-agents-2026-04-01"])
for f in outputs.data:
if not f.downloadable:
continue
content = client.beta.files.download(f.id).read()
app.client.files_upload_v2(
channel=channel, thread_ts=thread_ts, filename=f.filename, content=content
)

3. Handle follow-ups in the same session

A reply in the thread becomes another turn in the existing session – you don't need to @mention the bot again. The container filesystem and conversation history persist across turns.

def continue_session(session_id: str, channel: str, thread_ts: str, text: str) -> None:
try:
client.beta.sessions.events.send(
session_id,
events=[{"type": "user.message", "content": [{"type": "text", "text": text}]}],
)
relay_stream(session_id, channel, thread_ts)
except Exception as e:
app.client.chat_postMessage(
channel=channel, thread_ts=thread_ts, text=f"Analysis failed: {type(e).__name__}: {e}"
)
@app.event("message")
def on_thread_reply(event, ack):
ack()
thread_ts = event.get("thread_ts")
# Only handle human replies in a thread where we already started
# a session. Skip edits/deletes and other message subtypes.
if event.get("subtype"):
return
if not thread_ts or event.get("bot_id") or thread_ts not in thread_sessions:
return
threading.Thread(
target=continue_session,
args=(thread_sessions[thread_ts], event["channel"], thread_ts, event["text"]),
).start()

4. Run the bot

The cell below connects to Slack and starts listening. It blocks while the bot runs – stop it with the ■ interrupt button when you're done.

In any channel the bot is in, mention it with a CSV attached. It posts progress, then the summary and report.html in the thread:

Slack thread showing the bot's analysis

Reply in-thread to go deeper on the same data.

SocketModeHandler(app, os.environ["SLACK_APP_TOKEN"]).start()

Next steps

You've wrapped the analyst agent in a Slack bot: mentions start a session, the event stream relays progress to the thread, outputs get uploaded, and replies continue the same conversation.

  • Swap the agent's system prompt in data_analyst_agent.ipynb to change its analysis style. Re-running that notebook creates a new agent and saves its ID to .env for the bot to pick up.
  • Persist thread_sessions to a database so conversations survive bot restarts.
  • Move the bot out of this notebook: copy the code to a .py file and deploy it anywhere that can hold a long-lived WebSocket connection.
Was this page helpful?