Claude Cookbook

Manage your organization with the Admin API

Invite users, create workspaces, audit API keys, provision service accounts, and read rate limits with client.beta.organization in the Python SDK.

CJ Avilla
CJ Avilla
@cj-ant
Published on August 26, 2026
Was this page helpful?

Manage your organization with the Admin API

Onboarding a team onto the Claude API means the same Console clicks every time: invite each person, create a workspace, add members, check which API keys exist, and set up an identity for CI. Doing that by hand leaves no record and doesn't scale past a few teams.

The Admin API exposes those controls as REST endpoints under /v1/organizations, and the Python SDK wraps them as client.beta.organization. This notebook onboards a team end to end, audits the organization's API keys along the way, and then removes everything it created.

By the end of this notebook, you'll be able to:

  • Authenticate as an organization admin with an OAuth login or a Console Admin API key
  • Invite users, set organization roles, and create a workspace with members
  • Audit the organization's API keys and read its rate limits
  • Create a service account for automation and grant it workspace access

The same calls work unchanged in a provisioning script or a scheduled audit job.

Prerequisites

  • Python fundamentals, and familiarity with Claude Console organizations, workspaces, and API keys
  • Python 3.11+ and anthropic>=1.1.0, the first release with client.beta.organization
  • A Claude Console organization where you hold the admin, owner, or primary_owner role. The Admin API isn't available for individual accounts.
  • Optional: the ant CLI for the OAuth login path

Authenticate as an admin

API keys scoped to a single workspace can't call the Admin API. It accepts three credentials: an org:admin OAuth token, an Admin API key, and a personal or service account key that isn't scoped to one workspace. This notebook uses the first two, and only organization admins can create either:

CredentialHow to get itCoverage
OAuth token with the org:admin scopeant auth login --profile admin --scope org:adminEvery endpoint in this notebook
Admin API key (sk-ant-admin01-...)Claude Console → Settings → Admin keysEverything except service accounts and workload identity federation

The OAuth login opens a browser, asks you to pick the organization, and stores a refreshable token under ~/.config/anthropic/. The SDK loads it when you construct the client with profile="admin".

To use an Admin API key instead, add ANTHROPIC_ADMIN_API_KEY=sk-ant-admin01-... to a .env file next to this notebook. The setup cell uses the key if it's set and falls back to the OAuth profile otherwise.

%%capture
%pip install -U "anthropic>=1.1.0" python-dotenv
import os
import time
from datetime import UTC, datetime
from itertools import islice
import anthropic
from dotenv import load_dotenv
load_dotenv()
ADMIN_KEY = os.getenv("ANTHROPIC_ADMIN_API_KEY")
# The profile name you passed to `ant auth login --profile`.
PROFILE = os.getenv("ANTHROPIC_PROFILE", "admin")
# Only used to pick which rate limit group to print.
MODEL = "claude-sonnet-5-5"
if ADMIN_KEY:
client = anthropic.Anthropic(api_key=ADMIN_KEY)
else:
client = anthropic.Anthropic(profile=PROFILE)
org = client.beta.organization.retrieve()
auth = "an Admin API key" if ADMIN_KEY else f"OAuth profile {PROFILE!r}"
print(f"Connected to {org.name} ({org.id}) with {auth}")
Connected to Example Org (1f6e8a52-93c4-4d7b-a1e0-5b2c9d8e4f37) with OAuth profile 'admin'

organization.retrieve() calls GET /v1/organizations/me. Check the name before going further: an admin credential is bound to one organization, and every call that follows reads or writes it.

The rest of the notebook names what it creates after one team, so you can spot it in the Console.

RUN_ID = datetime.now(UTC).strftime("%Y%m%d-%H%M%S")
TEAM = f"research-{RUN_ID}"
print(TEAM)
research-20260826-180659

Invite teammates and set roles

An invite emails the recipient a sign-up link and records the role they get when they accept. For Console organizations the API accepts user, developer, billing, and claude_code_user. The admin role can only be granted in the Console.

Start new members as user, which grants Console and playground access without API keys, and promote them when they need more.

An invite sends a real email. Some organizations accept invites only to their own email domain, and an invite to any other domain returns a 400. The next cell defaults to a placeholder address on an existing admin's domain so it runs in any organization. Set INVITE_EMAIL to a teammate's address to try the full flow.

INVITE_EMAIL = os.getenv("INVITE_EMAIL")
if not INVITE_EMAIL:
# Invites to other domains return a 400 in organizations that restrict invite domains.
users = client.beta.organization.users.list(limit=100)
admin = next((u for u in users if u.role in {"admin", "owner", "primary_owner"}), None)
if admin is None:
raise RuntimeError("No admin user to borrow an email domain from. Set INVITE_EMAIL.")
INVITE_EMAIL = f"new.teammate+{RUN_ID}@{admin.email.split('@', 1)[1]}"
invite = client.beta.organization.invites.create(email=INVITE_EMAIL, role="user")
print(f"{invite.id} {invite.email} role={invite.role} status={invite.status}")
print(f"expires {invite.expires_at:%Y-%m-%d}")
invite_015gWxHNr6h6TdRPZTmuCGnn  new.teammate+20260826-180659@example.com  role=user  status=pending
expires 2026-09-16

Invites expire after 21 days. invites.list() returns every invite in the organization with its status, and invites.delete() revokes a pending one.

for inv in client.beta.organization.invites.list(limit=100):
print(f"{inv.email:<45} {inv.role:<16} {inv.status:<9} sent {inv.invited_at:%Y-%m-%d}")
new.teammate+20260826-180659@example.com                 user             pending   sent 2026-08-26

Once someone accepts, they show up in users.list(). The next cell prints the first 10. Filter by email to find one person, then change their role with users.update() or offboard them with users.remove(). Admins can't be removed through the API.

While the invite is pending, the next cell finds no user and skips the promotion, and the membership cell later skips the add. Both run once the invite is accepted.

# Iterating a list call fetches every page, so cap what gets printed.
for user in islice(client.beta.organization.users.list(limit=100), 10):
print(f"{user.email:<45} {user.role:<16} joined {user.added_at:%Y-%m-%d}")
teammate = next(iter(client.beta.organization.users.list(email=INVITE_EMAIL)), None)
if teammate is None:
print(f"\n{INVITE_EMAIL} hasn't accepted yet, nothing to promote")
else:
teammate = client.beta.organization.users.update(teammate.id, role="developer")
print(f"\n{teammate.email} is now {teammate.role}")
ada@example.com                              admin            joined 2026-06-01


new.teammate+20260826-180659@example.com hasn't accepted yet, nothing to promote

Create a workspace for the team

Workspaces partition API keys, spend limits, rate limits, and usage reporting inside one organization. One workspace per team or per environment is the usual layout. tags carry your own metadata, such as a cost center, and come back on every read.

workspace = client.beta.organization.workspaces.create(
name=TEAM,
tags={"team": "research", "cost-center": "4711"},
)
print(workspace.id, workspace.name, workspace.tags)
wrkspc_01JwQvzr7rXLA5AGx3HKfFUJ research-20260826-180659 {'team': 'research', 'cost-center': '4711'}

workspaces.update() changes the name, display color, or tags. Tags merge with what's already there, and setting a tag to None removes it.

workspace = client.beta.organization.workspaces.update(
workspace.id, tags={"env": "sandbox", "cost-center": None}
)
print(workspace.tags)
{'env': 'sandbox', 'team': 'research'}

Organization admins and billing users are implicit members of every workspace and don't appear in members.list(). Everyone else needs an explicit workspace role, such as workspace_user, workspace_developer, or workspace_admin.

members.update() changes a role and members.remove() drops someone from the workspace without touching their organization membership.

if teammate:
client.beta.organization.workspaces.members.add(
workspace.id, user_id=teammate.id, workspace_role="workspace_developer"
)
members = list(client.beta.organization.workspaces.members.list(workspace.id))
print(f"{workspace.name}: {len(members)} explicit member(s)")
for m in members:
print(f" {m.user_id} {m.workspace_role}")
research-20260826-180659: 0 explicit member(s)

Audit API keys

The Admin API lists, renames, deactivates, and archives API keys, but it can't create them: new keys come from the Console only. Use it for a scheduled audit, not for provisioning.

The next cell walks every active key in the organization and flags keys older than MAX_KEY_AGE_DAYS and keys with no expiry.

MAX_KEY_AGE_DAYS = 90
now = datetime.now(UTC)
# The default workspace isn't returned by workspaces.list(), so any ID missing here is it.
workspace_names = {w.id: w.name for w in client.beta.organization.workspaces.list(limit=1000)}
flagged = []
for key in client.beta.organization.api_keys.list(status="active", limit=1000):
if key.scope.type == "workspace":
where = workspace_names.get(key.scope.workspace_id, "Default")
else:
where = "(organization)"
age = (now - key.created_at).days
expires = f"{key.expires_at:%Y-%m-%d}" if key.expires_at else "never"
flags = []
if age > MAX_KEY_AGE_DAYS:
flags.append("old")
if key.expires_at is None:
flags.append("no-expiry")
if flags:
flagged.append(key)
hint = key.partial_key_hint or "-"
print(f"{key.name:<28} {where:<18} {hint:<24}", end=" ")
print(f"{age:>4}d expires {expires:<10} {' '.join(flags)}")
print(f"\n{len(flagged)} key(s) flagged")
backend-prod                 production         sk-ant-api03-R2D...igAA    14d  expires 2027-08-12 
ci-deploy                    production         sk-ant-api03-9xQ...0mAA    14d  expires 2026-12-09 

0 key(s) flagged

Deactivating a key is reversible (status="active" turns it back on). Archiving is not. Leave APPLY = False for a dry run, or set it to True to deactivate the flagged keys.

Read the flagged list first. A key with no expiry is flagged even if it serves production traffic, and a deactivated key starts failing requests immediately.

APPLY = False
if not flagged:
print("no flagged keys, nothing to do")
for key in flagged:
if APPLY:
key = client.beta.organization.api_keys.update(key.id, status="inactive")
print(f"{key.name:<28} -> {key.status}{'' if APPLY else ' (dry run, unchanged)'}")
no flagged keys, nothing to do

Create a service account for automation

A service account is a non-human member of the organization for CI jobs and backend services. It holds an organization role and workspace roles like a person does, so credentials issued to it don't depend on an employee's account. The service account endpoints accept only the org:admin OAuth credential. An Admin API key is rejected here.

name is a slug of lowercase letters, digits, and hyphens, and it must be unique in the organization. The service account endpoints can lag behind creation. An object created a few seconds ago can briefly return 404 from these endpoints, or be missing from a list. Retry on 404 when a call references something you just created, which is what the helper in the next cell does.

# New objects can briefly 404 on the service account endpoints.
def retry_on_not_found(call, attempts: int = 6, delay: float = 5.0):
for attempt in range(attempts):
try:
return call()
except anthropic.NotFoundError:
if attempt == attempts - 1:
raise
time.sleep(delay)
service_account = None
if ADMIN_KEY:
print("Skipped: service account endpoints need the org:admin OAuth credential")
else:
service_account = client.beta.organization.service_accounts.create(
name=f"ci-{TEAM}",
description="Deploy pipeline for the research team",
)
print(service_account.id, service_account.name, service_account.organization_role)
svac_01ABCDEFabcdef0123456789XY ci-research-20260826-180659 developer

Grant it a role in the team workspace, then list its memberships. Every service account is also an implicit workspace_user in the default workspace, and a grant made seconds ago can take a moment to appear in the list.

if service_account:
grant = retry_on_not_found(
lambda: client.beta.organization.service_accounts.workspaces.add(
service_account.id, workspace_id=workspace.id, workspace_role="workspace_developer"
)
)
print(f"granted {grant.workspace_role} in {workspace.name}\n")
for m in client.beta.organization.service_accounts.workspaces.list(service_account.id):
name = workspace.name if m.workspace_id == workspace.id else "Default"
print(f"{name:<28} {m.workspace_role:<22} {'implicit' if m.implicit else 'explicit'}")
granted workspace_developer in research-20260826-180659

Default                      workspace_user         implicit
research-20260826-180659     workspace_developer    explicit

To let a pipeline authenticate as this service account without storing a secret, register your CI provider as a federation issuer and add a rule that maps its OIDC tokens to the account. Workload identity federation covers that setup.

Check rate limits

Rate limits are set per organization. Each group covers a model family or another part of the API, such as batch, files, or web_search. rate_limits.list() returns every group. The next cell prints the group that covers MODEL, which the setup cell defines, plus the groups that aren't tied to a model.

for rl in client.beta.organization.rate_limits.list():
if rl.group_type == "model_group" and MODEL not in (rl.models or []):
continue
label = MODEL if rl.group_type == "model_group" else rl.group_type
limits = ", ".join(f"{limit.type}={limit.value:,}" for limit in rl.limits)
print(f"{label:<18} {limits}")
batch              enqueued_batch_requests=500,000, requests_per_minute=4,000
claude-sonnet-5    input_tokens_per_minute=10,000,000, output_tokens_per_minute=2,000,000, requests_per_minute=10,000

Workspaces inherit those values. An admin can cap a workspace lower in the Console, and workspaces.rate_limits.list() returns only the values that were overridden.

overrides = list(client.beta.organization.workspaces.rate_limits.list(workspace.id))
if not overrides:
print(f"{workspace.name} has no overrides and inherits the organization limits")
for rl in overrides:
print(rl.group_type, rl.models, [(limit.type, limit.value) for limit in rl.limits])
research-20260826-180659 has no overrides and inherits the organization limits

Clean up

Remove what this notebook created. Archiving a workspace is permanent and revokes every API key in it, so double-check workspace.name before running this against a real organization. Archived workspaces don't count toward the 100-workspace limit.

If an earlier cell raised, run this cell by hand. It needs workspace, service_account, and invite from the kernel.

archived = client.beta.organization.workspaces.archive(workspace.id)
print(f"archived workspace {archived.name} at {archived.archived_at:%Y-%m-%d %H:%M}")
if service_account:
retry_on_not_found(
lambda: client.beta.organization.service_accounts.archive(service_account.id)
)
print(f"archived service account {service_account.name}")
# Deleting an accepted invite returns a 400, because that person is a member now.
if client.beta.organization.invites.retrieve(invite.id).status == "pending":
client.beta.organization.invites.delete(invite.id)
print(f"deleted invite for {invite.email}")
else:
print(f"{invite.email} joined the organization, offboard them with users.remove()")
archived workspace research-20260826-180659 at 2026-08-26 18:07
archived service account ci-research-20260826-180659
deleted invite for new.teammate+20260826-180659@example.com

Next steps

You authenticated as an admin, invited a user, created a workspace, gave a service account access to it, audited the organization's API keys, and read its rate limits, all through client.beta.organization.

Related admin surfaces that aren't covered here:

Was this page helpful?