Claude Cookbook

Batch processing with Message Batches API

Process large volumes of Claude requests asynchronously with 50% cost reduction using batches.

Alex Albert
Alex Albert
@alexalbertt
Published on October 8, 2024
Was this page helpful?

Batch Processing with Message Batches API

Message Batches allow you to process large volumes of Messages requests asynchronously and cost-effectively. This cookbook demonstrates how to use the Message Batches API to handle bulk operations while reducing costs by 50%.

In this cookbook, we will demonstrate how to:

  1. Create and submit message batches
  2. Monitor batch processing status
  3. Retrieve and handle batch results
  4. Implement best practices for effective batching

Setup

First, let's set up our environment with the necessary imports:

%pip install anthropic
import time
import anthropic
client = anthropic.Anthropic()
MODEL_NAME = "claude-sonnet-5-5"

Example 1: Basic Batch Processing

Let's start with a simple example that demonstrates creating and monitoring a batch of message requests.

# Prepare a list of questions for batch processing
questions = [
"How do solar panels convert sunlight into electricity?",
"What's the difference between mutual funds and ETFs?",
"What is a pick and roll in basketball?",
"Why do leaves change color in autumn?",
]
# Create batch requests
batch_requests = [
{
"custom_id": f"question-{i}",
"params": {
"model": MODEL_NAME,
"max_tokens": 1024,
"messages": [{"role": "user", "content": question}],
},
}
for i, question in enumerate(questions)
]
# Submit the batch
response = client.beta.messages.batches.create(requests=batch_requests)
print(f"Batch ID: {response.id}")
print(f"Status: {response.processing_status}")
print(f"Created at: {response.created_at}")
Batch ID: msgbatch_01GgqTz9XzriGNHzTSGZsJJ8
Status: in_progress
Created at: 2024-10-08 00:46:30.694748+00:00

Monitoring Batch Progress

Now let's monitor the batch processing status:

def monitor_batch(batch_id, polling_interval=5):
while True:
batch_update = client.beta.messages.batches.retrieve(batch_id)
batch_update_status = batch_update.processing_status
print(batch_update)
print(f"Status: {batch_update_status}")
if batch_update_status == "ended":
return batch_update
time.sleep(polling_interval)
# Monitor our batch
batch_result = monitor_batch(response.id)
print("\nBatch processing complete!")
print("\nRequest counts:")
print(f" Succeeded: {batch_result.request_counts.succeeded}")
print(f" Errored: {batch_result.request_counts.errored}")
print(f" Processing: {batch_result.request_counts.processing}")
print(f" Canceled: {batch_result.request_counts.canceled}")
print(f" Expired: {batch_result.request_counts.expired}")
BetaMessageBatch(id='msgbatch_01GgqTz9XzriGNHzTSGZsJJ8', cancel_initiated_at=None, created_at=datetime.datetime(2024, 10, 8, 0, 46, 30, 694748, tzinfo=datetime.timezone.utc), ended_at=None, expires_at=datetime.datetime(2024, 10, 9, 0, 46, 30, 694748, tzinfo=datetime.timezone.utc), processing_status='in_progress', request_counts=RequestCounts(canceled=0, errored=0, expired=0, processing=4, succeeded=0), results_url=None, type='message_batch')
Status: in_progress
BetaMessageBatch(id='msgbatch_01GgqTz9XzriGNHzTSGZsJJ8', cancel_initiated_at=None, created_at=datetime.datetime(2024, 10, 8, 0, 46, 30, 694748, tzinfo=datetime.timezone.utc), ended_at=None, expires_at=datetime.datetime(2024, 10, 9, 0, 46, 30, 694748, tzinfo=datetime.timezone.utc), processing_status='in_progress', request_counts=RequestCounts(canceled=0, errored=0, expired=0, processing=4, succeeded=0), results_url=None, type='message_batch')
Status: in_progress
BetaMessageBatch(id='msgbatch_01GgqTz9XzriGNHzTSGZsJJ8', cancel_initiated_at=None, created_at=datetime.datetime(2024, 10, 8, 0, 46, 30, 694748, tzinfo=datetime.timezone.utc), ended_at=None, expires_at=datetime.datetime(2024, 10, 9, 0, 46, 30, 694748, tzinfo=datetime.timezone.utc), processing_status='in_progress', request_counts=RequestCounts(canceled=0, errored=0, expired=0, processing=4, succeeded=0), results_url=None, type='message_batch')
Status: in_progress
BetaMessageBatch(id='msgbatch_01GgqTz9XzriGNHzTSGZsJJ8', cancel_initiated_at=None, created_at=datetime.datetime(2024, 10, 8, 0, 46, 30, 694748, tzinfo=datetime.timezone.utc), ended_at=datetime.datetime(2024, 10, 8, 0, 46, 47, 283392, tzinfo=TzInfo(UTC)), expires_at=datetime.datetime(2024, 10, 9, 0, 46, 30, 694748, tzinfo=datetime.timezone.utc), processing_status='ended', request_counts=RequestCounts(canceled=0, errored=0, expired=0, processing=0, succeeded=4), results_url='https://api.anthropic.com/v1/messages/batches/msgbatch_01GgqTz9XzriGNHzTSGZsJJ8/results', type='message_batch')
Status: ended

Batch processing complete!

Request counts:
  Succeeded: 4
  Errored: 0
  Processing: 0
  Canceled: 0
  Expired: 0

Retrieving Results

Once the batch is complete, we can retrieve and process the results:

def process_results(batch_id):
# First get the batch status
batch = client.beta.messages.batches.retrieve(batch_id)
print(f"\nBatch {batch.id} Summary:")
print(f"Status: {batch.processing_status}")
print(f"Created: {batch.created_at}")
print(f"Ended: {batch.ended_at}")
print(f"Expires: {batch.expires_at}")
if batch.processing_status == "ended":
print("\nIndividual Results:")
for result in client.beta.messages.batches.results(batch_id):
print(f"\nResult for {result.custom_id}:")
print(f"Status: {result.result.type}")
if result.result.type == "succeeded":
# The message can start with a thinking block, so read the text block.
text = next(b.text for b in result.result.message.content if b.type == "text")
print(f"Content: {text[:200]}...")
elif result.result.type == "errored":
print("Request errored")
elif result.result.type == "canceled":
print("Request was canceled")
elif result.result.type == "expired":
print("Request expired")
# Example usage:
batch_status = monitor_batch(response.id)
if batch_status.processing_status == "ended":
process_results(batch_status.id)
BetaMessageBatch(id='msgbatch_01GgqTz9XzriGNHzTSGZsJJ8', cancel_initiated_at=None, created_at=datetime.datetime(2024, 10, 8, 0, 46, 30, 694748, tzinfo=datetime.timezone.utc), ended_at=datetime.datetime(2024, 10, 8, 0, 46, 47, 283392, tzinfo=TzInfo(UTC)), expires_at=datetime.datetime(2024, 10, 9, 0, 46, 30, 694748, tzinfo=datetime.timezone.utc), processing_status='ended', request_counts=RequestCounts(canceled=0, errored=0, expired=0, processing=0, succeeded=4), results_url='https://api.anthropic.com/v1/messages/batches/msgbatch_01GgqTz9XzriGNHzTSGZsJJ8/results', type='message_batch')
Status: ended

Batch msgbatch_01GgqTz9XzriGNHzTSGZsJJ8 Summary:
Status: ended
Created: 2024-10-08 00:46:30.694748+00:00
Ended: 2024-10-08 00:46:47.283392+00:00
Expires: 2024-10-09 00:46:30.694748+00:00

Individual Results:

Result for question-0:
Status: succeeded
Content: Solar panels convert sunlight into electricity through a process called the photovoltaic effect. Here's a step-by-step explanation of how this works:

1. Solar panel composition:
Solar panels are made...

Result for question-1:
Status: succeeded
Content: Mutual funds and ETFs (Exchange-Traded Funds) are both popular investment vehicles that allow investors to diversify their portfolios, but they have several key differences:

1. Trading:
- Mutual fund...

Result for question-2:
Status: succeeded
Content: A pick and roll, also known as a screen and roll, is a fundamental offensive play in basketball involving two players. Here's how it works:

1. The ball handler (usually a guard) has possession of the...

Result for question-3:
Status: succeeded
Content: Leaves change color in autumn due to a combination of factors, primarily related to changes in temperature, daylight, and the tree's biological processes. Here's a breakdown of why this happens:

1. C...

Example 2: Advanced Batch Processing for Different Message Types

This example demonstrates more advanced usage, including error handling and processing different types of requests in a single batch including a simple message, a message with a system prompt, a multi-turn message, and a message with an image.

import base64
def create_complex_batch():
# Get base64 encoded image
def get_base64_encoded_image(image_path):
with open(image_path, "rb") as image_file:
binary_data = image_file.read()
base_64_encoded_data = base64.b64encode(binary_data)
base64_string = base_64_encoded_data.decode("utf-8")
return base64_string
# Mix of different request types
batch_requests = [
{
"custom_id": "simple-question",
"params": {
"model": MODEL_NAME,
"max_tokens": 1024,
"messages": [{"role": "user", "content": "What is quantum computing?"}],
},
},
{
"custom_id": "image-analysis",
"params": {
"model": MODEL_NAME,
"max_tokens": 1024,
"messages": [
{
"role": "user",
"content": [
{
"type": "image",
"source": {
"type": "base64",
"media_type": "image/jpeg",
"data": get_base64_encoded_image(
"../images/sunset-dawn-nature-mountain-preview.jpg"
),
},
},
{
"type": "text",
"text": "Describe this mountain landscape. What time of day does it appear to be, and what weather conditions do you observe?",
},
],
}
],
},
},
{
"custom_id": "system-prompt",
"params": {
"model": MODEL_NAME,
"max_tokens": 1024,
"system": "You are a helpful science teacher.",
"messages": [{"role": "user", "content": "Explain gravity to a 5-year-old."}],
},
},
{
"custom_id": "multi-turn",
"params": {
"model": MODEL_NAME,
"max_tokens": 1024,
"messages": [
{"role": "user", "content": "What is DNA?"},
{
"role": "assistant",
"content": "DNA is like a blueprint for living things...",
},
{"role": "user", "content": "How is DNA copied?"},
],
},
},
]
try:
response = client.beta.messages.batches.create(requests=batch_requests)
return response.id
except Exception as e:
print(f"Error creating batch: {e}")
return None
complex_batch_id = create_complex_batch()
print(f"Complex batch ID: {complex_batch_id}")
Complex batch ID: msgbatch_011FAkvqkL8pEskdyS3xdmNW

Great now let's view the results of the batch:

# Example usage:
batch_status = monitor_batch(complex_batch_id)
if batch_status.processing_status == "ended":
process_results(batch_status.id)
BetaMessageBatch(id='msgbatch_011FAkvqkL8pEskdyS3xdmNW', cancel_initiated_at=None, created_at=datetime.datetime(2024, 10, 8, 0, 23, 58, 507550, tzinfo=datetime.timezone.utc), ended_at=None, expires_at=datetime.datetime(2024, 10, 9, 0, 23, 58, 507550, tzinfo=datetime.timezone.utc), processing_status='in_progress', request_counts=RequestCounts(canceled=0, errored=0, expired=0, processing=4, succeeded=0), results_url=None, type='message_batch')
Status: in_progress
BetaMessageBatch(id='msgbatch_011FAkvqkL8pEskdyS3xdmNW', cancel_initiated_at=None, created_at=datetime.datetime(2024, 10, 8, 0, 23, 58, 507550, tzinfo=datetime.timezone.utc), ended_at=None, expires_at=datetime.datetime(2024, 10, 9, 0, 23, 58, 507550, tzinfo=datetime.timezone.utc), processing_status='in_progress', request_counts=RequestCounts(canceled=0, errored=0, expired=0, processing=4, succeeded=0), results_url=None, type='message_batch')
Status: in_progress
BetaMessageBatch(id='msgbatch_011FAkvqkL8pEskdyS3xdmNW', cancel_initiated_at=None, created_at=datetime.datetime(2024, 10, 8, 0, 23, 58, 507550, tzinfo=datetime.timezone.utc), ended_at=None, expires_at=datetime.datetime(2024, 10, 9, 0, 23, 58, 507550, tzinfo=datetime.timezone.utc), processing_status='in_progress', request_counts=RequestCounts(canceled=0, errored=0, expired=0, processing=4, succeeded=0), results_url=None, type='message_batch')
Status: in_progress
BetaMessageBatch(id='msgbatch_011FAkvqkL8pEskdyS3xdmNW', cancel_initiated_at=None, created_at=datetime.datetime(2024, 10, 8, 0, 23, 58, 507550, tzinfo=datetime.timezone.utc), ended_at=None, expires_at=datetime.datetime(2024, 10, 9, 0, 23, 58, 507550, tzinfo=datetime.timezone.utc), processing_status='in_progress', request_counts=RequestCounts(canceled=0, errored=0, expired=0, processing=4, succeeded=0), results_url=None, type='message_batch')
Status: in_progress
BetaMessageBatch(id='msgbatch_011FAkvqkL8pEskdyS3xdmNW', cancel_initiated_at=None, created_at=datetime.datetime(2024, 10, 8, 0, 23, 58, 507550, tzinfo=datetime.timezone.utc), ended_at=None, expires_at=datetime.datetime(2024, 10, 9, 0, 23, 58, 507550, tzinfo=datetime.timezone.utc), processing_status='in_progress', request_counts=RequestCounts(canceled=0, errored=0, expired=0, processing=4, succeeded=0), results_url=None, type='message_batch')
Status: in_progress
BetaMessageBatch(id='msgbatch_011FAkvqkL8pEskdyS3xdmNW', cancel_initiated_at=None, created_at=datetime.datetime(2024, 10, 8, 0, 23, 58, 507550, tzinfo=datetime.timezone.utc), ended_at=None, expires_at=datetime.datetime(2024, 10, 9, 0, 23, 58, 507550, tzinfo=datetime.timezone.utc), processing_status='in_progress', request_counts=RequestCounts(canceled=0, errored=0, expired=0, processing=4, succeeded=0), results_url=None, type='message_batch')
Status: in_progress
BetaMessageBatch(id='msgbatch_011FAkvqkL8pEskdyS3xdmNW', cancel_initiated_at=None, created_at=datetime.datetime(2024, 10, 8, 0, 23, 58, 507550, tzinfo=datetime.timezone.utc), ended_at=datetime.datetime(2024, 10, 8, 0, 24, 27, 768229, tzinfo=TzInfo(UTC)), expires_at=datetime.datetime(2024, 10, 9, 0, 23, 58, 507550, tzinfo=datetime.timezone.utc), processing_status='ended', request_counts=RequestCounts(canceled=0, errored=0, expired=0, processing=0, succeeded=4), results_url='https://api.anthropic.com/v1/messages/batches/msgbatch_011FAkvqkL8pEskdyS3xdmNW/results', type='message_batch')
Status: ended

Batch msgbatch_011FAkvqkL8pEskdyS3xdmNW Summary:
Status: ended
Created: 2024-10-08 00:23:58.507550+00:00
Ended: 2024-10-08 00:24:27.768229+00:00
Expires: 2024-10-09 00:23:58.507550+00:00

Individual Results:

Result for simple-question:
Status: succeeded
Content: Quantum computing is an advanced form of computing that uses the principles of quantum mechanics to process information. Unlike classical computers that use bits (0s and 1s) to store and process data,...

Result for image-analysis:
Status: succeeded
Content: This image captures a breathtaking mountain landscape at sunset. The sun is visible as a bright orb just dipping behind the distant mountain ranges, casting a warm golden glow across the entire scene....

Result for system-prompt:
Status: succeeded
Content: Sure! Here's how I might explain gravity to a 5-year-old:

Gravity is like a big invisible hug that the Earth gives to everything on it. It's what keeps us stuck to the ground instead of floating away...

Result for multi-turn:
Status: succeeded
Content: DNA replication is the process by which DNA makes a copy of itself during cell division. Here's a basic overview of how it works:

1. Unwinding: The double helix structure of DNA unwinds, and the two ...
Was this page helpful?