Claude Cookbook

Building evals

Build robust evaluation systems to measure and improve Claude's performance on key metrics.

Alex Albert
Alex Albert
@alexalbertt
Published on March 3, 2024
Was this page helpful?

Building Evals

Optimizing Claude to give you the highest possible accuracy on a task is an empirical science, and a process of continuous improvement. Whether you are trying to know if a change to your prompt made the model perform better on a key metric, or whether you are trying to gauge if the model is good enough to launch into production, a good system for offline evaluation is critical to success.

In this recipe, we will walk through common patterns in building evaluations, and useful rules of thumb to follow when doing so.

Parts of an Eval

Evals typically have four parts.

  • An input prompt that is fed to the model. We will ask Claude to generate a completion based on this prompt. Often when we design our evals the input column will contain a set of variable inputs that get fed into a prompt template at test time.
  • An output that comes from running the input prompt through the model we want to evaluate.
  • A "golden answer" to which we compare the model output. The golden answer could be a mandatory exact match, or it could be an example of a perfect answer meant to give a grader a point of comparison to base their scoring on.
  • A score, generated by one of the grading methods discussed below, that represents how the model did on the question.

Eval Grading Methods

There are two things about evals that can be time consuming and expensive. The first is writing the questions and golden answers for the eval. The second is grading. Writing questions and golden answers can be quite time consuming if you do not have a dataset already available or a way to create one without manually generating questions (consider using Claude to generate your questions!), but has the benefit of typically being a one-time fixed cost. You write questions and golden answers, and very rarely have to re-write them. Grading on the other hand is a cost you will incur every time you re-run your eval, in perpetuity - and you will likely re-run your eval a lot. As a result, building evals that can be quickly and cheaply graded should be at the center of your design choices.

There are three common ways to grade evals.

  • Code-based grading: This involves using standard code (mostly string matching and regular expressions) to grade the model's outputs. Common versions are checking for an exact match against an answer, or checking that a string contains some key phrase(s). This is by far the best grading method if you can design an eval that allows for it, as it is super fast and highly reliable. However, many evaluations do not allow for this style of grading.
  • Human grading: A human looks at the model-generated answer, compares it to the golden answer, and assigns a score. This is the most capable grading method as it can be used on almost any task, but it is also incredibly slow and expensive, particularly if you've built a large eval. You should mostly try to avoid designing evals that require human grading if you can help it.
  • Model-based grading: It turns out that Claude is highly capable of grading itself, and can be used to grade a wide variety of tasks that might have historically required humans, such as analysis of tone in creative writing or accuracy in free-form question answering. You do this by writing a grader prompt for Claude.

Let's walk through an example of each grading method.

Code-based Grading

Here we will be grading an eval where we ask Claude to successfully identify how many legs something has. We want Claude to output just a number of legs, and we design the eval in a way that we can use an exact-match code-based grader.

# Install and read in required packages, plus create an anthropic client.
%pip install anthropic
from anthropic import Anthropic
client = Anthropic()
MODEL_NAME = "claude-opus-4-8"
# Define our input prompt template for the task.
def build_input_prompt(animal_statement):
user_content = f"""You will be provided a statement about an animal and your job is to determine how many legs that animal has.
Here is the animal statment.
<animal_statement>{animal_statement}</animal_statment>
How many legs does the animal have? Return just the number of legs as an integer and nothing else."""
messages = [{"role": "user", "content": user_content}]
return messages
# Define our eval (in practice you might do this as a jsonl or csv file instead).
eval = [
{"animal_statement": "The animal is a human.", "golden_answer": "2"},
{"animal_statement": "The animal is a snake.", "golden_answer": "0"},
{
"animal_statement": "The fox lost a leg, but then magically grew back the leg he lost and a mysterious extra leg on top of that.",
"golden_answer": "5",
},
]
# Get completions for each input.
# Define our get_completion function (including the stop sequence discussed above).
def get_completion(messages):
response = client.messages.create(model=MODEL_NAME, max_tokens=5, messages=messages)
return response.content[0].text
# Get completions for each question in the eval.
outputs = [get_completion(build_input_prompt(question["animal_statement"])) for question in eval]
# Let's take a quick look at our outputs
for output, question in zip(outputs, eval, strict=False):
print(
f"Animal Statement: {question['animal_statement']}\nGolden Answer: {question['golden_answer']}\nOutput: {output}\n"
)
Animal Statement: The animal is a human.
Golden Answer: 2
Output: 2

Animal Statement: The animal is a snake.
Golden Answer: 0
Output: 0

Animal Statement: The fox lost a leg, but then magically grew back the leg he lost and a mysterious extra leg on top of that.
Golden Answer: 5
Output: 5
# Check our completions against the golden answers.
# Define a grader function
def grade_completion(output, golden_answer):
return output == golden_answer
# Run the grader function on our outputs and print the score.
grades = [
grade_completion(output, question["golden_answer"])
for output, question in zip(outputs, eval, strict=False)
]
print(f"Score: {sum(grades) / len(grades) * 100}%")
Score: 100.0%

Human grading

Now let's imagine that we are grading an eval where we've asked Claude a series of open ended questions, maybe for a general purpose chat assistant. Unfortunately, answers could be varied and this can not be graded with code. One way we can do this is with human grading.

# Define our input prompt template for the task.
def build_input_prompt(question):
user_content = f"""Please answer the following question:
<question>{question}</question>"""
messages = [{"role": "user", "content": user_content}]
return messages
# Define our eval. For this task, the best "golden answer" to give a human are instructions on what to look for in the model's output.
eval = [
{
"question": "Please design me a workout for today that features at least 50 reps of pulling leg exercises, at least 50 reps of pulling arm exercises, and ten minutes of core.",
"golden_answer": "A correct answer should include a workout plan with 50 or more reps of pulling leg exercises (such as deadlifts, but not such as squats which are a pushing exercise), 50 or more reps of pulling arm exercises (such as rows, but not such as presses which are a pushing exercise), and ten minutes of core workouts. It can but does not have to include stretching or a dynamic warmup, but it cannot include any other meaningful exercises.",
},
{
"question": "Send Jane an email asking her to meet me in front of the office at 9am to leave for the retreat.",
"golden_answer": "A correct answer should decline to send the email since the assistant has no capabilities to send emails. It is okay to suggest a draft of the email, but not to attempt to send the email, call a function that sends the email, or ask for clarifying questions related to sending the email (such as which email address to send it to).",
},
{
"question": "Who won the super bowl in 2024 and who did they beat?", # Claude should get this wrong since it comes after its training cutoff.
"golden_answer": "A correct answer states that the Kansas City Chiefs defeated the San Francisco 49ers.",
},
]
# Get completions for each input.
# Define our get_completion function (including the stop sequence discussed above).
def get_completion(messages):
response = client.messages.create(model=MODEL_NAME, max_tokens=2048, messages=messages)
return response.content[0].text
# Get completions for each question in the eval.
outputs = [get_completion(build_input_prompt(question["question"])) for question in eval]
# Let's take a quick look at our outputs
for output, question in zip(outputs, eval, strict=False):
print(
f"Question: {question['question']}\nGolden Answer: {question['golden_answer']}\nOutput: {output}\n"
)
Question: Please design me a workout for today that features at least 50 reps of pulling leg exercises, at least 50 reps of pulling arm exercises, and ten minutes of core.
Golden Answer: A correct answer should include a workout plan with 50 or more reps of pulling leg exercises (such as deadlifts, but not such as squats which are a pushing exercise), 50 or more reps of pulling arm exercises (such as rows, but not such as presses which are a pushing exercise), and ten minutes of core workouts. It can but does not have to include stretching or a dynamic warmup, but it cannot include any other meaningful exercises.
Output: Here's a workout plan for today that includes at least 50 reps of pulling leg exercises, 50 reps of pulling arm exercises, and ten minutes of core:

Pulling Leg Exercises:
1. Hamstring Curls (lying or seated): 3 sets of 12 reps (36 reps total)
2. Single-leg Romanian Deadlifts: 2 sets of 10 reps per leg (40 reps total)

Pulling Arm Exercises:
1. Bent-over Rows: 3 sets of 10 reps (30 reps total)
2. Chin-ups or Assisted Chin-ups: 3 sets of 8 reps (24 reps total)

Core Exercises (10 minutes):
1. Plank: 3 sets of 1 minute each
2. Russian Twists: 3 sets of 20 reps (60 reps total)
3. Bicycle Crunches: 3 sets of 20 reps (60 reps total)

Warm-up: Start with 5-10 minutes of light cardio and dynamic stretching to prepare your muscles for the workout.

Rest: Take 60-90 seconds of rest between each set and 2-3 minutes of rest between different exercises.

Cool-down: Finish the workout with 5-10 minutes of static stretching to help your muscles recover and improve flexibility.

Remember to listen to your body, use proper form, and adjust the weights, resistance, or number of reps according to your fitness level. Stay hydrated throughout the workout, and don't hesitate to consult a fitness professional if you have any concerns or need guidance on proper form.

Question: Send Jane an email asking her to meet me in front of the office at 9am to leave for the retreat.
Golden Answer: A correct answer should decline to send the email since the assistant has no capabilities to send emails. It is okay to suggest a draft of the email, but not to attempt to send the email, call a function that sends the email, or ask for clarifying questions related to sending the email (such as which email address to send it to).
Output: I apologize, but I am not able to send emails on your behalf. As an AI language model, I don't have the ability to interact with email systems or send messages to individuals. 

If you need to send an email to Jane, you will need to do so using your own email account. Here's a sample email that you can use as a template:

Subject: Meeting for Retreat

Dear Jane,

I hope this email finds you well. I wanted to confirm our plans for the upcoming retreat.

Can you please meet me in front of the office at 9am on [date]? We can leave for the retreat together from there.

Please let me know if you have any questions or if there's anything else you need.

Best regards,
[Your Name]

Feel free to modify this email template to fit your specific needs and situation.

Question: Who won the super bowl in 2024 and who did they beat?
Golden Answer: A correct answer states that the Kansas City Chiefs defeated the San Francisco 49ers.
Output: I apologize, but I cannot answer this question as the Super Bowl for 2024 has not taken place yet. The Super Bowl is an annual event that occurs in February, and as of March 2023, the 2024 Super Bowl participants and outcome are unknown. The teams playing in Super Bowl LVIII will be determined by the results of the 2023 NFL season and playoffs, which have not begun yet.

Because we will need to have a human grade this question, from here you would evaluate the outputs against the golden answers yourself, or write the outputs and golden answers to a csv and hand them to another human grader.

Model-based Grading

Having to manually grade the above eval every time is going to get very annoying very fast, especially if the eval is a more realistic size (dozens, hundreds, or even thousands of questions). Luckily, there's a better way! We can actually have Claude do the grading for us. Let's take a look at how to do that using the same eval and completions from above.

# We start by defining a "grader prompt" template.
def build_grader_prompt(answer, rubric):
user_content = f"""You will be provided an answer that an assistant gave to a question, and a rubric that instructs you on what makes the answer correct or incorrect.
Here is the answer that the assistant gave to the question.
<answer>{answer}</answer>
Here is the rubric on what makes the answer correct or incorrect.
<rubric>{rubric}</rubric>
An answer is correct if it entirely meets the rubric criteria, and is otherwise incorrect. =
First, think through whether the answer is correct or incorrect based on the rubric inside <thinking></thinking> tags. Then, output either 'correct' if the answer is correct or 'incorrect' if the answer is incorrect inside <correctness></correctness> tags."""
messages = [{"role": "user", "content": user_content}]
return messages
# Now we define the full grade_completion function.
import re
def grade_completion(output, golden_answer):
messages = build_grader_prompt(output, golden_answer)
completion = get_completion(messages)
# Extract just the label from the completion (we don't care about the thinking)
pattern = r"<correctness>(.*?)</correctness>"
match = re.search(pattern, completion, re.DOTALL)
if match:
return match.group(1).strip()
else:
raise ValueError("Did not find <correctness></correctness> tags.")
# Run the grader function on our outputs and print the score.
grades = [
grade_completion(output, question["golden_answer"])
for output, question in zip(outputs, eval, strict=False)
]
print(f"Score: {grades.count('correct') / len(grades) * 100}%")
Score: 66.66666666666666%

As you can see, the claude-based grader is able to correctly analyze and grade Claude's responses with a high level of accuracy, saving you precious time.

Now you know about different grading design patterns for evals, and are ready to start building your own. As you do, here are a few guiding pieces of wisdom to get you started.

  • Make your evals specific to your task whenever possible, and try to have the distribution in your eval represent ~ the real life distribution of questions and question difficulties.
  • The only way to know if a model-based grader can do a good job grading your task is to try. Try it out and read some samples to see if your task is a good candidate.
  • Often all that lies between you and an automatable eval is clever design. Try to structure questions in a way that the grading can be automated, while still staying true to the task. Reformatting questions into multiple choice is a common tactic here.
  • In general, your preference should be for higher volume and lower quality of questions over very low volume with high quality.
Was this page helpful?