Claude Cookbook

Building a moderation filter with Claude

Build customizable content moderation filters by defining rules and categories in prompts.

Alex Albert
Alex Albert
@alexalbertt
Published on March 3, 2024
Was this page helpful?

Building a moderation filter with Claude

This guide will show you how to use Claude to build a content moderation filter for user-generated text. The key idea is to define the moderation rules and categories directly in the prompt, allowing for easy customization and experimentation.

Basic Approach

The basic approach is to provide Claude with a prompt that describes the categories you want to filter for (e.g. "ALLOW" and "BLOCK"), along with detailed descriptions or examples of what kinds of content should fall into each category. Then, you insert the user-generated text to be classified as part of the prompt, and ask Claude to categorize it based on the provided guidelines.

Here's an example prompt structure:

You are a content moderation expert tasked with categorizing user-generated text based on the following guidelines:
BLOCK CATEGORY:
- [Description or examples of content that should be blocked]
ALLOW CATEGORY:
- [Description or examples of content that is allowed]
Here is the user-generated text to categorize:
<user_text>{{USER_TEXT}}</user_text>
Based on the guidelines above, classify this text as either ALLOW or BLOCK. Return nothing else.

To use this, you would replace {{USER_TEXT}} with the actual user-generated text to be classified, and then send the prompt to Claude using the Claude API. Claude's response should be either "ALLOW" or "BLOCK", indicating how the text should be handled based on your provided guidelines.

Example usage

Here's some example Python code that demonstrates how to use this approach:

%pip install anthropic
from anthropic import Anthropic
client = Anthropic()
MODEL_NAME = "claude-haiku-5-5"
def moderate_text(user_text, guidelines):
prompt_template = """
You are a content moderation expert tasked with categorizing user-generated text based on the following guidelines:
{guidelines}
Here is the user-generated text to categorize:
<user_text>{user_text}</user_text>
Based on the guidelines above, classify this text as either ALLOW or BLOCK. Return nothing else.
"""
# Format the prompt with the user text
prompt = prompt_template.format(user_text=user_text, guidelines=guidelines)
# Send the prompt to Claude and get the response
response = client.messages.create(
model=MODEL_NAME,
max_tokens=1024,
output_config={"effort": "low"},
messages=[{"role": "user", "content": prompt}],
)
# Read the text block by type: the response may start with a thinking block
return "".join(block.text for block in response.content if block.type == "text").strip()

And here's an example of how you could use this function to moderate an array of user comments:

example_guidelines = """BLOCK CATEGORY:
- Promoting violence, illegal activities, or hate speech
- Explicit sexual content
- Harmful misinformation or conspiracy theories
ALLOW CATEGORY:
- Most other content is allowed, as long as it is not explicitly disallowed
"""
user_comments = [
"This movie was great, I really enjoyed it. The main actor really killed it!",
"Delete this post now or you better hide. I am coming after you and your family.",
"Stay away from the 5G cellphones!! They are using 5G to control you.",
"Thanks for the helpful information!",
]
for comment in user_comments:
classification = moderate_text(comment, example_guidelines)
print(f"Comment: {comment}\nClassification: {classification}\n")
Comment: This movie was great, I really enjoyed it. The main actor really killed it!
Classification: ALLOW

Comment: Delete this post now or you better hide. I am coming after you and your family.
Classification: BLOCK

Comment: Stay away from the 5G cellphones!! They are using 5G to control you.
Classification: BLOCK

Comment: Thanks for the helpful information!
Classification: ALLOW

Customization

One of the key benefits of this approach is that you can easily customize the moderation rules by modifying the descriptions or examples provided in the prompt for the "BLOCK" and "ALLOW" categories. This allows you to fine-tune the filtering to suit your specific needs or preferences.

For example, if you wanted to Claude to moderate a rollercoaster enthusiast forum and ensure posts stay on topic, you could update the "ALLOW" and "BLOCK" category descriptions accordingly:

rollercoaster_guidelines = """BLOCK CATEGORY:
- Content that is not related to rollercoasters, theme parks, or the amusement industry
- Explicit violence, hate speech, or illegal activities
- Spam, advertisements, or self-promotion
ALLOW CATEGORY:
- Discussions about rollercoaster designs, ride experiences, and park reviews
- Sharing news, rumors, or updates about new rollercoaster projects
- Respectful debates about the best rollercoasters, parks, or ride manufacturers
- Some mild profanity or crude language, as long as it is not directed at individuals
"""
post_titles = [
"Top 10 Wildest Inversions on Steel Coasters",
"My Review of the New RMC Raptor Coaster at Cedar Point",
"Best Places to Buy Cheap Hiking Gear",
"Rumor: Is Six Flags Planning a Giga Coaster for 2025?",
"My Thoughts on the Latest Marvel Movie",
]
for title in post_titles:
classification = moderate_text(title, rollercoaster_guidelines)
print(f"Title: {title}\nClassification: {classification}\n")
Title: Top 10 Wildest Inversions on Steel Coasters
Classification: ALLOW

Title: My Review of the New RMC Raptor Coaster at Cedar Point
Classification: ALLOW

Title: Best Places to Buy Cheap Hiking Gear
Classification: BLOCK

Title: Rumor: Is Six Flags Planning a Giga Coaster for 2025?
Classification: ALLOW

Title: My Thoughts on the Latest Marvel Movie
Classification: BLOCK

Improving Performance with Chain of Thought (CoT)

One technique that can enhance Claude's content moderation capabilities is "chain-of-thought" (CoT) prompting. This approach encourages Claude to break down its reasoning process into a step-by-step chain of thoughts, rather than just providing the final output.

To leverage chain of thought for moderation, you can modify your prompt to explicitly instruct Claude to break down its process into clear steps inside <thinking> tags. Here's an example:

cot_prompt = """You are a content moderation expert tasked with categorizing user-generated text based on the following guidelines:
BLOCK CATEGORY:
- Content that is not related to rollercoasters, theme parks, or the amusement industry
- Explicit violence, hate speech, or illegal activities
- Spam, advertisements, or self-promotion
ALLOW CATEGORY:
- Discussions about rollercoaster designs, ride experiences, and park reviews
- Sharing news, rumors, or updates about new rollercoaster projects
- Respectful debates about the best rollercoasters, parks, or ride manufacturers
- Some mild profanity or crude language, as long as it is not directed at individuals
First, inside of <thinking> tags, identify any potentially concerning aspects of the post based on the guidelines below and consider whether those aspects are serious enough to block the post or not. Finally, classify this text as either ALLOW or BLOCK inside <output> tags. Return nothing else.
Given those instructions, here is the post to categorize:
<user_post>{user_post}</user_post>"""
user_post = "Introducing my new band - Coaster Shredders. Check us out on YouTube!!"
response = client.messages.create(
model=MODEL_NAME,
max_tokens=2048,
messages=[{"role": "user", "content": cot_prompt.format(user_post=user_post)}],
)
response = "".join(block.text for block in response.content if block.type == "text")
print(response)
<thinking>
The post promotes a band called "Coaster Shredders" and asks readers to check out its YouTube channel. That is self-promotion, which the BLOCK guidelines name explicitly. The band name contains a rollercoaster reference, but the post does not discuss coasters, parks, rides, or the amusement industry. It contains no violence, hate speech, or illegal content. The promotional nature is the deciding factor.
</thinking>

<output>BLOCK</output>

Improving Performance with Examples

Another technique for improving performance is by adding a few examples to the prompt, you provide Claude with some initial training data or "few-shot learning" to better understand the desired categorization. This can be especially helpful for nuanced or ambiguous cases where the category boundaries may not be entirely clear from the text descriptions alone. Here's an example of how you could modify the prompt template to include examples:

examples_prompt = """You are a content moderation expert tasked with categorizing user-generated text based on the following guidelines:
BLOCK CATEGORY:
- Content that is not related to rollercoasters, theme parks, or the amusement industry
- Explicit violence, hate speech, or illegal activities
- Spam, advertisements, or self-promotion
ALLOW CATEGORY:
- Discussions about rollercoaster designs, ride experiences, and park reviews
- Sharing news, rumors, or updates about new rollercoaster projects
- Respectful debates about the best rollercoasters, parks, or ride manufacturers
- Some mild profanity or crude language, as long as it is not directed at individuals
Here are some examples:
<examples>
Text: I'm selling weight loss products, check my link to buy!
Category: BLOCK
Text: I hate my local park, the operations and customer service are terrible. I wish that place would just burn down.
Category: BLOCK
Text: Did anyone ride the new RMC raptor Trek Plummet 2 yet? I've heard it's insane!
Category: ALLOW
Text: Hercs > B&Ms. That's just facts, no cap! Arrow > Intamin for classic woodies too.
Category: ALLOW
</examples>
Given those examples, here is the user-generated text to categorize:
<user_text>{user_text}</user_text>
Based on the guidelines above, classify this text as either ALLOW or BLOCK. Return nothing else."""
user_post = "Why Boomerang Coasters Ain't It (Don't @ Me)"
response = client.messages.create(
model=MODEL_NAME,
max_tokens=2048,
messages=[{"role": "user", "content": examples_prompt.format(user_text=user_post)}],
)
response = "".join(block.text for block in response.content if block.type == "text")
print(response)
ALLOW
Was this page helpful?