Claude Cookbook

Generate synthetic test data for your prompt template

Generate synthetic test cases to evaluate and improve your Claude prompt templates effectively.

Anthropic
Anthropic
@Anthropic
Published on August 16, 2024
Was this page helpful?

Generate Synthetic Test Data for Your Prompt Template

Imagine you have a prompt roughly along these lines:

"""Here's some things I want you to analyze:

{{thing1}}

{{thing2}}

These things are [description of things]. Please read them carefully and [do some task]."""

Here we'd call thing1 and thing2 the "variables" -- and you want your prompt to behave well for many different possible values of thing1 and thing2.

How can you test this prompt template? Maybe you have some real-life values you can substitute in. But maybe you don't, or maybe you aren't allowed to test on the ones you do have for privacy reasons. No worries -- Claude can make them up! This cookbook demonstrates how to generate synthetic test data for your prompts using Claude & the Claude API. It includes functions for extracting variables from templates, constructing example blocks, generating test cases, and iteratively refining the results. The benefits of this are twofold:

  1. Prompt Evaluation You can use these test cases to see how Claude will perform on realistic examples.

  2. Prompt Improvement with Multishot Examples Giving Claude examples is perhaps the best way to improve its performance. This notebook can help you generate realistic inputs which is half the battle in getting ideal input/output pairs.

%pip install -q anthropic IPython python-dotenv
import re
import anthropic
from dotenv import load_dotenv
load_dotenv() # reads ANTHROPIC_API_KEY from .env if present
CLIENT = anthropic.Anthropic()
MODEL_NAME = "claude-sonnet-5-5"

Let's start by defining some helper functions that we'll use throughout this notebook.

# First, we have the `extract_variables` function,
# It takes in a prompt template and extracts the double-mustache-bracketed "variables" contained.
def extract_variables(prompt_template):
"""Extract variables from a prompt template."""
pattern = r"{{([^}]+)}}"
variables = re.findall(pattern, prompt_template)
return set(variables)
# Next, we have `construct_variables_names`, which just joins them together connected by newlines.
def construct_variables_names(prompt_template):
"""Construct a string of variable names from a prompt template."""
variables = extract_variables(prompt_template)
return "\n".join(variables)
# The `construct_variables_block` function takes in the list of variables, and constructs a "variables block"
# The variables block might look like this, if the variables were 'animal' and 'topic':
"""
<animal>
[a full, complete, value for the variable "animal"]
</animal>
<topic>
[a full, complete, value for the variable "topic"]
</topic>
"""
def construct_variables_block(prompt_template):
"""Construct a variables block for the synthetic test data prompt."""
variables = extract_variables(prompt_template)
output = ""
for v in variables:
output += f"<{v}>\n"
output += f'[a full, complete, value for the variable "{v}". (You do not need to repeat the variable name inside the tags.)]\n'
output += f"</{v}>\n"
return output.strip()
# `construct_examples` takes a dictionary of {variable: value} and constructs an XML-formatted example.
# E.g. if the dict is
# {'animal': 'cat', 'topic': 'movement patterns'}, then the example would be
"""
<example>
<variables>
<animal>
cat
</animal>
<topic>
movement patterns
</topic>
</variables>
</example>
"""
def construct_example_block(variable_dict):
"""Construct an example block from a dictionary of variables."""
output = "<example>\n<variables>\n"
for k, v in variable_dict.items():
output += f"<{k}>\n{v}\n</{k}>\n"
output = output.strip()
output += "\n</variables>\n</example>"
return output

Prompt Template for Generating the Data

The general idea of these prompt templates is to take a user-submitted prompt template with variables, and construct some values for the variables to fill the template.

There are actually two prompt templates below; one is formatted assuming that the user has already provided example variable values, and one does not assume that.

What they have in common is that both templates start by giving Claude context about the situation, and directing Claude to carefully think through the specs of each variable individually as well as the user-provided prompt template as a whole before outputting the test cases.

# Formatting Prompt Templates for Synthetic Evaluations
# This function prepares the prompt template for generating synthetic test data.
def format_prompt_template_for_synth_evals(prompt_template, examples=None):
"""Format a prompt template for synthetic evaluations."""
synth_test_data_prompt_template_with_example = """<Prompt Template>
{{PROMPT_TEMPLATE}}
</Prompt Template>
Your job is to construct a test case for the prompt template above. This template contains "variables", which are placeholders to be filled in later. In this case, the variables are:
<variables>
{{CONSTRUCT_VARIABLES_NAMES}}
</variables>
Here are the example test cases provided by the user.
<examples>
{{EXAMPLES}}
</examples>
First, in <planning> tags, do the following:
1. Summarize the prompt template. What is the goal of the user who created it?
2. For each variable in <variables>, carefully consider what a paradigmatic, realistic example of that variable would look like. You'll want to note who will be responsible "in prod" for supplying values. Written by a human "end user"? Downloaded from a website? Extracted from a database? Think about things like length, format, and tone in addition to semantic content. Use the examples provided by the user to guide this exercise. The goal is to acquire a sense of the statistical distribution the examples are being drawn from. The example you write should be drawn from that same distribution, but sufficiently different from the examples that it provides additional signal. A tricky balancing act, but I have faith in you.
Once you're done, output a test case for this prompt template with a full, complete, value for each variable. The output format should consist of a tagged block for each variable, with the value inside the block, like the below:
<variables>
{{CONSTRUCT_VARIABLES_BLOCK}}
</variables>"""
synth_test_data_prompt_template_without_example = """<Prompt Template>
{{PROMPT_TEMPLATE}}
</Prompt Template>
Your job is to construct a test case for the prompt template above. This template contains "variables", which are placeholders to be filled in later. In this case, the variables are:
<variables>
{{CONSTRUCT_VARIABLES_NAMES}}
</variables>
First, in <planning> tags, do the following:
1. Summarize the prompt template. What is the goal of the user who created it?
2. For each variable in <variables>, carefully consider what a paradigmatic, realistic example of that variable would look like. You'll want to note who will be responsible "in prod" for supplying values. Written by a human "end user"? Downloaded from a website? Extracted from a database? Think about things like length, format, and tone in addition to semantic content.
Then, output a test case for this prompt template with a full, complete, value for each variable. The output format should consist of a tagged block for each variable, with the value inside the block, like the below:
<variables>
{{CONSTRUCT_VARIABLES_BLOCK}}
</variables>"""
if examples:
examples_block = "\n".join([construct_example_block(example) for example in examples])
return (
synth_test_data_prompt_template_with_example.replace(
"{{PROMPT_TEMPLATE}}", prompt_template
)
.replace("{{CONSTRUCT_VARIABLES_NAMES}}", construct_variables_names(prompt_template))
.replace("{{CONSTRUCT_VARIABLES_BLOCK}}", construct_variables_block(prompt_template))
.replace("{{EXAMPLES}}", examples_block)
)
else:
return (
synth_test_data_prompt_template_without_example.replace(
"{{PROMPT_TEMPLATE}}", prompt_template
)
.replace("{{CONSTRUCT_VARIABLES_NAMES}}", construct_variables_names(prompt_template))
.replace("{{CONSTRUCT_VARIABLES_BLOCK}}", construct_variables_block(prompt_template))
)

Next, another quick helper function for filling in the appropriate prompt template and calling Claude.

def get_test_data(prompt_template, examples, custom_planning=None):
"""Generate test data using the Claude API."""
synth_eval_prompt_ready = format_prompt_template_for_synth_evals(prompt_template, examples)
if custom_planning:
# Hand Claude an edited plan in the user turn so it follows that plan instead of writing
# its own. (custom_planning already includes the <planning></planning> tags.)
synth_eval_prompt_ready += (
"\n\nUse exactly this plan instead of writing your own <planning>:\n"
+ custom_planning
+ "\n\nThen output the <variables> block."
)
messages = [
{
"role": "user",
"content": synth_eval_prompt_ready,
}
]
response = CLIENT.messages.create(
max_tokens=8000,
messages=messages,
model=MODEL_NAME,
)
# The response can start with a thinking block, so read the text block rather than content[0].
message = next(block.text for block in response.content if block.type == "text")
return message
# We'll use this function to sample Claude's response to the filled-in template,
# once we have our example values/test case.
def call_claude_with_template(prompt_template, variables):
"""Call Claude with a filled prompt template."""
filled_template = prompt_template
for var, value in variables.items():
filled_template = filled_template.replace(f"{{{{{var}}}}}", value)
response = CLIENT.messages.create(
max_tokens=8000,
messages=[
{
"role": "user",
"content": filled_template,
}
],
model=MODEL_NAME,
)
# The response can start with a thinking block, so read the text block rather than content[0].
message = next(block.text for block in response.content if block.type == "text")
return message

Now we can start to put the pieces together. To start, enter your prompt template here.

# Replace this with your prompt template!
# Use double-brackets to indicate variables
# Here's an example:
prompt_template = """You are a customer support bot for Acme Corporation.
Here is an FAQ with Acme's relevant policies:
<documents>
{{DOCUMENTS}}
</documents>
Please respond to this customer support question using details from the policies:
<question>
{{QUESTION}}
</question>"""
variables = extract_variables(prompt_template)
print("\nIdentified variables:")
for var in variables:
print(f"- {var}")
Identified variables:
- DOCUMENTS
- QUESTION

Next, if you have any "golden examples" of inputs and ideal outputs, you can enter those. The code is commented out for now.

planning_text = None
USER_EXAMPLES = []
# if input("\nDo you want to provide an example value for your variables? (y/n): ").lower() == 'y':
# example = {}
# for var in variables:
# example[var] = input(f"Enter an example value for {var}: ")
# USER_EXAMPLES.append(example)

Next, we can get the test case generation prompt template filled out with this information, and get a test case!

result = get_test_data(prompt_template, USER_EXAMPLES, planning_text)

Now, let's take a look at both the test case and the planning that Claude used to generate it.

planning_match = re.search(r"<planning>(.*?)</planning>", result, re.DOTALL)
if planning_match and not planning_text:
planning_text = "<planning>\n" + planning_match.group(1).strip() + "\n</planning>"
extracted_variables = {}
for var in variables:
var_match = re.search(f"<{var}>(.*?)</{var}>", result[result.index("<variables>") :], re.DOTALL)
if var_match:
extracted_variables[var] = var_match.group(1).strip()
USER_EXAMPLES.append(extracted_variables)
print("~~~~~~~~~~~\nGenerated test case:\n~~~~~~~~~~~")
for var, value in extracted_variables.items():
print(f"{var}:\n{value}\n")
print("~~~~~~~~~~~\nPlanning:\n~~~~~~~~~~~")
print(planning_text)
~~~~~~~~~~~
Generated test case:
~~~~~~~~~~~
DOCUMENTS:
**Acme Corporation Customer Policies (Last updated: January 2025)**

**1. Returns and Refunds**
- Most items may be returned within 30 days of delivery for a full refund to the original payment method, provided they are unused and in their original packaging.
- Items marked "Final Sale" or "Clearance" cannot be returned or exchanged, but are still covered by our warranty if defective (see Section 3).
- Customers are responsible for return shipping costs unless the item arrived damaged or defective, or we sent the wrong item. In those cases, Acme will provide a prepaid return label.
- Refunds are processed within 5-7 business days after we receive the returned item. Your bank may take an additional 3-5 business days to post the credit.
- Original shipping fees are non-refundable unless the return is due to an Acme error.
- Opened software, digital downloads, and gift cards are not eligible for return.

**2. Shipping**
- Standard shipping (5-8 business days) is free on orders over $50. Orders under $50 have a flat $5.99 shipping fee.
- Expedited shipping (2-3 business days) costs $14.99. Overnight shipping costs $29.99 and must be ordered before 2:00 PM Eastern Time.
- Acme currently ships to the United States and Canada only. International orders are not available at this time.
- Once your order ships, you will receive a confirmation email with a tracking number. Orders typically ship within 1-2 business days of being placed.
- Acme is not responsible for delays caused by carriers, weather, or incorrect shipping addresses provided by the customer.

**3. Warranty**
- All Acme-branded products include a 1-year limited warranty covering defects in materials and workmanship, starting from the date of delivery.
- The warranty does not cover damage from misuse, accidents, unauthorized modifications, or normal wear and tear.
- To make a warranty claim, contact Customer Support with your order number and a description or photo of the issue. Approved claims will be repaired or replaced at Acme's discretion.
- Extended warranties (2 additional years) can be purchased within 30 days of the original purchase for 15% of the item's price.

**4. Order Changes and Cancellations**
- Orders can be modified or canceled within 1 hour of being placed by visiting the "My Orders" page in your account.
- After 1 hour, orders enter processing and can no longer be changed. If the order has not yet shipped, you may contact Customer Support to request a cancellation, but we cannot guarantee it will be successful.
- Once an order has shipped, it cannot be canceled. You may return it according to our Returns policy.

**5. Contact Information**
- Customer Support is available Monday-Friday, 9:00 AM to 8:00 PM Eastern Time, and Saturday, 10:00 AM to 4:00 PM Eastern Time.
- Email: support@acmecorp.example | Phone: 1-800-555-0142 | Live chat available on acmecorp.example during business hours.
- Please have your order number ready when contacting us. Response time for emails is typically within 24 hours.

QUESTION:
Hi, I bought a Roadrunner Blender from you guys about 3 weeks ago during the clearance sale and now the motor makes a burning smell whenever I turn it on. I'd like to send it back for a refund. Also, who pays for the shipping if I send it back? Thanks

~~~~~~~~~~~
Planning:
~~~~~~~~~~~
<planning>
1. **Summary of the prompt template:** The template sets up a customer support chatbot for Acme Corporation. The bot gets an FAQ or policy document set and a customer's question. It should answer using details from those policies. The creator wants accurate, policy-grounded answers that don't invent information. The bot should handle both questions the policies cover and questions they only partly cover or don't cover.

2. **Variables:**

   - **DOCUMENTS:** In production, the company or a developer would supply this, probably pulled from a knowledge base, CMS, or database of policy pages and inserted by a retrieval system or a static config. A realistic value is a set of FAQ entries or policy sections, such as returns, shipping, warranty, and account or payment policies. It should be fairly long (several hundred words), with headings or Q&A format, concrete details (timeframes, fees, conditions, contact info), and a neutral, professional tone. Including a few edge-case details (exceptions, conditions) makes the test case more useful. Acme Corporation is a generic company, so I'll make it a consumer products seller, in the spirit of the cartoon company.

   - **QUESTION:** In production, a human customer would type this into a chat widget or support form. It should be casual, perhaps with a bit of frustration or missing context, and one to a few sentences long. A good test question needs information from more than one policy section and has a wrinkle, such as an item bought on sale or a return outside the window. That checks whether the bot reads the policies carefully instead of just matching keywords. I'll write a question about returning a product that has an exception in the policy, and ask a related follow-up the documents only partly cover.
</planning>

From here, there are a few ways we can go. We could generate more test cases, or we could edit Claude's planning logic. Let's edit Claude's planning logic a little bit. Maybe we know that ACME's documentation uses numbered lines. Some other realistic changes could be:

  • Have Claude tell itself to make the documents longer and more detailed.
  • Have Claude tell itself to make the customer support query more or less formal.
planning_text = planning_text.replace(
"each with a question and answer format",
"each with a question and answer format and associated number.",
)
# You might have slightly different planning text and therefore need to rewrite the replace.

Let's reset our examples, but pass this edited planning text back to Claude. get_test_data appends it to the prompt and tells Claude to follow that plan instead of writing a new one.

USER_EXAMPLES = []
result = get_test_data(prompt_template, USER_EXAMPLES, planning_text)

Now let's see the new results.

# Copied and pasted from a cell above.
planning_match = re.search(r"<planning>(.*?)</planning>", result, re.DOTALL)
if planning_match and not planning_text:
planning_text = "<planning>\n" + planning_match.group(1).strip() + "\n</planning>"
extracted_variables = {}
for var in variables:
var_match = re.search(f"<{var}>(.*?)</{var}>", result[result.index("<variables>") :], re.DOTALL)
if var_match:
extracted_variables[var] = var_match.group(1).strip()
USER_EXAMPLES.append(extracted_variables)
print("~~~~~~~~~~~\nGenerated test case:\n~~~~~~~~~~~")
for var, value in extracted_variables.items():
print(f"{var}:\n{value}\n")
print("~~~~~~~~~~~\nPlanning:\n~~~~~~~~~~~")
print(planning_text)
~~~~~~~~~~~
Generated test case:
~~~~~~~~~~~
DOCUMENTS:
ACME CORPORATION CUSTOMER POLICIES (Last updated: January 2024)

SECTION 1: RETURNS AND REFUNDS

Q: What is Acme's standard return policy?
A: Most items purchased from Acme.com may be returned within 30 days of the delivery date for a full refund, provided they are unused, in their original packaging, and accompanied by proof of purchase. Refunds are issued to the original form of payment within 5-7 business days after we receive and inspect the returned item.

Q: Are there items that cannot be returned?
A: Yes. The following items are final sale and cannot be returned or exchanged: items marked "Clearance" or "Final Sale" at the time of purchase, custom or personalized products, perishable goods, and any product containing explosives (including the Acme Rocket Skates and Acme Dehydrated Boulders when opened). Gift cards are also non-refundable.

Q: Who pays for return shipping?
A: Customers are responsible for return shipping costs unless the item arrived damaged or defective, or we sent the wrong item. In those cases, Acme will email you a prepaid return label. A flat $7.95 restocking fee applies to returns of items over 50 lbs that are not defective.

Q: Can I exchange an item instead of returning it?
A: Yes. Exchanges for a different size, color, or model can be requested within 30 days of delivery. If the new item costs more, you will be charged the difference. If it costs less, the difference will be refunded to your original payment method.

SECTION 2: SHIPPING

Q: What shipping options are available?
A: Standard Shipping (5-8 business days) is $5.99 on orders under $50 and free on orders of $50 or more. Expedited Shipping (2-3 business days) is $14.99. Overnight Shipping is $29.99 and must be ordered before 12:00 PM Pacific Time. We currently ship to the United States and Canada only.

Q: How can I track my order?
A: Once your order ships, you will receive an email with a tracking number and a link to the carrier's website. You can also view tracking information by logging in to your Acme account and selecting "Order History."

Q: What if my package arrives damaged?
A: Contact Customer Support within 14 days of delivery with your order number and photos of the damaged item and packaging. We will send a replacement or issue a full refund, at your choice.

SECTION 3: WARRANTY

Q: Does Acme offer a warranty?
A: All Acme products come with a 90-day limited warranty covering defects in materials and workmanship. The warranty does not cover damage caused by misuse, unauthorized modifications, or normal wear and tear. It also does not cover damage resulting from use near cliffs, canyons, or desert highways. To make a warranty claim, contact Customer Support with your order number and a description of the problem.

Q: Can I extend my warranty?
A: Yes. Acme Protect extends your warranty to 2 years and is available for purchase within 30 days of your original order. Pricing varies by product.

SECTION 4: ACCOUNT AND PAYMENT

Q: What payment methods does Acme accept?
A: We accept Visa, Mastercard, American Express, Discover, PayPal, and Acme Gift Cards. We do not accept checks or money orders.

Q: How do I cancel an order?
A: Orders can be canceled within 2 hours of placement by logging in to your account and selecting "Cancel Order." After that window, the order may have already entered processing, and you will need to wait for delivery and submit a return.

SECTION 5: CONTACT INFORMATION

Customer Support is available Monday-Friday, 8:00 AM-6:00 PM Pacific Time.
Email: support@acme-corp.example
Phone: 1-800-555-0142
Live chat: available on Acme.com during business hours.

QUESTION:
hey, i bought a pair of Acme Rocket Skates about 3 weeks ago and they're way too fast for me lol. i already took them out of the box and tried them once. can i still return them? also i think they were on clearance when i bought them. if i can't return them can i at least get my money back some other way? and who pays for shipping if i send them back

~~~~~~~~~~~
Planning:
~~~~~~~~~~~
<planning>
1. **Summary of the prompt template:** The template sets up a customer support chatbot for Acme Corporation. The bot gets an FAQ or policy document set and a customer's question. It should answer using details from those policies. The creator wants accurate, policy-grounded answers that don't invent information. The bot should handle both questions the policies cover and questions they only partly cover or don't cover.

2. **Variables:**

   - **DOCUMENTS:** In production, the company or a developer would supply this, probably pulled from a knowledge base, CMS, or database of policy pages and inserted by a retrieval system or a static config. A realistic value is a set of FAQ entries or policy sections, such as returns, shipping, warranty, and account or payment policies. It should be fairly long (several hundred words), with headings or Q&A format, concrete details (timeframes, fees, conditions, contact info), and a neutral, professional tone. Including a few edge-case details (exceptions, conditions) makes the test case more useful. Acme Corporation is a generic company, so I'll make it a consumer products seller, in the spirit of the cartoon company.

   - **QUESTION:** In production, a human customer would type this into a chat widget or support form. It should be casual, perhaps with a bit of frustration or missing context, and one to a few sentences long. A good test question needs information from more than one policy section and has a wrinkle, such as an item bought on sale or a return outside the window. That checks whether the bot reads the policies carefully instead of just matching keywords. I'll write a question about returning a product that has an exception in the policy, and ask a related follow-up the documents only partly cover.
</planning>

Great, it did the numbered Q and A!

Let's make another example. This one will use the example we already have, so hopefully it will be interestingly different.

result = get_test_data(prompt_template, USER_EXAMPLES, planning_text)
# Copied and pasted from a cell above.
planning_match = re.search(r"<planning>(.*?)</planning>", result, re.DOTALL)
if planning_match and not planning_text:
planning_text = "<planning>\n" + planning_match.group(1).strip() + "\n</planning>"
extracted_variables = {}
for var in variables:
var_match = re.search(f"<{var}>(.*?)</{var}>", result[result.index("<variables>") :], re.DOTALL)
if var_match:
extracted_variables[var] = var_match.group(1).strip()
USER_EXAMPLES.append(extracted_variables)
print("~~~~~~~~~~~\nGenerated test case:\n~~~~~~~~~~~")
for var, value in extracted_variables.items():
print(f"{var}:\n{value}\n")
print("~~~~~~~~~~~\nPlanning:\n~~~~~~~~~~~")
print(planning_text)
~~~~~~~~~~~
Generated test case:
~~~~~~~~~~~
DOCUMENTS:
ACME CORPORATION CUSTOMER POLICIES (Last updated: March 2024)

SECTION 1: ORDERS AND PAYMENT

Q: What payment methods does Acme accept?
A: We accept Visa, Mastercard, American Express, Discover, PayPal, and Acme Gift Cards. We do not accept personal checks, money orders, or cryptocurrency. Sales tax is calculated at checkout based on your shipping address.

Q: Can I change or cancel my order after placing it?
A: Orders can be changed or canceled within 1 hour of placement by logging in to your Acme account, opening "Order History," and selecting "Edit Order" or "Cancel Order." After 1 hour, orders enter our fulfillment process and can no longer be modified. If you no longer want the item, you may refuse delivery or return it once it arrives, subject to our return policy.

Q: Can I use more than one promo code on an order?
A: No. Only one promotional code may be applied per order. Promo codes cannot be applied to gift cards, Acme Protect plans, or items marked "Clearance."

SECTION 2: SHIPPING AND DELIVERY

Q: What are the shipping options and costs?
A: Standard Shipping (5-8 business days) costs $6.49 for orders under $75 and is free for orders of $75 or more. Two-Day Shipping is $15.99. Overnight Shipping is $31.99 and must be ordered by 11:00 AM Pacific Time on a business day. Orders placed after the cutoff or on weekends ship the next business day.

Q: Do you ship internationally?
A: We currently ship to all 50 U.S. states, Puerto Rico, and Canada. We do not ship to P.O. boxes for orders containing oversized items. International shipping outside these regions is not available at this time.

Q: My tracking says "Delivered" but I don't have my package. What should I do?
A: First, check around your property and with neighbors, as carriers sometimes leave packages in unexpected places. Wait 24 hours, as tracking updates can occasionally be early. If the package has still not arrived, contact Customer Support within 7 days of the "Delivered" date and we will open an investigation with the carrier.

Q: What should I do if my item arrives damaged or incorrect?
A: Contact Customer Support within 10 days of delivery with your order number and photos of the item and its packaging. We will send a replacement at no cost or issue a full refund, whichever you prefer. We will email you a prepaid return label if a return is needed.

SECTION 3: RETURNS AND REFUNDS

Q: What is the standard return policy?
A: Most items may be returned within 45 days of the delivery date for a full refund, provided they are unused, in their original packaging, and accompanied by proof of purchase. Refunds are issued to the original form of payment within 7-10 business days after we receive and inspect the item.

Q: Which items are not eligible for return?
A: The following are final sale: items marked "Clearance" or "Final Sale" at the time of purchase, custom-made or engraved products, perishable items, opened software or digital downloads, and gift cards. Items that have been used or damaged by the customer are also ineligible for refund.

Q: Who pays for return shipping?
A: Customers pay return shipping unless the item was defective, damaged in transit, or sent in error. In those cases, Acme provides a prepaid return label. Items over 40 lbs that are returned for reasons other than a defect are subject to a $9.95 restocking fee, which is deducted from the refund.

Q: Can I get store credit instead of a refund?
A: Yes. If you are within the 45-day return window, you may choose to receive Acme store credit instead of a refund to your original payment method. Store credit is issued as an Acme Gift Card by email within 3 business days of our receiving the return. Store credit does not expire.

SECTION 4: WARRANTY AND REPAIRS

Q: What warranty comes with Acme products?
A: All Acme products include a 1-year limited warranty against defects in materials and workmanship, starting from the delivery date. The warranty does not cover accidental damage, misuse, unauthorized repairs or modifications, commercial use, or normal wear and tear. To start a claim, contact Customer Support with your order number, a description of the problem, and photos or video if possible.

Q: Can I extend my warranty?
A: Yes. Acme Protect extends your coverage to 3 years and also covers accidental damage from handling. It must be purchased within 30 days of your original order. Pricing depends on the product and is shown at checkout.

Q: Do you offer repairs outside of warranty?
A: For many products, yes. Contact Customer Support with your order number to request a repair quote. Repair costs and turnaround times vary by product and are not guaranteed to be less than the cost of a replacement.

SECTION 5: CONTACT INFORMATION

Customer Support hours: Monday-Saturday, 7:00 AM-7:00 PM Pacific Time. Closed on Sundays and major U.S. holidays.
Email: help@acme-corp.example (responses within 1 business day)
Phone: 1-800-555-0187
Live chat: available on Acme.com during support hours.

QUESTION:
Hi, I ordered a pair of Acme Anvil Boots (the heavy ones, they're like 45 lbs I think??) about 5 weeks ago and I've worn them around the house a few times. They're not defective, I just realized I don't like how they feel. I know there's a return window but I'm not sure if I'm still in it. Also if I can return them, would I have to pay for shipping, and is there anything else that'd be taken out of my refund? Last thing, could I get a gift card instead of the money back?

~~~~~~~~~~~
Planning:
~~~~~~~~~~~
<planning>
1. **Summary of the prompt template:** The template sets up a customer support chatbot for Acme Corporation. The bot gets an FAQ or policy document set and a customer's question. It should answer using details from those policies. The creator wants accurate, policy-grounded answers that don't invent information. The bot should handle both questions the policies cover and questions they only partly cover or don't cover.

2. **Variables:**

   - **DOCUMENTS:** In production, the company or a developer would supply this, probably pulled from a knowledge base, CMS, or database of policy pages and inserted by a retrieval system or a static config. A realistic value is a set of FAQ entries or policy sections, such as returns, shipping, warranty, and account or payment policies. It should be fairly long (several hundred words), with headings or Q&A format, concrete details (timeframes, fees, conditions, contact info), and a neutral, professional tone. Including a few edge-case details (exceptions, conditions) makes the test case more useful. Acme Corporation is a generic company, so I'll make it a consumer products seller, in the spirit of the cartoon company.

   - **QUESTION:** In production, a human customer would type this into a chat widget or support form. It should be casual, perhaps with a bit of frustration or missing context, and one to a few sentences long. A good test question needs information from more than one policy section and has a wrinkle, such as an item bought on sale or a return outside the window. That checks whether the bot reads the policies carefully instead of just matching keywords. I'll write a question about returning a product that has an exception in the policy, and ask a related follow-up the documents only partly cover.
</planning>

Still about ACME corporation, but the question is different and so is the knowledge base.

From here, the world is your oyster -- you can generate more test cases by running the code in a loop, edit the planning more, evaluate Claude on these test cases, and put the test cases you make along with golden answers into your prompt as multishot examples.

To get golden answers, you can either write them yourself from scratch, or have Claude write an answer and then edit it to taste. With the advent of prompt caching, there's never been a better time to add tons of examples to your prompt to improve performance.

Was this page helpful?