Claude Cookbook

How to make SQL queries with Claude

Generate SQL queries from natural language questions using Claude with database schema context.

Alex Albert
Alex Albert
@alexalbertt
Published on March 3, 2024
Was this page helpful?

How to make SQL queries with Claude

In this notebook, we'll explore how to use Claude to generate SQL queries based on natural language questions. We'll set up a test database, provide the schema to Claude, and demonstrate how it can understand and translate human language into SQL queries.

Setup

First, let's install the necessary libraries and setup our Anthropic client with our API key.

# Install the necessary libraries
%pip install anthropic
# Import the required libraries
import sqlite3
from anthropic import Anthropic
# Set up the Claude API client
client = Anthropic()
MODEL_NAME = "claude-opus-5-5"

Creating a Test Database

We'll create a test database using SQLite and populate it with sample data:

# Connect to the test database (or create it if it doesn't exist)
conn = sqlite3.connect("test_db.db")
cursor = conn.cursor()
# Create a sample table
cursor.execute("""
CREATE TABLE IF NOT EXISTS employees (
id INTEGER PRIMARY KEY,
name TEXT,
department TEXT,
salary INTEGER
)
""")
# Insert sample data
sample_data = [
(1, "John Doe", "Sales", 50000),
(2, "Jane Smith", "Engineering", 75000),
(3, "Mike Johnson", "Sales", 60000),
(4, "Emily Brown", "Engineering", 80000),
(5, "David Lee", "Marketing", 55000),
]
cursor.executemany("INSERT INTO employees VALUES (?, ?, ?, ?)", sample_data)
conn.commit()

Generating SQL Queries with Claude

Now, let's define a function to send a natural language question to Claude and get the generated SQL query:

# Define a function to send a query to Claude and get the response
def ask_claude(query, schema):
prompt = f"""Here is the schema for a database:
{schema}
Given this schema, can you output a SQL query to answer the following question? Only output the SQL query and nothing else. Do not wrap it in a code block.
Question: {query}
"""
response = client.messages.create(
model=MODEL_NAME, max_tokens=2048, messages=[{"role": "user", "content": prompt}]
)
# The response can start with a thinking block, so read the text block rather than content[0].
sql = next(block.text for block in response.content if block.type == "text").strip()
# Strip a Markdown code fence if the model added one anyway.
return sql.removeprefix("```sql").removeprefix("```").removesuffix("```").strip()

We'll retrieve the database schema and format it as a string:

# Get the database schema
schema = cursor.execute("PRAGMA table_info(employees)").fetchall()
schema_str = (
"CREATE TABLE EMPLOYEES (\n" + "\n".join([f"{col[1]} {col[2]}" for col in schema]) + "\n)"
)
print(schema_str)
CREATE TABLE EMPLOYEES (
id INTEGER
name TEXT
department TEXT
salary INTEGER
)

Now, let's provide an example natural language question and send it to Claude:

# Example natural language question
question = "What are the names and salaries of employees in the Engineering department?"
# Send the question to Claude and get the SQL query
sql_query = ask_claude(question, schema_str)
print(sql_query)
SELECT name, salary
FROM EMPLOYEES
WHERE department = 'Engineering';

Executing the Generated SQL Query

Finally, we'll execute the generated SQL query on our test database and print the results:

# Execute the SQL query and print the results
results = cursor.execute(sql_query).fetchall()
for row in results:
print(row)
('Jane Smith', 75000)
('Emily Brown', 80000)

Don't forget to close the database connection when you're done:

# Close the database connection
conn.close()
Was this page helpful?