Claude Cookbook

"Uploading" PDFs to Claude via the API

Process and summarize PDF documents using Claude API with text extraction and encoding.

Anthropic
Anthropic
@Anthropic
Published on August 15, 2023
Was this page helpful?

"Uploading" PDFs to Claude Via the API

One really nice feature of Claude.ai is the ability to upload PDFs. Let's mock up that feature in a notebook, and then test it out by summarizing a long PDF.

We'll start by installing the Anthropic client and create an instance of it we will use throughout the notebook.

%pip install anthropic
from anthropic import Anthropic
client = Anthropic()
MODEL_NAME = "claude-sonnet-5-5"

We already have a PDF available in the ../multimodal/documents directory. We'll convert the PDF file into base64 encoded bytes. This is the format required for the PDF document block in the Claude API. Note that this type of extraction works for both text and visual elements (like charts and graphs).

import base64
# Start by reading in the PDF and encoding it as base64
file_name = "../multimodal/documents/constitutional-ai-paper.pdf"
with open(file_name, "rb") as pdf_file:
binary_data = pdf_file.read()
base64_encoded_data = base64.standard_b64encode(binary_data)
base64_string = base64_encoded_data.decode("utf-8")

With the paper downloaded and in memory, we can ask Claude to perform various fun tasks with it. We'll pass the document ot the model alongside a simple question.

prompt = """
Please do the following:
1. Summarize the abstract at a kindergarten reading level. (In <kindergarten_abstract> tags.)
2. Write the Methods section as a recipe from the Moosewood Cookbook. (In <moosewood_methods> tags.)
3. Compose a short poem epistolizing the results in the style of Homer. (In <homer_results> tags.)
"""
messages = [
{
"role": 'user',
"content": [
{"type": "document", "source": {"type": "base64", "media_type": "application/pdf", "data": base64_string}},
{"type": "text", "text": prompt}
]
}
]
def get_completion(client, messages):
response = client.messages.create(model=MODEL_NAME, max_tokens=4096, messages=messages)
# The response can start with a thinking block, so read the text block rather than content[0].
return next(block.text for block in response.content if block.type == "text")
completion = get_completion(client, messages)
print(completion)
<kindergarten_abstract>
The scientists wanted to make computer helpers that are nice and don't do bad things. They taught the computer how to check its own work and fix its mistakes without humans having to tell it what's wrong every time. It's like teaching the computer to be its own teacher! They gave the computer some basic rules to follow, like "be kind" and "don't hurt others." Now the computer can answer questions in a helpful way while still being nice and explaining why some things aren't okay to do.
</kindergarten_abstract>

<moosewood_methods>
Constitutional AI Training Stew
A nourishing recipe for teaching computers to be helpful and harmless

Ingredients:
- 1 helpful AI model, pre-trained
- A bundle of constitutional principles
- Several cups of training data
- A dash of human feedback (for helpfulness only)
- Chain-of-thought reasoning, to taste

Method:
1. Begin by gently simmering your pre-trained AI model in a bath of helpful training data until it responds reliably to instructions.

2. In a separate bowl, combine your constitutional principles with some example conversations. Mix well until principles are evenly distributed.

3. Take your helpful AI and ask it to generate responses to challenging prompts. Have it critique its own responses using the constitutional principles, then revise accordingly. Repeat this process 3-4 times until responses are properly seasoned with harmlessness.

4. For the final garnish, add chain-of-thought reasoning and allow the model to explain its decisions step by step.

5. Let rest while training a preference model using AI feedback rather than human labels.

Serves: All users seeking helpful and harmless AI assistance
Cook time: Multiple training epochs
Note: Best results come from consistent application of principles throughout the process
</moosewood_methods>

<homer_results>
O Muse! Sing of the AI that learned to be
Both helpful and harmless, guided by philosophy
Without human labels marking right from wrong
The model learned wisdom, grew capable and strong

Through cycles of critique and thoughtful revision
It mastered the art of ethical decision
Better than models trained by human hand
More transparent in purpose, more clear in command

No longer evasive when faced with hard themes
But engaging with wisdom that thoughtfully deems
What counsel to give, what bounds to maintain
Teaching mortals while keeping its principles plain

Thus did the researchers discover a way
To scale up alignment for use every day
Through constitutional rules and self-guided learning
The path to safe AI they found themselves earning
</homer_results>
Was this page helpful?