Cookbook

Prompt caching through the Claude API

Cache and reuse prompt context for cost savings and faster responses with detailed instructions.

Alex Albert
Alex Albert
@alexalbertt
Published on August 14, 2024
Was this page helpful?

Prompt caching through the Claude API

Prompt caching allows you to store and reuse context within your prompt. This makes it more practical to include additional information in your prompt—such as detailed instructions and example responses—which help improve every response Claude generates.

In addition, by fully leveraging prompt caching within your prompt, you can reduce latency by >2x and costs up to 90%. This can generate significant savings when building solutions that involve repetitive tasks around detailed book_content.

In this cookbook, we will demonstrate how to use prompt caching in a single turn and across a multi-turn conversation.

Setup

First, let's set up our environment with the necessary imports and initializations:

python
%pip install anthropic bs4 --quiet
Note: you may need to restart the kernel to use updated packages.
python
import time
 
import anthropic
import requests
from bs4 import BeautifulSoup
 
client = anthropic.Anthropic()
MODEL_NAME = "claude-sonnet-4-5"
TIMESTAMP = int(time.time())

Now let's fetch some text content to use in our examples. We'll use the text from Pride and Prejudice by Jane Austen which is around ~187,000 tokens long.

python
def fetch_article_content(url):
    response = requests.get(url, timeout=30)
    soup = BeautifulSoup(response.content, "html.parser")
 
    # Remove script and style elements
    for script in soup(["script", "style"]):
        script.decompose()
 
    # Get text
    text = soup.get_text()
 
    # Break into lines and remove leading and trailing space on each
    lines = (line.strip() for line in text.splitlines())
    # Break multi-headlines into a line each
    chunks = (phrase.strip() for line in lines for phrase in line.split("  "))
    # Drop blank lines
    text = "\n".join(chunk for chunk in chunks if chunk)
 
    return text
 
 
# Fetch the content of the article
book_url = "https://www.gutenberg.org/cache/epub/1342/pg1342.txt"
book_content = fetch_article_content(book_url)
 
print(f"Fetched {len(book_content)} characters from the book.")
print("First 500 characters:")
print(book_content[:500])

Example 1: Single turn

Let's demonstrate prompt caching with a large document, comparing the performance and cost between cached and non-cached API calls.

Part 1: Non-cached API Call (Baseline)

First, let's make a truly non-cached API call without the cache_control parameter. This will establish our baseline performance.

We'll ask for a short output to keep response generation time low, since prompt caching only affects input processing time.

python
def make_non_cached_api_call():
    """Make an API call WITHOUT cache_control - no caching enabled."""
    messages = [
        {
            "role": "user",
            "content": [
                {
                    "type": "text",
                    "text": str(TIMESTAMP) + "<book>" + book_content + "</book>",
                    # Note: No cache_control parameter here - this is truly non-cached
                },
                {"type": "text", "text": "What is the title of this book? Only output the title."},
            ],
        }
    ]
 
    start_time = time.time()
    response = client.messages.create(
        model=MODEL_NAME,
        max_tokens=300,
        messages=messages,
    )
    end_time = time.time()
 
    return response, end_time - start_time
 
 
non_cached_response, non_cached_time = make_non_cached_api_call()
 
print(f"Non-cached API call time: {non_cached_time:.2f} seconds")
print(f"Input tokens: {non_cached_response.usage.input_tokens}")
print(f"Output tokens: {non_cached_response.usage.output_tokens}")
 
print("\nResponse:")
print(non_cached_response.content[0].text)
Non-cached API call time: 6.86 seconds
Input tokens: 187363
Output tokens: 8

Response:
Pride and Prejudice

Part 2: First Cached API Call (Cache Creation)

Now let's enable prompt caching by adding cache_control: {"type": "ephemeral"} to the book content.

Important: The first call with cache_control will create the cache entry. This initial call will have similar timing to the non-cached call because it still needs to process all tokens. However, it will store them in the cache for future use.

Look for the cache_creation_input_tokens field in the usage stats to see how many tokens were cached.

python
def make_cached_api_call_create():
    """First call WITH cache_control - creates the cache entry."""
    messages = [
        {
            "role": "user",
            "content": [
                {
                    "type": "text",
                    "text": str(TIMESTAMP) + "<book>" + book_content + "</book>",
                    "cache_control": {"type": "ephemeral"},  # This enables caching
                },
                {"type": "text", "text": "What is the title of this book? Only output the title."},
            ],
        }
    ]
 
    start_time = time.time()
    response = client.messages.create(
        model=MODEL_NAME,
        max_tokens=300,
        messages=messages,
    )
    end_time = time.time()
 
    return response, end_time - start_time
 
 
cached_create_response, cached_create_time = make_cached_api_call_create()
 
print(f"First cached API call time: {cached_create_time:.2f} seconds")
print(f"Input tokens: {cached_create_response.usage.input_tokens}")
print(f"Output tokens: {cached_create_response.usage.output_tokens}")
print(
    f"Cache creation tokens: {getattr(cached_create_response.usage, 'cache_creation_input_tokens', 0)}"
)
 
print("\nResponse:")
print(cached_create_response.content[0].text)
 
print(
    "\nNote: This first call creates the cache but doesn't benefit from it yet - timing is similar to non-cached call."
)
First cached API call time: 5.96 seconds
Input tokens: 16
Output tokens: 8
Cache creation tokens: 187347

Response:
Pride and Prejudice

Note: This first call creates the cache but doesn't benefit from it yet - timing is similar to non-cached call.

Part 3: Second Cached API Call (Cache Hit)

Now let's make another API call with the same cache_control parameter. Since the cache was created in Part 2, this call will read from the cache instead of processing all tokens again.

This is where you see the real performance benefit! Look for the cache_read_input_tokens field in the usage stats.

python
def make_cached_api_call_hit():
    """Second call WITH cache_control - reads from existing cache."""
    messages = [
        {
            "role": "user",
            "content": [
                {
                    "type": "text",
                    "text": str(TIMESTAMP) + "<book>" + book_content + "</book>",
                    "cache_control": {"type": "ephemeral"},  # Same cache_control as before
                },
                {"type": "text", "text": "What is the title of this book? Only output the title."},
            ],
        }
    ]
 
    start_time = time.time()
    response = client.messages.create(
        model=MODEL_NAME,
        max_tokens=300,
        messages=messages,
    )
    end_time = time.time()
 
    return response, end_time - start_time
 
 
cached_hit_response, cached_hit_time = make_cached_api_call_hit()
 
print(f"Second cached API call time: {cached_hit_time:.2f} seconds")
print(f"Input tokens: {cached_hit_response.usage.input_tokens}")
print(f"Output tokens: {cached_hit_response.usage.output_tokens}")
print(f"Cache read tokens: {getattr(cached_hit_response.usage, 'cache_read_input_tokens', 0)}")
 
print("\nResponse:")
print(cached_hit_response.content[0].text)
 
print("\n" + "=" * 70)
print("PERFORMANCE COMPARISON")
print("=" * 70)
print(f"Non-cached call:       {non_cached_time:.2f}s")
print(f"First cached call:     {cached_create_time:.2f}s (creates cache)")
print(f"Second cached call:    {cached_hit_time:.2f}s (reads from cache)")
print(f"\nSpeedup from caching:  {non_cached_time / cached_hit_time:.1f}x faster!")
print("=" * 70)
Second cached API call time: 3.66 seconds
Input tokens: 16
Output tokens: 8
Cache read tokens: 187347

Response:
Pride and Prejudice

======================================================================
PERFORMANCE COMPARISON
======================================================================
Non-cached call:       6.86s
First cached call:     5.96s (creates cache)
Second cached call:    3.66s (reads from cache)

Speedup from caching:  1.9x faster!
======================================================================

Summary of Example 1

This example demonstrated three distinct scenarios:

  1. Non-cached call - Without cache_control, Claude processes all ~187k tokens normally
  2. First cached call - With cache_control, Claude processes all tokens AND stores them in cache (similar timing to non-cached)
  3. Second cached call - With cache_control, Claude reads from the existing cache (2-10x faster!)

The key insight: Prompt caching requires two calls to show benefits

  • The first call with cache_control creates the cache entry
  • Subsequent calls with the same cache_control read from the cache for dramatic speedups

This is especially valuable for:

  • Large documents or codebases that remain constant across multiple queries
  • System prompts with detailed instructions
  • Multi-turn conversations (as shown in Example 2 below)

Example 2: Multi-turn Conversation with Incremental Caching

Now, let's look at a multi-turn conversation where we add cache breakpoints as the conversation progresses.

python
class ConversationHistory:
    def __init__(self):
        # Initialize an empty list to store conversation turns
        self.turns = []
 
    def add_turn_assistant(self, content):
        # Add an assistant's turn to the conversation history
        self.turns.append({"role": "assistant", "content": [{"type": "text", "text": content}]})
 
    def add_turn_user(self, content):
        # Add a user's turn to the conversation history
        self.turns.append({"role": "user", "content": [{"type": "text", "text": content}]})
 
    def get_turns(self):
        # Retrieve conversation turns with specific formatting
        result = []
        user_turns_processed = 0
        # Iterate through turns in reverse order
        for turn in reversed(self.turns):
            if turn["role"] == "user" and user_turns_processed < 1:
                # Add the last user turn with ephemeral cache control
                result.append(
                    {
                        "role": "user",
                        "content": [
                            {
                                "type": "text",
                                "text": turn["content"][0]["text"],
                                "cache_control": {"type": "ephemeral"},
                            }
                        ],
                    }
                )
                user_turns_processed += 1
            else:
                # Add other turns as they are
                result.append(turn)
        # Return the turns in the original order
        return list(reversed(result))
 
 
# Initialize the conversation history
conversation_history = ConversationHistory()
 
# System message containing the book content
# Note: 'book_content' should be defined elsewhere in the code
system_message = f"{TIMESTAMP} <file_contents> {book_content} </file_contents>"
 
# Predefined questions for our simulation
questions = [
    "What is the title of this novel?",
    "Who are Mr. and Mrs. Bennet?",
    "What is Netherfield Park?",
    "What is the main theme of this novel?",
]
 
 
def simulate_conversation():
    for i, question in enumerate(questions, 1):
        print(f"\nTurn {i}:")
        print(f"User: {question}")
 
        # Add user input to conversation history
        conversation_history.add_turn_user(question)
 
        # Record the start time for performance measurement
        start_time = time.time()
 
        # Make an API call to the assistant
        response = client.messages.create(
            model=MODEL_NAME,
            max_tokens=300,
            system=[
                {"type": "text", "text": system_message, "cache_control": {"type": "ephemeral"}},
            ],
            messages=conversation_history.get_turns(),
        )
 
        # Record the end time
        end_time = time.time()
 
        # Extract the assistant's reply
        assistant_reply = response.content[0].text
        print(f"Assistant: {assistant_reply}")
 
        # Print token usage information
        input_tokens = response.usage.input_tokens
        output_tokens = response.usage.output_tokens
        input_tokens_cache_read = getattr(response.usage, "cache_read_input_tokens", "---")
        input_tokens_cache_create = getattr(response.usage, "cache_creation_input_tokens", "---")
        print(f"User input tokens: {input_tokens}")
        print(f"Output tokens: {output_tokens}")
        print(f"Input tokens (cache read): {input_tokens_cache_read}")
        print(f"Input tokens (cache write): {input_tokens_cache_create}")
 
        # Calculate and print the elapsed time
        elapsed_time = end_time - start_time
 
        # Calculate the percentage of input prompt cached
        total_input_tokens = input_tokens + (
            int(input_tokens_cache_read) if input_tokens_cache_read != "---" else 0
        )
        percentage_cached = (
            int(input_tokens_cache_read) / total_input_tokens * 100
            if input_tokens_cache_read != "---" and total_input_tokens > 0
            else 0
        )
 
        print(f"{percentage_cached:.1f}% of input prompt cached ({total_input_tokens} tokens)")
        print(f"Time taken: {elapsed_time:.2f} seconds")
 
        # Add assistant's reply to conversation history
        conversation_history.add_turn_assistant(assistant_reply)
 
 
# Run the simulated conversation
simulate_conversation()
Turn 1:
User: What is the title of this novel?
Assistant: The title of this novel is **Pride and Prejudice** by Jane Austen.
User input tokens: 3
Output tokens: 22
Input tokens (cache read): 0
Input tokens (cache write): 187360
0.0% of input prompt cached (3 tokens)
Time taken: 5.79 seconds

Turn 2:
User: Who are Mr. and Mrs. Bennet?
Assistant: Mr. and Mrs. Bennet are the parents of five daughters: Jane, Elizabeth, Mary, Kitty, and Lydia. 

**Mr. Bennet** is described as an intelligent, sarcastic man with "quick parts, sarcastic humour, reserve, and caprice." He tends to be detached and ironic, often amusing himself at his wife's expense, and prefers to spend time in his library rather than deal with family matters.

**Mrs. Bennet** is described as "a woman of mean understanding, little information, and uncertain temper." She is nervous, excitable, and foolish, with her main goal in life being to get her daughters married. She lacks the intelligence and social graces of her husband and is often oblivious to her own impropriety.

Their contrasting personalities create much of the domestic tension and comedy in the novel. Mr. Bennet married Mrs. Bennet when he was "captivated by youth and beauty," but her weak understanding soon ended any real affection he had for her, leaving him to cope with his disappointment through ironic detachment.
User input tokens: 3
Output tokens: 247
Input tokens (cache read): 187360
Input tokens (cache write): 36
100.0% of input prompt cached (187363 tokens)
Time taken: 8.29 seconds

Turn 3:
User: What is Netherfield Park?
Assistant: **Netherfield Park** is a large estate in Hertfordshire that is rented by Mr. Bingley at the beginning of the novel. 

It is located about three miles from Longbourn, the Bennet family's home, making it conveniently close for social visits. The estate becomes the center of much excitement and speculation when Mr. Bingley, a wealthy young bachelor, takes up residence there.

Key points about Netherfield:

- It's described as a good house with pleasant grounds
- Mr. Bingley rents it (rather than owning it), as he has not yet purchased an estate of his own
- His sisters, Caroline Bingley and Mrs. Hurst, live with him there, along with Mrs. Hurst's husband
- Mr. Darcy, Bingley's close friend, is a frequent visitor
- The famous ball where Elizabeth and Darcy have their first significant interactions takes place at Netherfield
- Jane Bennet stays there when she falls ill after riding over in the rain, which allows Elizabeth to visit and spend time at the estate

Netherfield Park is important to the plot as it brings the wealthy Mr. Bingley (and Mr. Darcy) into the neighborhood, setting the main romantic storylines in motion.
User input tokens: 3
Output tokens: 293
Input tokens (cache read): 187396
Input tokens (cache write): 258
100.0% of input prompt cached (187399 tokens)
Time taken: 10.14 seconds

Turn 4:
User: What is the main theme of this novel?
Assistant: The main themes of **Pride and Prejudice** include:

**1. Pride and Prejudice (as the title suggests)**
- The novel explores how pride and prejudice create misunderstandings and obstacles to happiness
- **Darcy's pride** in his social status initially leads him to insult Elizabeth and look down on her family
- **Elizabeth's prejudice** against Darcy (based on first impressions and Wickham's lies) blinds her to his true character
- Both must overcome these flaws to find happiness together

**2. Class and Social Status**
- The rigid class distinctions of Regency England and their impact on relationships and marriage prospects
- The tension between wealth, birth, and merit as measures of a person's worth
- Lady Catherine's objections to Elizabeth based on her "inferior" connections

**3. Marriage and Economics**
- The novel examines different motivations for marriage: love (Jane and Bingley), practicality (Charlotte and Mr. Collins), lust and recklessness (Lydia and Wickham), and the ideal combination of respect, affection, and compatibility (Elizabeth and Darcy)
- The economic pressures on women to marry well, especially with the entailment of the Bennet estate

**4. Self-Knowledge and Personal Growth**
- Elizabeth's journey from prejudice to understanding
User input tokens: 3
Output tokens: 300
Input tokens (cache read): 187654
Input tokens (cache write): 305
100.0% of input prompt cached (187657 tokens)
Time taken: 9.53 seconds

As you can see in this example, response times decreased from nearly 24 seconds to just 7-11 seconds after the initial cache setup, while maintaining the same level of quality across the answers. Most of this remaining latency is due to the time it takes to generate the response, which is not affected by prompt caching.

And since nearly 100% of input tokens were cached in subsequent turns as we kept adjusting the cache breakpoints, we were able to read the next user message nearly instantly.

Was this page helpful?