Claude Cookbook

Summarizing web page content with Claude Haiku

Fetch and summarize web page content using Claude Haiku via URL extraction.

Alex Albert
Alex Albert
@alexalbertt
Published on March 13, 2024
Was this page helpful?

Summarizing Web Page Content with Claude Haiku

In this recipe, we'll learn how to fetch the content of a web page given its URL and then use Anthropic's Claude API to generate a summary of the page's content.

Let's start by installing the Anthropic library.

Setup

First, let's install the necessary libraries and setup our Anthropic client with our API key.

# Install the necessary libraries
%pip install anthropic
# Import the required libraries
from anthropic import Anthropic
# Set up the Claude API client
client = Anthropic()
MODEL_NAME = "claude-haiku-5-5"

Step 1: Fetching the Web Page Content

First, we need to fetch the content of the web page using the provided URL. We'll use the requests library for this purpose.

import requests
url = "https://en.wikipedia.org/wiki/96th_Academy_Awards"
# Wikimedia asks clients to send an identifying User-Agent; the default python-requests one is refused (403)
headers = {
"User-Agent": "claude-cookbook-example/1.0 (https://github.com/anthropics/claude-cookbooks)"
}
response = requests.get(url, headers=headers, timeout=30)
if response.status_code == 200:
page_content = response.text
else:
print(f"Failed to fetch the web page. Status code: {response.status_code}")
exit(1)

Step 2: Preparing the Input for Claude

Next, we'll prepare the input for the Claude API. We'll create a message that includes the page content and a prompt asking Claude to summarize it.

prompt = (
f"<content>{page_content}</content>Please produce a concise summary of the web page content."
)
messages = [{"role": "user", "content": prompt}]

Step 3: Generating the Summary

Now, we'll call Haiku to generate a summary of the web page content.

response = client.messages.create(model=MODEL_NAME, max_tokens=2048, messages=messages)
# Read the text block by type: the response may start with a thinking block
summary = "".join(block.text for block in response.content if block.type == "text")
print(summary)
**96th Academy Awards (Wikipedia article)**

The 96th Academy Awards ceremony, presented by the Academy of Motion Picture Arts and Sciences, was held on March 10, 2024, at the Dolby Theatre in Hollywood, Los Angeles. It honored films released in 2023 and was hosted by Jimmy Kimmel, his fourth time hosting. The telecast was produced by Raj Kapoor and Katy Mullan, directed by Hamish Hamilton, and aired on ABC.

Key points:

- **Top winners:** *Oppenheimer* won seven awards, including Best Picture and Best Director (Christopher Nolan). *Poor Things* won four, and *The Zone of Interest* won two. *Oppenheimer* also led in nominations with 13, ahead of *Poor Things* (11).
- **Acting:** Cillian Murphy (Best Actor, *Oppenheimer*), Emma Stone (Best Actress, *Poor Things*), Robert Downey Jr. (Best Supporting Actor, *Oppenheimer*), and Da'Vine Joy Randolph (Best Supporting Actress, *The Holdovers*).
- **Other notable wins:** Billie Eilish and Finneas O'Connell won Best Original Song for "What Was I Made For?" from *Barbie*, and *The Zone of Interest* won Best International Feature Film. *Godzilla Minus One* won Best Visual Effects.
- **Records and firsts:** Martin Scorsese became the oldest Best Director nominee, and three Best Picture nominees were directed by women.
- **Ceremony details:** The show started an hour earlier than usual. Presenters and performers included Ryan Gosling performing "I'm Just Ken." The "In Memoriam" segment featured Andrea Bocelli.
- **Controversy:** Jonathan Glazer's acceptance speech about the Israel–Gaza conflict drew praise and criticism, and led to open letters from both supporters and critics.
- **Reception:** The telecast drew about 19.49 million U.S. viewers, a 4% increase over the previous year. It later won four Primetime Emmys.

The page also covers the Governors Awards (held January 9, 2024), the Academy's new Best Picture diversity standards, and box office performance of the nominees.
Was this page helpful?