Claude Cookbook

Sampling responses from Claude beyond the max tokens limit

Generate longer responses beyond max_tokens limit using prefill technique with message continuation.

Anthropic
Anthropic
@Anthropic
Published on May 8, 2024
Was this page helpful?

Sampling Responses from Claude Beyond the Max Tokens Limit

Model note: this notebook uses claude-haiku-4-5, a legacy model, because assistant-message prefill (the continuation technique shown below) is only accepted on Claude Haiku 4.5. All current models (Claude Opus 5.5, Claude Sonnet 5.5, Claude Fable 5.1, and Claude Haiku 5.5) return a 400 for a request that ends with an assistant message. Current models also accept much larger max_tokens values (up to 128K output tokens; see the models overview), so a single request usually suffices. If a response is still cut off on a current model, continue with a new user turn such as "Continue exactly where you left off." rather than an assistant prefill.

This notebook illustrates how to get Claude to give responses longer than the max_tokens limit of a single request by using a prefill with the content of the previous message.

%%capture
%pip install anthropic

First, we'll set max_tokens=4096 and prompt Claude to write something longer than that.

import anthropic
# Reads ANTHROPIC_API_KEY from the environment
client = anthropic.Anthropic()
# See the model note at the top: the prefill continuation below is only accepted on the
# legacy Claude Haiku 4.5; current models, including Claude Haiku 5.5, return a 400 for it.
MODEL_NAME = "claude-haiku-4-5"
message = client.messages.create(
model=MODEL_NAME,
max_tokens=4096,
messages=[
{
"role": "user",
"content": """
Please write five stories. Each should be at least 1000 words. Number the words to make sure you don't lose track. Make each story about a different animal.
Put them in <story_1>, <story_2>, ... tags
""",
},
],
)
[TextBlock(text="<story_1>\n1. Once upon a time, in the vast expanse of the African savanna, there lived a magnificent lion named Mufasa. 2. His golden mane rippled in the warm breeze, and his piercing amber eyes commanded respect from all who laid eyes upon him. 3. Mufasa was the king of the Pride Lands, a realm teeming with diverse wildlife and lush grasslands.\n\n4. As the sun rose each morning, Mufasa would take his daily patrol, surveying his territory with a vigilant gaze. 5. He knew every inch of the Pride Lands, from the towering acacia trees to the winding rivers that sustained life. 6. His powerful roar echoed across the plains, a reminder to all that he was the undisputed ruler of this domain.\n\n7. One day, while leading his pride on a hunt, Mufasa noticed a group of hyenas lurking in the shadows. 8. These scavengers were known for their cunning and ruthlessness, and they posed a constant threat to the delicate balance of the Pride Lands. 9. With a flick of his tail, Mufasa signaled his lionesses to remain alert, ready to defend their territory at any cost.\n\n10. As the days passed, the hyenas grew bolder, encroaching upon the pride's hunting grounds and terrorizing the other animals. 11. Mufasa knew that he had to take decisive action to protect his kingdom. 12. Gathering his strength, he let out a thunderous roar that shook the very foundations of the savanna, a warning to the hyenas to stay away.\n\n13. The hyenas, sensing Mufasa's unwavering determination, retreated for a time, but they were far from defeated. 14. They hatched a devious plan to strike at the heart of the pride, targeting Mufasa's beloved son and heir, Simba. 15. In a harrowing turn of events, Simba found himself caught in a treacherous stampede orchestrated by the hyenas.\n\n16. Mufasa, risking his own life, leapt into the chaos to rescue his son. 17. With unparalleled courage and strength, he fought against the raging herd, shielding Simba from harm. 18. But in a tragic twist of fate, Mufasa was swept away by the relentless stampede, his life tragically cut short.\n\n19. Simba, devastated by the loss of his father, fled the Pride Lands, leaving the kingdom vulnerable to the machinations of the hyenas and their sinister allies. 20. Years passed, and Mufasa's legacy seemed to fade into the distant memory of the pride.\n\n21. However, Mufasa's spirit lived on, guiding Simba from the heavens above. 22. As Simba grew into a formidable lion, he recognized the importance of reclaiming his rightful place as the king of the Pride Lands. 23. With the help of his friends and the wisdom imparted by his father's spirit, Simba embarked on a perilous journey to confront the usurpers and restore balance to the kingdom.\n\n24. In an epic battle against the hyenas and their leader, Simba emerged victorious, honoring his father's memory and taking his rightful place as the new king. 25. As he stood atop Pride Rock, his mane catching the golden rays of the setting sun, Simba vowed to uphold the legacy of Mufasa, ruling with wisdom, courage, and unwavering devotion to the Circle of Life.\n\n26. From that day forward, the Pride Lands flourished under Simba's just and benevolent reign, and the spirit of Mufasa lived on, guiding future generations of lions to protect and cherish the delicate balance of nature. 27. The legend of the brave and noble Mufasa became etched into the hearts of all who called the Pride Lands their home, a testament to the enduring power of a father's love and sacrifice.\n</story_1>\n\n<story_2>\n1. Deep within the lush rainforests of the Amazon, a family of spider monkeys swung gracefully from branch to branch, their long tails providing perfect balance. 2. Among them was Chico, a mischievous and curious young monkey whose insatiable appetite for adventure often landed him in precarious situations.\n\n3. One morning, as the family foraged for succulent fruits and tender leaves, Chico's attention was drawn to a peculiar sight. 4. A group of brightly colored macaws had descended upon a nearby tree, their vibrant plumage a stark contrast against the emerald canopy. 5. Chico had never seen such magnificent creatures before, and his curiosity got the better of him.\n\n6. Ignoring the warnings of his elders, Chico stealthily approached the macaws, his agile movements barely disturbing the foliage around him. 7. As he drew closer, the macaws took notice of the inquisitive monkey and let out a cacophony of squawks and screeches, their wings flapping furiously.\n\n8. Undeterred, Chico continued his approach, his mischievous grin widening with every step. 9. However, his bold actions did not go unnoticed by the macaws' leader, a magnificent scarlet macaw with a regal crest atop his head. 10. With a deafening screech, the leader issued a warning, causing the rest of the flock to take flight in a whirlwind of vibrant colors.\n\n11. Chico, enthralled by the spectacle, leapt from branch to branch, determined to keep up with the macaws. 12. His family watched in horror as he disappeared into the dense foliage, their calls for him to return lost in the symphony of the rainforest.\n\n13. For hours, Chico followed the macaws, his nimble form weaving through the intricate maze of vines and branches. 14. The macaws, sensing a potential threat, led him deeper and deeper into the heart of the rainforest, their flight seemingly effortless.\n\n15. As night fell, Chico found himself utterly lost, surrounded by unfamiliar sights and sounds. 16. The calls of his family had long faded, replaced by the eerie hoots of owls and the rustling of unseen creatures lurking in the shadows.\n\n17. Exhausted and disoriented, Chico curled up on a sturdy branch, his eyes wide with fear. 18. The night passed slowly, every rustle of leaves sending shivers down his spine. 19. As the first rays of dawn filtered through the canopy, Chico realized the gravity of his situation – he was alone, far from the safety of his family.\n\n20. Mustering his courage, Chico set out to retrace his steps, hoping to find familiar landmarks that would guide him home. 21. However, the rainforest proved to be a treacherous labyrinth, each path seeming to lead him further astray.\n\n22. Days turned into weeks, and Chico's once vibrant coat grew matted and dull. 23. He learned to forage for sustenance, relying on his sharp senses and agility to survive in the unforgiving wilderness.\n\n24. Just when all hope seemed lost, Chico's keen ears picked up a familiar sound – the distinct calls of his family. 25. With renewed determination, he followed the calls, his heart pounding with anticipation.\n\n26. Finally, after what seemed like an eternity, Chico emerged from the dense foliage and was greeted by the joyous cries of his kin. 27. Tears of relief streamed down his face as he embraced his family, vowing never again to stray too far from their loving embrace.\n\n28. From that day forward, Chico's adventurous spirit was tempered by wisdom and caution. 29. He understood the importance of staying close to his family, for in the vast and unpredictable rainforest, their unity was their greatest strength. 30. And whenever he heard the distant squawks of macaws, Chico would smile, remembering the fateful encounter that had taught him a valuable lesson about the wonders and perils of the Amazon jungle.\n</story_2>\n\n<story_3>\n1. In the icy depths of the Arctic Ocean, a majestic polar bear named Nanuq prowled the frozen landscape, her powerful paws leaving imprints in the crisp snow. 2. She was the undisputed queen of this unforgiving realm, a master hunter whose keen senses and unwavering determination ensured her survival in the harshest of conditions.\n\n3. As the long Arctic winter dragged on, Nanuq's instincts drove her to seek out the best hunting grounds, where the seals congregated in abundance. 4. With each passing day, her hunger grew more insatiable, fueling her relentless pursuit of prey.\n\n5. One frigid morning, Nanuq caught the scent of a nearby seal colony, her nostrils flaring with anticipation. 6. Silently, she stalked her way across the vast expanse of ice, her movements fluid and calculated. 7. The seals, oblivious to the approaching danger, basked in the pale Arctic sun, their sleek bodies glistening against the snow.\n\n8. Nanuq's powerful jaws began to water as she drew closer, her muscles coiled like springs, ready to strike. 9. In a blur of white fur and razor-sharp claws, she pounced upon her unsuspecting prey, her massive paws pinning the struggling seal to the ice.\n\n10. As the hunt unfolded, a curious sight caught Nanuq's eye – a human vessel, cutting through the icy waters with ease. 11. She had encountered humans before, fearless explorers who ventured into her realm with awe and respect. 12. Yet, this time, something felt different, a sense of foreboding that sent a chill down her spine.\n\n13. In the days that followed, Nanuq witnessed the human presence grow stronger, their machines and equipment encroaching upon her hunting grounds. 14. The once-pristine ice began to fracture and melt, disrupting the delicate balance of the Arctic ecosystem.\n\n15. As the ice retreated, so too did the seals, their traditional breeding and resting grounds disappearing before Nanuq's eyes. 16. Desperate to find sustenance, she ventured farther and farther from her familiar territory, her journey becoming increasingly perilous.\n\n17. One fateful day, Nanuq found herself stranded on a rapidly melting ice floe, her powerful body weakened by hunger and exhaustion. 18. The relentless currents tossed her about, separating her from the few remaining seals in the area.\n\n19. As the sun dipped below the horizon, Nanuq let out a mournful roar, her cry echoing across the vast, empty expanse of water. 20. In that moment, she understood the grave threat facing her kind – the inexorable march of climate change, fueled by human activity, was slowly eroding the very foundations of her Arctic home.\n\n21. With a newfound determination, Nanuq embarked on a perilous journey, swimming for days on end, her powerful strokes cutting through the icy waters. 22. She sought out new hunting grounds, adapting to the ever-changing landscape, her resilience and strength pushing her forward.\n\n23. Along the way, she encountered other polar bears, their stories echoing her own struggles. 24. Together, they formed a formidable pack, united in their fight for survival against the forces of nature and humankind.\n\n25. As the years passed, Nanuq's legacy lived on through her offspring, each generation bearing witness to the rapid transformation of the Arctic. 26. Their once-frozen kingdom was now a vast, open ocean, dotted with shrinking ice floes and the remnants of a world that was slowly slipping away.\n\n27. Yet, even in the face of such adversity, the polar bears remained resolute, their unwavering spirit a testament to the resilience of nature itself. 28. And as Nanuq's descendants gazed out across the ever-changing Arctic, they carried within them the memory of their matriarch, a fierce and noble queen who fought to the very end to preserve the delicate balance of life in the great white north.\n</story_3>\n\n<story_4>\n1. In the heart of the lush Australian outback, a family of kangaroos grazed peacefully on the sun-drenched grasslands. 2. Among them was Kiki, a spirited young joey whose boundless energy and insatiable curiosity often led her into mischievous escapades.\n\n3. One sultry afternoon, as the kangaroo mob rested in the shade of a towering gum tree, Kiki's attention was captured by a strange, slithering creature. 4. Its iridescent scales glistened in the dappled sunlight, and its forked tongue flicked in and out, tasting the warm air.\n\n5. Ignoring the warnings of her elders, Kiki hopped closer, her large feet kicking up clouds of red dust. 6. The snake, sensing the presence of the inquisitive joey, coiled and hissed, its menacing fangs glinting in the sunlight.\n\n7. Undeterred, Kiki continued her approach, her black button nose twitching with excitement. 8. Just as she reached out a paw to touch the serpent, her mother intervened, scooping her up and bounding away to safety.\n\n9. Kiki's curiosity, however, remained unabated. 10. In the days that followed, she became obsessed with the enigmatic snake, spending hours watching it from a safe distance, studying its every move.\n\n11. As the seasons changed and the harsh Australian summer gave way to a cool autumn, Kiki's fascination only grew stronger. 12. She ventured farther and farther from her family, her explorations taking her deep into the rugged outback terrain.\n\n13. One crisp morning, Kiki found herself face-to-face with the snake once more, its hypnotic gaze holding her in place. 14. With a flick of its tongue, the serpent began to slither towards her, its powerful coils rippling across the dusty ground.\n\n15. Kiki's heart raced, her instincts torn between fight and flight. 16. Just as the snake lunged, a booming voice echoed through the bush, startling them both. 17. It was Kiki's father, a powerful buck whose imposing presence commanded respect.\n\n18. With a swift kick of his powerful hind legs, he sent the snake recoiling, its body coiling in defensive strikes. 19. Kiki watched in awe as her father stood his ground, his muscles rippling beneath his sleek coat.\n\n20. In that moment, Kiki understood the true nature of the outback – a land of both beauty and danger, where survival depended on respect for the delicate balance of nature.\n\n21. As the years passed, Kiki's adventurous spirit never waned, but her encounters with the snake had instilled in her a deeper appreciation for the power and resilience of the Australian wildlife.\n\n22. She became a skilled hunter and navigator, her powerful legs propelling her across the vast, sun-baked plains with ease. 23. Her keen senses alerted her to the slightest movements, allowing her to avoid potential threats and seek out the best grazing grounds.\n\n24. And whenever she caught a glimpse of that familiar serpentine form, Kiki would pause, her eyes filled with a mixture of fascination and respect. 25. For in the harsh and unforgiving outback, every creature played a vital role in the intricate web of life.\n\n26. As the seasons cycled and the kangaroo mob grew, Kiki passed on her hard-earned wisdom to the next generation, teaching them the importance of vigilance and respect for the land that sustained them.\n\n27. And on moonlit nights, when the outback came alive with the haunting calls of dingoes and the rustle of nocturnal creatures, Kiki would gaze up at the brilliant tapestry of stars, her heart swelling with gratitude for the magnificent world she called home.\n</story_4>\n\n<story_5>\n1. Deep within the lush, emerald canopy of the Amazon rainforest, a vibrant family of toucans made their home. 2. Among them was Zico, a mischievous and curious young toucan whose insatiable appetite for adventure often led him astray.\n\n3. One morning, as the family foraged for succulent fruits and juicy insects, Zico's attention was drawn to a peculiar sight. 4. A group of colorful macaws had descended upon a nearby tree, their vibrant plumage a stark contrast against the verdant foliage.\n\n5. Zico had never encountered such magnificent creatures before, and his curiosity piqued. 6. Ignoring the warnings of his elders, he took flight, his powerful wings carrying him closer to the macaws.\n\n7. As he drew nearer, the macaws took notice of the inquisitive toucan, letting out a cacophony of squawks and screeches. 8. Undeterred, Zico continued his approach, his distinctive beak bobbing with every flap of his wings.\n\n9. Suddenly, the leader of the macaw flock, a magnificent scarlet macaw with a regal crest, took to the air, its wings beating furiously. 10. With a deafening screech, the leader issued a warning, causing the rest of the flock", type='text')]
print(message.stop_reason)
max_tokens

You can see above that Claude stopped sampling because of max_tokens. And you can see below that Claude's message cuts out in the middle of the fifth story.

print(message.content[0].text)
<story_1>
1. Once upon a time, in the vast expanse of the African savanna, there lived a magnificent lion named Mufasa. 2. His golden mane rippled in the warm breeze, and his piercing amber eyes commanded respect from all who laid eyes upon him. 3. Mufasa was the king of the Pride Lands, a realm teeming with diverse wildlife and lush grasslands.

4. As the sun rose each morning, Mufasa would take his daily patrol, surveying his territory with a vigilant gaze. 5. He knew every inch of the Pride Lands, from the towering acacia trees to the winding rivers that sustained life. 6. His powerful roar echoed across the plains, a reminder to all that he was the undisputed ruler of this domain.

7. One day, while leading his pride on a hunt, Mufasa noticed a group of hyenas lurking in the shadows. 8. These scavengers were known for their cunning and ruthlessness, and they posed a constant threat to the delicate balance of the Pride Lands. 9. With a flick of his tail, Mufasa signaled his lionesses to remain alert, ready to defend their territory at any cost.

10. As the days passed, the hyenas grew bolder, encroaching upon the pride's hunting grounds and terrorizing the other animals. 11. Mufasa knew that he had to take decisive action to protect his kingdom. 12. Gathering his strength, he let out a thunderous roar that shook the very foundations of the savanna, a warning to the hyenas to stay away.

13. The hyenas, sensing Mufasa's unwavering determination, retreated for a time, but they were far from defeated. 14. They hatched a devious plan to strike at the heart of the pride, targeting Mufasa's beloved son and heir, Simba. 15. In a harrowing turn of events, Simba found himself caught in a treacherous stampede orchestrated by the hyenas.

16. Mufasa, risking his own life, leapt into the chaos to rescue his son. 17. With unparalleled courage and strength, he fought against the raging herd, shielding Simba from harm. 18. But in a tragic twist of fate, Mufasa was swept away by the relentless stampede, his life tragically cut short.

19. Simba, devastated by the loss of his father, fled the Pride Lands, leaving the kingdom vulnerable to the machinations of the hyenas and their sinister allies. 20. Years passed, and Mufasa's legacy seemed to fade into the distant memory of the pride.

21. However, Mufasa's spirit lived on, guiding Simba from the heavens above. 22. As Simba grew into a formidable lion, he recognized the importance of reclaiming his rightful place as the king of the Pride Lands. 23. With the help of his friends and the wisdom imparted by his father's spirit, Simba embarked on a perilous journey to confront the usurpers and restore balance to the kingdom.

24. In an epic battle against the hyenas and their leader, Simba emerged victorious, honoring his father's memory and taking his rightful place as the new king. 25. As he stood atop Pride Rock, his mane catching the golden rays of the setting sun, Simba vowed to uphold the legacy of Mufasa, ruling with wisdom, courage, and unwavering devotion to the Circle of Life.

26. From that day forward, the Pride Lands flourished under Simba's just and benevolent reign, and the spirit of Mufasa lived on, guiding future generations of lions to protect and cherish the delicate balance of nature. 27. The legend of the brave and noble Mufasa became etched into the hearts of all who called the Pride Lands their home, a testament to the enduring power of a father's love and sacrifice.
</story_1>

<story_2>
1. Deep within the lush rainforests of the Amazon, a family of spider monkeys swung gracefully from branch to branch, their long tails providing perfect balance. 2. Among them was Chico, a mischievous and curious young monkey whose insatiable appetite for adventure often landed him in precarious situations.

3. One morning, as the family foraged for succulent fruits and tender leaves, Chico's attention was drawn to a peculiar sight. 4. A group of brightly colored macaws had descended upon a nearby tree, their vibrant plumage a stark contrast against the emerald canopy. 5. Chico had never seen such magnificent creatures before, and his curiosity got the better of him.

6. Ignoring the warnings of his elders, Chico stealthily approached the macaws, his agile movements barely disturbing the foliage around him. 7. As he drew closer, the macaws took notice of the inquisitive monkey and let out a cacophony of squawks and screeches, their wings flapping furiously.

8. Undeterred, Chico continued his approach, his mischievous grin widening with every step. 9. However, his bold actions did not go unnoticed by the macaws' leader, a magnificent scarlet macaw with a regal crest atop his head. 10. With a deafening screech, the leader issued a warning, causing the rest of the flock to take flight in a whirlwind of vibrant colors.

11. Chico, enthralled by the spectacle, leapt from branch to branch, determined to keep up with the macaws. 12. His family watched in horror as he disappeared into the dense foliage, their calls for him to return lost in the symphony of the rainforest.

13. For hours, Chico followed the macaws, his nimble form weaving through the intricate maze of vines and branches. 14. The macaws, sensing a potential threat, led him deeper and deeper into the heart of the rainforest, their flight seemingly effortless.

15. As night fell, Chico found himself utterly lost, surrounded by unfamiliar sights and sounds. 16. The calls of his family had long faded, replaced by the eerie hoots of owls and the rustling of unseen creatures lurking in the shadows.

17. Exhausted and disoriented, Chico curled up on a sturdy branch, his eyes wide with fear. 18. The night passed slowly, every rustle of leaves sending shivers down his spine. 19. As the first rays of dawn filtered through the canopy, Chico realized the gravity of his situation – he was alone, far from the safety of his family.

20. Mustering his courage, Chico set out to retrace his steps, hoping to find familiar landmarks that would guide him home. 21. However, the rainforest proved to be a treacherous labyrinth, each path seeming to lead him further astray.

22. Days turned into weeks, and Chico's once vibrant coat grew matted and dull. 23. He learned to forage for sustenance, relying on his sharp senses and agility to survive in the unforgiving wilderness.

24. Just when all hope seemed lost, Chico's keen ears picked up a familiar sound – the distinct calls of his family. 25. With renewed determination, he followed the calls, his heart pounding with anticipation.

26. Finally, after what seemed like an eternity, Chico emerged from the dense foliage and was greeted by the joyous cries of his kin. 27. Tears of relief streamed down his face as he embraced his family, vowing never again to stray too far from their loving embrace.

28. From that day forward, Chico's adventurous spirit was tempered by wisdom and caution. 29. He understood the importance of staying close to his family, for in the vast and unpredictable rainforest, their unity was their greatest strength. 30. And whenever he heard the distant squawks of macaws, Chico would smile, remembering the fateful encounter that had taught him a valuable lesson about the wonders and perils of the Amazon jungle.
</story_2>

<story_3>
1. In the icy depths of the Arctic Ocean, a majestic polar bear named Nanuq prowled the frozen landscape, her powerful paws leaving imprints in the crisp snow. 2. She was the undisputed queen of this unforgiving realm, a master hunter whose keen senses and unwavering determination ensured her survival in the harshest of conditions.

3. As the long Arctic winter dragged on, Nanuq's instincts drove her to seek out the best hunting grounds, where the seals congregated in abundance. 4. With each passing day, her hunger grew more insatiable, fueling her relentless pursuit of prey.

5. One frigid morning, Nanuq caught the scent of a nearby seal colony, her nostrils flaring with anticipation. 6. Silently, she stalked her way across the vast expanse of ice, her movements fluid and calculated. 7. The seals, oblivious to the approaching danger, basked in the pale Arctic sun, their sleek bodies glistening against the snow.

8. Nanuq's powerful jaws began to water as she drew closer, her muscles coiled like springs, ready to strike. 9. In a blur of white fur and razor-sharp claws, she pounced upon her unsuspecting prey, her massive paws pinning the struggling seal to the ice.

10. As the hunt unfolded, a curious sight caught Nanuq's eye – a human vessel, cutting through the icy waters with ease. 11. She had encountered humans before, fearless explorers who ventured into her realm with awe and respect. 12. Yet, this time, something felt different, a sense of foreboding that sent a chill down her spine.

13. In the days that followed, Nanuq witnessed the human presence grow stronger, their machines and equipment encroaching upon her hunting grounds. 14. The once-pristine ice began to fracture and melt, disrupting the delicate balance of the Arctic ecosystem.

15. As the ice retreated, so too did the seals, their traditional breeding and resting grounds disappearing before Nanuq's eyes. 16. Desperate to find sustenance, she ventured farther and farther from her familiar territory, her journey becoming increasingly perilous.

17. One fateful day, Nanuq found herself stranded on a rapidly melting ice floe, her powerful body weakened by hunger and exhaustion. 18. The relentless currents tossed her about, separating her from the few remaining seals in the area.

19. As the sun dipped below the horizon, Nanuq let out a mournful roar, her cry echoing across the vast, empty expanse of water. 20. In that moment, she understood the grave threat facing her kind – the inexorable march of climate change, fueled by human activity, was slowly eroding the very foundations of her Arctic home.

21. With a newfound determination, Nanuq embarked on a perilous journey, swimming for days on end, her powerful strokes cutting through the icy waters. 22. She sought out new hunting grounds, adapting to the ever-changing landscape, her resilience and strength pushing her forward.

23. Along the way, she encountered other polar bears, their stories echoing her own struggles. 24. Together, they formed a formidable pack, united in their fight for survival against the forces of nature and humankind.

25. As the years passed, Nanuq's legacy lived on through her offspring, each generation bearing witness to the rapid transformation of the Arctic. 26. Their once-frozen kingdom was now a vast, open ocean, dotted with shrinking ice floes and the remnants of a world that was slowly slipping away.

27. Yet, even in the face of such adversity, the polar bears remained resolute, their unwavering spirit a testament to the resilience of nature itself. 28. And as Nanuq's descendants gazed out across the ever-changing Arctic, they carried within them the memory of their matriarch, a fierce and noble queen who fought to the very end to preserve the delicate balance of life in the great white north.
</story_3>

<story_4>
1. In the heart of the lush Australian outback, a family of kangaroos grazed peacefully on the sun-drenched grasslands. 2. Among them was Kiki, a spirited young joey whose boundless energy and insatiable curiosity often led her into mischievous escapades.

3. One sultry afternoon, as the kangaroo mob rested in the shade of a towering gum tree, Kiki's attention was captured by a strange, slithering creature. 4. Its iridescent scales glistened in the dappled sunlight, and its forked tongue flicked in and out, tasting the warm air.

5. Ignoring the warnings of her elders, Kiki hopped closer, her large feet kicking up clouds of red dust. 6. The snake, sensing the presence of the inquisitive joey, coiled and hissed, its menacing fangs glinting in the sunlight.

7. Undeterred, Kiki continued her approach, her black button nose twitching with excitement. 8. Just as she reached out a paw to touch the serpent, her mother intervened, scooping her up and bounding away to safety.

9. Kiki's curiosity, however, remained unabated. 10. In the days that followed, she became obsessed with the enigmatic snake, spending hours watching it from a safe distance, studying its every move.

11. As the seasons changed and the harsh Australian summer gave way to a cool autumn, Kiki's fascination only grew stronger. 12. She ventured farther and farther from her family, her explorations taking her deep into the rugged outback terrain.

13. One crisp morning, Kiki found herself face-to-face with the snake once more, its hypnotic gaze holding her in place. 14. With a flick of its tongue, the serpent began to slither towards her, its powerful coils rippling across the dusty ground.

15. Kiki's heart raced, her instincts torn between fight and flight. 16. Just as the snake lunged, a booming voice echoed through the bush, startling them both. 17. It was Kiki's father, a powerful buck whose imposing presence commanded respect.

18. With a swift kick of his powerful hind legs, he sent the snake recoiling, its body coiling in defensive strikes. 19. Kiki watched in awe as her father stood his ground, his muscles rippling beneath his sleek coat.

20. In that moment, Kiki understood the true nature of the outback – a land of both beauty and danger, where survival depended on respect for the delicate balance of nature.

21. As the years passed, Kiki's adventurous spirit never waned, but her encounters with the snake had instilled in her a deeper appreciation for the power and resilience of the Australian wildlife.

22. She became a skilled hunter and navigator, her powerful legs propelling her across the vast, sun-baked plains with ease. 23. Her keen senses alerted her to the slightest movements, allowing her to avoid potential threats and seek out the best grazing grounds.

24. And whenever she caught a glimpse of that familiar serpentine form, Kiki would pause, her eyes filled with a mixture of fascination and respect. 25. For in the harsh and unforgiving outback, every creature played a vital role in the intricate web of life.

26. As the seasons cycled and the kangaroo mob grew, Kiki passed on her hard-earned wisdom to the next generation, teaching them the importance of vigilance and respect for the land that sustained them.

27. And on moonlit nights, when the outback came alive with the haunting calls of dingoes and the rustle of nocturnal creatures, Kiki would gaze up at the brilliant tapestry of stars, her heart swelling with gratitude for the magnificent world she called home.
</story_4>

<story_5>
1. Deep within the lush, emerald canopy of the Amazon rainforest, a vibrant family of toucans made their home. 2. Among them was Zico, a mischievous and curious young toucan whose insatiable appetite for adventure often led him astray.

3. One morning, as the family foraged for succulent fruits and juicy insects, Zico's attention was drawn to a peculiar sight. 4. A group of colorful macaws had descended upon a nearby tree, their vibrant plumage a stark contrast against the verdant foliage.

5. Zico had never encountered such magnificent creatures before, and his curiosity piqued. 6. Ignoring the warnings of his elders, he took flight, his powerful wings carrying him closer to the macaws.

7. As he drew nearer, the macaws took notice of the inquisitive toucan, letting out a cacophony of squawks and screeches. 8. Undeterred, Zico continued his approach, his distinctive beak bobbing with every flap of his wings.

9. Suddenly, the leader of the macaw flock, a magnificent scarlet macaw with a regal crest, took to the air, its wings beating furiously. 10. With a deafening screech, the leader issued a warning, causing the rest of the flock

Solution? We put the partially completed response, which was cut off in its prime, in an Assistant message to Claude, who then continues sampling and completes the story. You can see that Claude seamlessly picks up in mid-sentence.

message2 = client.messages.create(
model=MODEL_NAME,
max_tokens=4096,
messages=[
{
"role": "user",
"content": """
Please write five stories. Each should be at least 1000 words. Number the words to make sure you don't lose track. Make each story about a different animal.
Put them in <story_1>, <story_2>, ... tags
""",
},
{
"role": "assistant",
"content": message.content[0].text, # The text of Claude's partially completed message.
},
],
)
print(message2.content[0].text)
to disperse in a whirlwind of vibrant colors.

11. Zico, enthralled by the spectacle, followed the macaws deeper into the heart of the rainforest, weaving through the intricate maze of vines and branches. 12. His family's calls for him to return faded into the distance, lost in the symphony of the jungle.

13. For hours, Zico trailed the macaws, his nimble form navigating the treacherous terrain with ease. 14. The macaws, sensing a potential threat, led him on a winding path, their flight seemingly effortless.

15. As dusk fell, Zico found himself utterly lost, surrounded by unfamiliar sights and sounds. 16. The calls of his family had long faded, replaced by the eerie hoots of owls and the rustling of unseen creatures lurking in the shadows.

17. Exhausted and disoriented, Zico alighted on a sturdy branch, his eyes wide with fear. 18. The night passed slowly, every rustle of leaves sending shivers down his spine.

19. As the first rays of dawn filtered through the canopy, Zico realized the gravity of his situation – he was alone, far from the safety of his family's nest.

20. Mustering his courage, Zico took to the air once more, his keen eyes scanning the landscape for familiar landmarks. 21. However, the rainforest proved to be a treacherous labyrinth, each path seeming to lead him further astray.

22. Days turned into weeks, and Zico's once-vibrant feathers grew dull and matted. 23. He learned to forage for sustenance, relying on his sharp senses and agility to survive in the unforgiving wilderness.

24. Just when all hope seemed lost, Zico's keen ears picked up a familiar sound – the distinct calls of his family. 25. With renewed determination, he followed the calls, his heart pounding with anticipation.

26. Finally, after what seemed like an eternity, Zico emerged from the dense foliage and was greeted by the joyous cries of his kin. 27. Tears of relief streamed down his face as he embraced his family, vowing never again to stray too far from their loving embrace.

28. From that day forward, Zico's adventurous spirit was tempered by wisdom and caution. 29. He understood the importance of staying close to his family, for in the vast and unpredictable rainforest, their unity was their greatest strength.

30. And whenever he heard the distant squawks of macaws, Zico would smile, remembering the fateful encounter that had taught him a valuable lesson about the wonders and perils of the Amazon jungle.
</story_5>

Please be advised that this approach unfortunately entails being "double-charged" for reading the input tokens in your prompt and single-charged for reading the output tokens of Claude's 4096-token response as input tokens. However, they will not be double-charged as output tokens.

Was this page helpful?