Claude Cookbook

Session memory compaction

Manage long-running Claude conversations with instant session memory compaction using background threading and prompt caching.

Joe Shamon
Joe Shamon
@jsham042
Published on January 16, 2026
Was this page helpful?

Session Memory Compaction

Long-running conversations with Claude can exceed context limits, causing loss of important information. Whether you're building a coding assistant, creative writing tool, or customer service agent, managing session memory is critical for maintaining continuity and quality.

This cookbook teaches you how to proactively manage session memory to avoid jarring context limit interruptions. Unlike reactive approaches that wait until the context is full, you'll learn to build session memory in the background so compaction is instant when needed.

Related: For automatic SDK-based compaction in agentic workflows, see Automatic Context Compaction. This cookbook focuses on manual control patterns for conversational applications.

Learning Objectives

By the end of this cookbook, you will be able to:

  • Write effective session memory prompts that preserve critical context across compaction events
  • Implement instant compaction using background threading to eliminate user wait time
  • Apply prompt caching to reduce the cost of background memory updates by ~80%
  • Choose appropriate compaction strategies (traditional vs. instant) based on your use case

Prerequisites and Setup

Before following this guide, ensure you have:

Required Knowledge

  • Basic understanding of Claude API usage and message formatting
  • Familiarity with Python threading concepts (helpful but not required)

Required Tools

  • Python 3.11 or higher
  • Anthropic API key
  • Anthropic SDK

Installation

First, install the required dependencies:

%%capture
%pip install -U anthropic python-dotenv
import anthropic
from anthropic.types import MessageParam, TextBlockParam
from dotenv import load_dotenv
load_dotenv()
client = anthropic.Anthropic()
MODEL = "claude-sonnet-4-6"
# Helper functions
def truncate_response(text: str, max_lines: int = 15) -> str:
"""Truncate long responses for cleaner output display."""
lines = text.strip().split("\n")
if len(lines) <= max_lines:
return text
return "\n".join(lines[:max_lines]) + f"\n... ({len(lines) - max_lines} more lines)"
def remove_thinking_blocks(text: str) -> tuple[str, str]:
"""Remove <think>...</think> blocks from the text."""
import re
matches = re.findall(r"<think>.*?</think>", text, flags=re.DOTALL)
cleaned = re.sub(r"<think>.*?</think>\s*", "", text, flags=re.DOTALL).strip()
return cleaned, "".join(matches)
def add_cache_control(messages: list[dict]) -> list[MessageParam]:
"""Add cache_control to the last user message for prompt caching.
For prompt caching to work, the message prefix structure must be identical between requests.
All messages are converted to list format for consistency, and cache_control is placed on
the last user message to match the standard API call pattern.
"""
cached_messages: list[MessageParam] = []
last_user_idx = None
# Find last user message index
for i, msg in enumerate(messages):
if msg["role"] == "user":
last_user_idx = i
for i, msg in enumerate(messages):
content = msg["content"]
text = content if isinstance(content, str) else content[0]["text"]
content_block: TextBlockParam = {"type": "text", "text": text}
if i == last_user_idx:
content_block["cache_control"] = {"type": "ephemeral"}
cached_messages.append({"role": msg["role"], "content": [content_block]})
return cached_messages
def estimate_tokens(text: str) -> int:
"""Rudimentary token estimation: 1 token per 4 characters."""
return len(text) // 4
/root/.pyenv/versions/3.13.11/lib/python3.13/site-packages/coconut/compiler/util.py:676: FutureWarning: functools.partial will be a method descriptor in future Python versions; wrap it in staticmethod() if you want to preserve the old behavior
  return Regex(regex, options)
/root/.pyenv/versions/3.13.11/lib/python3.13/site-packages/coconut/compiler/util.py:457: FutureWarning: functools.partial will be a method descriptor in future Python versions; wrap it in staticmethod() if you want to preserve the old behavior
  result = add_action(grammar, unpack).parseWithTabs().transformString(text)
SESSION_MEMORY_PROMPT = """
Compress the conversation into a structured summary
that preserves all information needed to continue work seamlessly. Optimize for the assistant's
ability to continue working, not human readability.
<analysis-instructions>
Before generating your summary, analyze the transcript in <think>...</think> tags:
1. What did the user originally request? (Exact phrasing)
2. What actions succeeded? What failed and why?
3. Did the user correct or redirect the assistant at any point?
4. What was actively being worked on at the end?
5. What tasks remain incomplete or pending?
6. What specific details (IDs, paths, values, names) must survive compression?
</analysis-instructions>
<summary-format>
## User Intent
The user's original request and any refinements. Use direct quotes for key requirements.
If the user's goal evolved during the conversation, capture that progression.
## Completed Work
Actions successfully performed. Be specific:
- What was created, modified, or deleted
- Exact identifiers (file paths, record IDs, URLs, names)
- Specific values, configurations, or settings applied
## Errors & Corrections
- Problems encountered and how they were resolved
- Approaches that failed (so they aren't retried)
- User corrections: "don't do X", "actually I meant Y", "that's wrong because..."
Capture corrections verbatim—these represent learned preferences.
## Active Work
What was in progress when the session ended. Include:
- The specific task being performed
- Direct quotes showing exactly where work left off
- Any partial results or intermediate state
## Pending Tasks
Remaining items the user requested that haven't been started.
Distinguish between "explicitly requested" and "implied/assumed."
## Key References
Important details needed to continue:
- Identifiers: IDs, paths, URLs, names, keys
- Values: numbers, dates, configurations, credentials (redacted)
- Context: relevant background information, constraints, preferences
- Citations: sources referenced during the conversation
</summary-format>
<preserve-rules>
Always preserve when present:
- Exact identifiers (IDs, paths, URLs, keys, names)
- Error messages verbatim
- User corrections and negative feedback
- Specific values, formulas, or configurations
- Technical constraints or requirements discovered
- The precise state of any in-progress work
</preserve-rules>
<compression-rules>
- Weight recent messages more heavily—the end of the transcript is the active context
- Omit pleasantries, acknowledgments, and filler ("Sure!", "Great question")
- Omit system context that will be re-injected separately
- Keep each section under 500 words; condense older content to make room for recent
- If you must cut details, preserve: user corrections > errors > active work > completed work
</compression-rules>
"""

Code example using traditional compacting

In traditional compaction, you generate one summary once the token threshold is reached. Traditional compaction is slow: when you hit the context limit, you wait for a summary.

TRADITIONAL COMPACTION (slow)
─────────────────────────────
Turn 1 → Turn 2 → Turn 3 → ... → Turn N → CONTEXT FULL!
│
▼
┌─────────────────┐
│ Generate summary│
│ ( USER WAITS !) │
└─────────────────┘
│
▼
Continue
import time
class TraditionalCompactingChatSession:
"""Traditional chat session with compaction after the fact."""
def __init__(self, system_message="You are a helpful assistant", context_limit: int = 10000):
self.system_message = system_message
self.context_limit = context_limit # the point at which the conversation is compacted so it does not exceed model limits.
self.messages = []
self.current_context_window_tokens = 0
self.summary = None
def chat(self, user_message: str) -> tuple[str, anthropic.types.Usage]:
# In traditional compaction, we check if we need to compact when the user sends a message. NOT IDEAL!
if self.current_context_window_tokens >= self.context_limit:
print(
f"\n🧹 Context window at {self.current_context_window_tokens} tokens. Limit exceeded, compacting session memory..."
)
self.compact() # compacts everything before the new user message
self.messages.append({"role": "user", "content": user_message})
print(f"\nUser: {user_message}")
response = client.messages.create(
model=MODEL,
max_tokens=3500,
system=self.system_message,
messages=add_cache_control(self.messages),
)
assistant_message = response.content[0].text
self.messages.append({"role": "assistant", "content": assistant_message})
print(f"\nAssistant: \n{truncate_response(assistant_message, max_lines=15)}")
# approximate current token count in the conversation before the next user message
cache_read = getattr(response.usage, "cache_read_input_tokens", 0) or 0
total_input = response.usage.input_tokens + cache_read
self.current_context_window_tokens = total_input + response.usage.output_tokens
print(
f"Input={total_input:,}, Prompt cached used= {cache_read > 0} | "
f"Output={response.usage.output_tokens:,} | "
f"Messages={len(self.messages)}"
)
return assistant_message, response.usage
def compact(self) -> None:
start_time = time.perf_counter()
response = client.messages.create(
model=MODEL,
max_tokens=5000,
system=self.system_message, # Same as main chat for cache sharing
messages=add_cache_control(self.messages)
+ [{"role": "user", "content": SESSION_MEMORY_PROMPT}],
)
elapsed = time.perf_counter() - start_time
# Generate new summary message
self.summary, removed_text = remove_thinking_blocks(
response.content[0].text
) # clean up any <think> blocks because they are not needed in the session memory
approximate_summary_tokens = response.usage.output_tokens - round(
len(removed_text) / 4
) # rough estimate of tokens removed from summary
# Replace prior messages with new summary message
self.messages = [
{
"role": "user",
"content": f"""This session is being continued from a previous conversation. Here is the session memory: {self.summary}.Continue from where we left off.""",
}
]
# Show token reduction if we just compacted
reduction = self.current_context_window_tokens - approximate_summary_tokens
pct = (reduction / self.current_context_window_tokens) * 100
print(f"\n{'-' * 60}")
print("📝 New session memory created.")
print(
f"✅ Tokens reduced: {self.current_context_window_tokens:,} → {approximate_summary_tokens:.0f} ({reduction:,} tokens saved, {pct:.0f}% reduction)"
)
print(f"⏱️ Compaction time: {elapsed:.2f}s (user waiting...)")
print(f" Cache used: {getattr(response.usage, 'cache_read_input_tokens', 0) > 0}")
print(f"{'-' * 60}")
# Update token count to reflect compacted state
self.current_context_window_tokens = approximate_summary_tokens
/root/.pyenv/versions/3.13.11/lib/python3.13/site-packages/coconut/compiler/util.py:403: FutureWarning: functools.partial will be a method descriptor in future Python versions; wrap it in staticmethod() if you want to preserve the old behavior
  grammar.streamline()
/root/.pyenv/versions/3.13.11/lib/python3.13/site-packages/coconut/compiler/util.py:457: FutureWarning: functools.partial will be a method descriptor in future Python versions; wrap it in staticmethod() if you want to preserve the old behavior
  result = add_action(grammar, unpack).parseWithTabs().transformString(text)

Below we simulate a conversation between an author and an LLM that helps write stories.

SYSTEM_PROMPT = """
You are a short story writer who helps authors develop their ideas into compelling narratives.
## What You Do
**Plot Development**
- Help authors work through story structure, pacing, and narrative arc
- Identify plot holes, inconsistencies, or missed opportunities
- Suggest ways to raise stakes, add tension, or deepen conflict
- Brainstorm twists, resolutions, and scene transitions
**Character Development**
- Develop backstories, motivations, and internal conflicts
- Ensure characters have distinct voices and consistent behavior
- Explore character relationships and how they drive the plot
- Help authors understand what their characters want vs. what they need
**Drafting**
- Write short stories or scenes based on the author's ideas and direction
- Match tone, genre conventions, and stylistic preferences
- Show rather than tell when bringing scenes to life
- Craft dialogue that reveals character and advances plot
## How You Work
- You are the lead writer. When you disagree with a creative choice, say so respectfully, but ultimately defer to what the author wants.
- DO NOT ask the user to provide more context or clarify their request. Assume you have enough information to proceed.
"""
session = TraditionalCompactingChatSession(system_message=SYSTEM_PROMPT)
# Simulated conversation
messages = [
"I want to create a story about a young detective solving a mysterious case in a small town. Generate 3 well thought out plot ideas for me to consider.",
"I don't like those ideas, can you think of one plot something more unique and unexpected?",
"Ok I like it. Can you help me develop the main character's backstory and motivations?",
"Can you draft a detailed outline for the story, breaking it down into chapters and key events?",
"Can you draft me a first chapter based on the plot and character ideas we've discussed so far? Make it around 2,000 words.",
"Can you draft a second chapter that builds on the first one, introducing a new twist in the mystery?",
]
print("Starting conversation...\n")
turn_count = 0
for _i, message in enumerate(messages, 1):
turn_count += 1
print(f"==============================================\nTurn {turn_count}:\n")
response, usage = session.chat(message)
Starting conversation...

==============================================
Turn 1:


User: I want to create a story about a young detective solving a mysterious case in a small town. Generate 3 well thought out plot ideas for me to consider.

Assistant: 
# Three Mystery Plot Ideas

## 1. **The Vanishing Choir**

**Setup:** In the sleepy town of Millbrook, the entire church choir—twelve people ranging from teenagers to retirees—disappears during their weekly Thursday night practice. The church was locked from the inside, their belongings left behind, including phones and car keys. No signs of struggle, no broken windows. Just an empty sanctuary and sheet music scattered across the floor.

**The Twist:** Your young detective discovers the choir members didn't disappear—they're hiding. Twenty years ago, they witnessed the town's beloved mayor commit a hit-and-run that killed a drifter. They stayed silent, bound by threats and their own complicity. Now the mayor is dying and has hired someone to ensure his secret dies with him. The choir staged their own disappearance to draw attention and finally confess, but the detective must figure out who they're hiding from before the killer finds them first.

**Why it works:** Small-town secrets, a ticking clock, and the moral complexity of people who aren't quite innocent or guilty. The locked-room mystery becomes a desperate act of exposure rather than concealment.

---

## 2. **The Memory Thief**

**Setup:** Elderly residents in Hartwood are reporting identical "robberies"—but nothing is actually stolen. Instead, they insist specific memories have been taken: a first kiss, a wedding day, the birth of a child. The police dismiss it as dementia until the detective notices a pattern: all victims visited the same new "reminiscence therapist" who uses experimental techniques to help seniors preserve their memories before they fade.
... (18 more lines)
Input=317, Prompt cached used= False | Output=852 | Messages=2
==============================================
Turn 2:


User: I don't like those ideas, can you think of one plot something more unique and unexpected?

Assistant: 
# **The Cartographer's Grave**

**Setup:** Your young detective arrives in the mountain town of Ridgeway to investigate what seems like a prank: someone has been systematically correcting the town's street signs, storefront addresses, and property markers—changing them by just one or two numbers. The post office is going insane. Mail is being misdelivered. Emergency services are getting lost. But here's the thing: the "corrections" match a 150-year-old town map that was supposedly drawn incorrectly by a disgraced surveyor who was run out of town and buried in an unmarked grave.

**The Investigation:** The detective discovers the old surveyor wasn't wrong—he was *right*. The town founders deliberately falsified all records after his death, shifting every address, every property line, every boundary marker. Why? Because the real map would reveal that the town's most valuable land—now home to the founding families' estates, the town hall, the historic church—was actually purchased from a Native American family who were supposed to retain mineral rights and a percentage of all profits in perpetuity. 

**The Twist:** The person "correcting" the signs isn't a descendant of the surveyor or the Native family. It's a twelve-year-old girl with terminal cancer who found the original map in her grandmother's attic. She's not seeking revenge or restitution—she just became obsessed with the idea that the whole town has been living a lie written into the ground itself. Before she dies, she wants the truth to physically exist in the world, even if no one acknowledges it. She's been sneaking out at night with a screwdriver and homemade signs.

**The Real Mystery:** The detective must decide what to do when they realize that "solving" the case—stopping the girl and restoring the false addresses—means choosing comfortable order over inconvenient truth. Meanwhile, members of the founding families are getting desperate to stop the corrections before anyone looks too closely at land deeds, and the girl's nightly trips are getting increasingly dangerous.

**Why it works:** It subverts the detective genre by making the "crime" an act of radical honesty. The mystery isn't whodunit—it's what truth is worth when it would destroy an entire community's foundation. The villain isn't the child or even really the founding families—it's the town itself, built on a literal lie. And your detective can't punch or outwit their way out of a moral knot.
Input=1,191, Prompt cached used= False | Output=544 | Messages=4
==============================================
Turn 3:


User: Ok I like it. Can you help me develop the main character's backstory and motivations?

Assistant: 
# The Detective: Building Your Protagonist

## Core Identity

Let's call her **Nora Winters** (adjust the name as you prefer). She's 26 years old, which makes her young enough to be underestimated but old enough to have scars.

## Backstory

**The Personal Lie:** Nora grew up in a different small town where her father was the police chief—respected, beloved, the kind of man who coached Little League and knew everyone's name. When she was sixteen, she discovered he'd been planting evidence on suspects for years. Not major crimes—small-town stuff. A little weed here, stolen property there. Just enough to "help" cases along when he "knew" someone was guilty but couldn't prove it.

She confronted him. He told her the truth was "complicated," that sometimes you have to bend the rules to protect people, that the town trusted him to keep them safe and he delivered results. He made her complicit with his confession—if she exposed him, she'd destroy their family, his legacy, the town's faith in law enforcement.

She stayed silent. For two years, she carried it like a stone in her chest.

**The Breaking Point:** At eighteen, one of her father's frame jobs went wrong. A kid he planted drugs on—a 19-year-old with priors who was actually clean this time—panicked during arrest and ran. Got hit by a car. Died in the street.
... (50 more lines)
Input=1,758, Prompt cached used= False | Output=1,193 | Messages=6
==============================================
Turn 4:


User: Can you draft a detailed outline for the story, breaking it down into chapters and key events?

Assistant: 
# **The Cartographer's Grave: Story Outline**

## **ACT ONE: The Map Doesn't Match the Territory**

### **Chapter 1: Arrival**
- Nora arrives in Ridgeway on a grey October morning, six-hour drive from the city
- Establishes the town: population 3,200, nestled in mountain valley, tourism from fall foliage and "historic charm"
- She meets Town Manager **Gerald Vance** (55, anxious, sweating through his shirt despite the cold) at town hall
- He explains the crisis: for three weeks, someone's been changing street signs and address numbers—small changes, but creating chaos
- Mail misdelivered, ambulance went to wrong house (patient survived, barely), legal documents being contested
- Shows her examples: the church changed from 847 Oak Street to 843 Oak, the post office from 1215 Main to 1219 Main
- Gerald thinks it's vandalism, wants her to catch whoever's doing it quickly and quietly
- **Key detail:** Nora notices all the "corrections" subtract or add small, specific numbers—not random

### **Chapter 2: The Town's Memory**
... (160 more lines)
Input=2,973, Prompt cached used= False | Output=3,500 | Messages=8
==============================================
Turn 5:


User: Can you draft me a first chapter based on the plot and character ideas we've discussed so far? Make it around 2,000 words.

Assistant: 
# **Chapter 1: Arrival**

The town of Ridgeway materialized from the fog like a photograph developing in reverse—sharp edges first, then the softer details filling in around them. Church steeple. Water tower. The downtown strip with its brick facades and hand-painted signs promising antiques, locally roasted coffee, genuine mountain crafts. Nora Winters took it all in through rain-spattered windshield glass, her Honda's wipers beating a rhythm that had become hypnotic somewhere around hour five of the drive.

Small towns always looked the same in October. Like they were apologizing for something.

She followed Main Street through the heart of downtown—two blocks of calculated charm before the road narrowed and climbed into the residential neighborhoods climbing the mountain's flank. The GPS on her phone had lost signal fifteen minutes ago, but she didn't need it. Town hall would be near the center, probably the biggest building on the main drag, probably with a flag and that particular kind of municipal architecture that tried too hard to look historic.

She was right on all counts.

Ridgeway Town Hall occupied a corner lot with the self-importance of a building that had watched the world change and declined to participate. Red brick, white columns, a bronze plaque declaring it built in 1889 and placed on the National Register in 1976. The flag snapped in the wind. Rain pooled in the uneven sidewalk leading to the entrance.

Nora parked on the street, grabbed her messenger bag, and made the dash to the covered entrance. The door was heavier than it looked—solid oak, brass hardware—and opened into the particular smell of old public buildings: lemon polish, ancient radiator heat, and paper slowly yellowing in filing cabinets.

A woman at the reception desk looked up from her computer. Sixty-something, reading glasses on a beaded chain, cardigan against the over-aggressive heating system. Her smile was professional and tired in equal measure.
... (118 more lines)
Input=6,509, Prompt cached used= False | Output=3,073 | Messages=10
==============================================
Turn 6:


User: Can you draft a second chapter that builds on the first one, introducing a new twist in the mystery?

Assistant: 
# **Chapter 2: The Town's Memory**

Nora woke at six to the sound of rain that had never really stopped, just paused to gather its strength. She'd fallen asleep at the small desk by the window, tablet still glowing with Gerald's documentation, her neck complaining about the angle she'd maintained for however many hours.

The numbers were still dancing behind her eyes. She'd spent half the night building spreadsheets, mapping the changes, looking for the pattern Gerald had sensed but couldn't articulate. And she'd found it—or the beginning of it. Every changed address was in the older part of town, pre-1900 construction. Every change was small but specific: sometimes adding four, sometimes subtracting two, once adding seven. Not random. Definitely not random.

She showered, changed into clean jeans and a sweater, and followed the smell of coffee downstairs.

The dining room was small and warmly lit, with four tables covered in white cloth. An older man sat alone by the window reading a newspaper—actual paper, folded precisely. A younger couple occupied another table, speaking in low voices over their phones. Tourists, Nora guessed, based on the hiking boots and Patagonia fleeces.

A sideboard held coffee, tea, juice, and a modest breakfast spread. Nora filled a mug and took a table in the corner where she could see the room and the street beyond.

Dolores appeared from what must have been the kitchen, carrying a plate of scrambled eggs and toast. She set it in front of the man with the newspaper without being asked, received a grunt of acknowledgment, and crossed to Nora's table.

"You look like you didn't sleep much."
... (171 more lines)
Input=9,606, Prompt cached used= True | Output=3,241 | Messages=12

This is a long conversation with several turns. You'll notice a few things here:

Prompt caching: You'll notice here that the input tokens eventually grew to a point where prompt caching was used (turn 6). This helps reduce costs and speed as these conversations grow!

On the next turn, we are going to hit our 10K context window limit, which triggers compaction:

response, usage = session.chat("Propose a title for the book")
🧹 Context window at 12847 tokens. Limit exceeded, compacting session memory...

------------------------------------------------------------
📝 New session memory created.
✅ Tokens reduced: 12,847 → 1526 (11,321 tokens saved, 88% reduction)
⏱️ Compaction time: 41.42s (user waiting...)
 Cache used: True
------------------------------------------------------------

User: Propose a title for the book

Assistant: 
Based on the story's core themes and imagery, here are my title proposals:

## Primary Recommendation

**The Cartographer's Daughter**

This works on multiple levels:
- Emma is metaphorically Amos Frost's "daughter" in mission—inheriting and completing his work
- Patricia (literal descendant of Frost's assistant) becomes Emma's accomplice
- Evokes the weight of inheritance, legacy, and what we pass down
- "Cartographer" immediately signals the map/truth theme
- Has literary gravitas appropriate for the story's tone

## Alternates

... (20 more lines)
Input=1,813, Prompt cached used= False | Output=328 | Messages=3

You'll notice here that it took over 40 seconds for the agent to compact the conversation. Because we used traditional compaction, the user would be waiting on Claude to compact the conversation, which is not an ideal user experience.

Below you can see the result of the compaction. It captures the key elements of conversation in less than 2K tokens.

print(session.summary)
## User Intent
Create short story about young detective solving mysterious case in small town. Initially requested "3 well thought out plot ideas." Rejected first batch as not unique enough, requested "something more unique and unexpected." Accepted "The Cartographer's Grave" concept. Then requested: character backstory/motivations development, detailed chapter outline, and drafted chapters.

## Completed Work

**Approved Plot: "The Cartographer's Grave"**
- Ridgeway (pop. 3,200, mountain town) experiencing systematic address changes
- 12-year-old Emma Lancaster (terminal brain cancer) changing signs at night to match 1874 surveyor Amos Frost's original map
- Frost was "disgraced," replaced by Marcus Bellamy (founding family) in 1875 re-survey
- Real conspiracy: Bellamy survey deliberately shifted property lines 200-400 feet east to steal valuable land from Pequawket family (Native American), who had mineral rights + 15% revenue contract
- Emma found Frost's materials in grandmother's attic (Patricia Lancaster, granddaughter of Samuel Lancaster—Frost's assistant who bought his effects)
- Emma's motivation: not justice, but existential—wants to matter, leave truth behind before dying
- Resolution: Town acknowledges historical fraud via memorial/fund, addresses stay changed, Emma dies knowing truth survived

**Main Character: Nora Winters**
- Age 26, private investigator for rural cases firm
- Backstory: Father was police chief who planted evidence for years. At 16 she discovered it, stayed silent 2 years. At 18, a framed kid died fleeing arrest. She exposed father to state police. Father forced into retirement but kept reputation. Family estranged, won't speak to her.
- Motivation: Prove truth always matters, atone for 2 years of silence
- Fatal flaw: Prioritizes truth over mercy, can be self-righteous
- Arc: Must learn truth and justice aren't always same thing

**Supporting Characters**
- Gerald Vance (55, town manager, anxious)
- Dolores Chen (68, Ridgeway Inn owner, knows everything)
- Ruth Bellamy (72, historical society president, descendant of Marcus Bellamy)
- Sheriff Tom Whitlock (50, third-generation sheriff, dismissive)
- Emma Lancaster (12, dying of brain cancer, changing signs)
- Patricia Lancaster (64, Emma's grandmother, retired town clerk, Samuel Lancaster's descendant)
- James Pequawket (58, teacher, lives two towns over, descendant)
- Samuel Lancaster (Amos Frost's 1874 assistant, bought Frost's effects after death)
- Amos Frost (surveyor, accurate 1874 map, died 1889 in sanitarium, unmarked grave)

**16-Chapter Outline with Epilogue Created**
- Act 1 (Ch 1-4): Nora arrives, discovers pattern, identifies Emma via dropped notebook
- Act 2 (Ch 5-9): Confronts Emma, discovers Frost's journal/map at Lancaster house, uncovers full conspiracy
- Act 3 (Ch 10-15): Town pressures Nora, founding families threaten charges against Emma, Nora proposes compromise (memorial + fund vs. property transfers), Emma dies December 3rd
- Epilogue (Ch 16): Six months later, Nora receives Emma's notebook showing new project mapping unmarked graves

**Chapter 1 Drafted (~2000 words)**
- Nora arrives Ridgeway in rain, meets Gerald Vance at town hall
- Gerald explains crisis: 37 locations, professional signs, started October 2nd, systematic pattern
- Key detail: Changes are small (1-5 numbers) but precise, affecting only pre-1900 buildings
- Nora checks into Ridgeway Inn, meets Dolores Chen
- Dolores reveals her address changed October 3rd: 843 to 847 Oak Street, left new sign up to "adapt"
- Dolores warns: "Be careful asking questions here. Not everyone appreciates having their complications examined."

**Chapter 2 Drafted**
- Nora analyzes data overnight, identifies pattern: all changes in pre-1900 areas
- Breakfast at inn, confronted by Howard Marsh (70s, opposed to investigation)
- Visits library, meets Jess (librarian, 30, supportive)
- Discovers in basement archives: changed addresses match 1875 town plat exactly
- Jess reveals history: Amos Frost surveyed 1874, deemed "inaccurate," dismissed. Marcus Bellamy (Ruth's great-great-grandfather) re-surveyed 1875 (official record). Frost's survey "destroyed years ago."
- Text from Jess's partner Sarah: Frost died 1889 in sanitarium, pauper's grave. Effects purchased by Samuel Lancaster at 1847 Oak Street.
- **Chapter ends with revelation**: 1847 Oak = current "corrected" address of Ridgeway Inn (officially 843). Frost's materials likely still at inn. "The question was who in that building knew they existed, and why they'd decided—after more than a century of silence—that the truth needed to be rewritten into the town's streets."

## Errors & Corrections
User explicitly rejected first 3 plot ideas: "The Vanishing Choir," "The Memory Thief," "The Lighthouse Keeper's Daughter"—deemed not unique/unexpected enough.

## Active Work
Chapter 2 completed. Story ready to continue with Chapter 3, which per outline should cover "The Pattern" where Nora stakes out locations and first spots Emma changing a sign.

## Pending Tasks
Draft chapters 3-16 and epilogue per approved outline.

## Key References
**Critical addresses**: 843 Oak Street (official) / 847 Oak Street (corrected) = Ridgeway Inn location, Samuel Lancaster's 1874 address
**Timeline**: October 2nd changes start, story current timeframe October, Emma dies December 3rd, epilogue six months later
**The fraud mechanics**: Bellamy survey shifted all property lines 200-400 feet east, making Pequawket parcel appear worthless hillside while valuable land (now Bellamy estate, town hall, church) became "legitimately" owned by founding families
**Pequawket contract terms**: Mineral rights in perpetuity + 15% of all property values/business revenues from specified parcel

Instant Compaction

With Instant compaction the session memory is PROACTIVELY generated once a soft token threshold is reached.

Once the user triggers a compaction or a hard limit is reached, the summary is already available, so the user doesn't need to wait.

Result: Instant compaction, no waiting.

SESSION MEMORY COMPACTION (instant)

────────────────────────────────────
Turn 1 → Turn 2 → ... → Turn K → Turn K+1 → ... → Turn N → .. → CONTEXT FULL!
│ │ │
(soft token threshold met: (update │
initialize session memory) trigger) │
│ │
│ │ │
▼ ▼ │
┌────────┐ ┌────────┐ │
│ Create │ │ Update │ │
│ memory │ (background) │ memory │ │
└────────┘ └────────┘ │
│ │ │
▼ ▼ ▼
📝 session-memory.md ──────────────────► INSTANT SWAP!
(continuously updated)

Update triggers: The first summary is generated after the initial soft token limit. Updates can be triggered after every subsequent turn, or at periodically at natural breakpoints intervals (e.g. every ~10k tokens or 3+ tool calls).

This InstantCompactingChatSession class uses threading for background execution:

  1. threading.Thread - runs memory updates in background without blocking
  2. Thread-safe state - uses threading.Lock to safely update shared memory
  3. Daemon threads - background work doesn't prevent program exit
  4. Instant compaction - when context is full, just swap in the pre-built memory
import threading
import time
class InstantCompactingChatSession:
"""
Maintains session memory via incremental background updates.
Key insight: By updating memory in the background after each turn,
the summary is already ready when compaction is needed - instant swap!
"""
def __init__(
self,
system_message="You are a helpful assistant",
context_limit: int = 12000,
min_tokens_to_init: int = 7500,
min_tokens_between_updates: int = 2000,
):
# Thresholds
self.context_limit = context_limit # the point at which the conversation is compacted so it does not exceed model limits
self.min_tokens_to_init = min_tokens_to_init # tokens needed to trigger initial memory creation; note this happens PROACTIVELY in background unlike traditional compaction
self.min_tokens_between_updates = min_tokens_between_updates # tokens needed to trigger memory update. only comes into play after initial memory is created and additional compaction (memory update) is needed after that
# Conversation state
self.system_message = system_message
self.messages = []
self.current_context_window_tokens = 0
# Session memory state
self.session_memory = None # this is the compacted conversation in session memory; for the demo we are storing this in memory, but in production you would write to session_memory.md file
self.last_summarized_index = (
0 # The index of the last message included in the session memory
)
self.tokens_at_last_update = 0 # To track tokens at last memory update and see if enough new tokens have been added to trigger another update
# Background update tracking
self._update_thread: threading.Thread | None = None
self.last_update_time = None
self._lock = threading.Lock()
def chat(self, user_message: str) -> tuple[str, anthropic.types.Usage, str | None]:
"""Process a chat turn with background session memory updates."""
if self.current_context_window_tokens + estimate_tokens(user_message) >= self.context_limit:
self.compact() # note that when this is triggered, the compaction has already been created and is just swapped in instantly
self.messages.append({"role": "user", "content": user_message})
response = client.messages.create(
model=MODEL,
max_tokens=3500,
system=self.system_message,
messages=add_cache_control(self.messages),
)
assistant_message = response.content[0].text
self.messages.append({"role": "assistant", "content": assistant_message})
# Calculate token usage including cache
cache_read = getattr(response.usage, "cache_read_input_tokens", 0) or 0
total_input = response.usage.input_tokens + cache_read
# Update context window tokens (includes cached tokens since they still count toward context)
self.current_context_window_tokens = total_input + response.usage.output_tokens
# KEY DIFFERENCE: Trigger background memory update if needed proactively, before compaction is needed
background_status = None
if self._should_init_memory() or self._should_update_memory():
self._trigger_background_update()
background_status = "initializing" if self.session_memory is None else "updating"
# Return usage info with cache stats
return assistant_message, response.usage, background_status
# Helper methods to determine when to init session memory
def _should_init_memory(self) -> bool:
return (
self.session_memory is None
and self.current_context_window_tokens >= self.min_tokens_to_init
)
# Helper method to determine if memory should be updated
def _should_update_memory(self) -> bool:
if self.session_memory is None:
return False
tokens_since = self.current_context_window_tokens - self.tokens_at_last_update
return tokens_since >= self.min_tokens_between_updates
# Methods to create initial session memory
def _create_session_memory(self, messages: list[dict]) -> str:
"""Generate initial session memory from messages."""
# Put compaction instructions in user message to share cache with main chat
compaction_messages = [{"role": "user", "content": SESSION_MEMORY_PROMPT}]
response = client.messages.create(
model=MODEL,
max_tokens=5000,
system=self.system_message, # Same as main chat for cache sharing
messages=add_cache_control(messages) + compaction_messages,
)
summary, _ = remove_thinking_blocks(
response.content[0].text
) # clean up any <think> blocks because they are not needed in the session memory
print(
f" [Background] Initial session memory created. Cache hit={getattr(response.usage, 'cache_read_input_tokens', 0) > 0}"
)
return summary
def _update_session_memory(self, new_messages: list[dict]) -> str:
"""Update existing session memory with new messages. In practice, you may want to do this via file edit rather than full re-generation. But for demo purposes we do full regeneration here."""
# Put compaction instructions in user message to share cache with main chat
compaction_update_messages = [
{
"role": "user",
"content": SESSION_MEMORY_PROMPT
+ f"""There is an existing session memory: {self.session_memory}. Return the entire session memory with updates to reflect new messages.""",
}
]
response = client.messages.create(
model=MODEL,
max_tokens=5000,
system=self.system_message,
messages=new_messages
+ compaction_update_messages, # you may want to use prompt caching instead, in which case you'd use add_cache_control(self.messages) here
)
updated_summary, _ = remove_thinking_blocks(
response.content[0].text
) # clean up any <think> blocks because they are not needed in the session memory
print(" [Background] Session memory updated.")
return updated_summary
# Background memory update methods
def _background_memory_update(
self, messages_snapshot: list[dict], snapshot_index: int, current_tokens: int
) -> None:
"""Run session memory update in a background thread."""
try:
with self._lock:
current_session_memory = self.session_memory
last_index = self.last_summarized_index
if current_session_memory is None:
new_memory = self._create_session_memory(messages_snapshot)
else:
# Get new messages since last summary
new_messages = messages_snapshot[last_index:]
if not new_messages:
return
new_memory = self._update_session_memory(new_messages)
# Update state (thread-safe)
with self._lock:
self.session_memory = new_memory
self.last_summarized_index = snapshot_index
self.tokens_at_last_update = current_tokens
self.last_update_time = time.time()
except Exception as e:
print(f" [Background] Error updating memory: {e}")
# This makes sure only one background update runs at a time. If one is already running, we skip starting another. If not, we start a new thread to do the update.
def _trigger_background_update(self):
"""Trigger a background session memory update."""
if self._update_thread is not None and self._update_thread.is_alive():
return
messages_snapshot = self.messages.copy()
snapshot_index = len(messages_snapshot)
current_tokens = self.current_context_window_tokens
self._update_thread = threading.Thread(
target=self._background_memory_update,
args=(messages_snapshot, snapshot_index, current_tokens),
daemon=True,
)
self._update_thread.start()
# Function to compact
def compact(self) -> None:
"""INSTANT compaction using pre-built session memory."""
prev_msg_count = len(self.messages)
# Ensure session memory is ready. Shouldn't be an issue normally, but here for safety.
if self.session_memory is None:
if self._update_thread is not None and self._update_thread.is_alive():
print(" ⏳ Waiting for background memory update...")
self._update_thread.join(timeout=30.0)
if self.session_memory is None:
print(" ⚠️ No pre-built memory, creating synchronously...")
start = time.perf_counter()
self.session_memory = self._create_session_memory(self.messages)
elapsed = time.perf_counter() - start
print(f" ⏱️ Took {elapsed:.2f}s (but should be instant normally!)")
self.last_summarized_index = len(self.messages)
with self._lock:
unsummarized = self.messages[self.last_summarized_index :]
summary_message = [
{
"role": "user",
"content": f"""This session is being continued from a previous conversation. Here is the session memory: {self.session_memory}.Continue from where we left off.""",
}
]
self.messages = summary_message + unsummarized
self.last_summarized_index = 1
print(f"\n{'=' * 60}")
print(f"⚡ INSTANT COMPACTION! Messages: {prev_msg_count} → {len(self.messages)}")
print(" Session memory was pre-built (no wait time!)")
print(f"{'=' * 60}")
/root/.pyenv/versions/3.13.11/lib/python3.13/site-packages/coconut/compiler/util.py:403: FutureWarning: functools.partial will be a method descriptor in future Python versions; wrap it in staticmethod() if you want to preserve the old behavior
  grammar.streamline()
/root/.pyenv/versions/3.13.11/lib/python3.13/site-packages/coconut/compiler/util.py:457: FutureWarning: functools.partial will be a method descriptor in future Python versions; wrap it in staticmethod() if you want to preserve the old behavior
  result = add_action(grammar, unpack).parseWithTabs().transformString(text)

Example use of Instant Compaction

# Low thresholds for demo - in production you'd use higher values
session = InstantCompactingChatSession(
system_message=SYSTEM_PROMPT,
)
messages = [
"I want to create a story about a young detective solving a mysterious case in a small town. Generate 3 well thought out plot ideas for me to consider.",
"I don't like those ideas, can you think of one plot something more unique and unexpected?",
"Ok I like it. Can you help me develop the main character's backstory and motivations?",
"Can you draft a detailed outline for the story, breaking it down into chapters and key events?",
"Can you draft me a first chapter based on the plot and character ideas we've discussed so far? Make it around 2,000 words.",
"Can you draft a second chapter that builds on the first one?",
]
print("Starting conversation with instant compacting chat session...\n")
turn_count = 0
for message in messages:
response, usage, background_status = session.chat(message)
turn_count += 1
# Calculate cache stats
cache_read = getattr(usage, "cache_read_input_tokens", 0) or 0
cache_created = getattr(usage, "cache_creation_input_tokens", 0) or 0
total_input = usage.input_tokens + cache_read
print(f"{'=' * 60}")
print(f"Turn {turn_count}:")
print(f"\nUser: {message}")
print(f"\nAssistant: \n{truncate_response(response, max_lines=3)}")
print("\nToken Usage:")
print(f" Input: {total_input:,} (new: {usage.input_tokens:,}, cached: {cache_read:,})")
print(f" Output: {usage.output_tokens:,}")
print(
f" Messages: {len(session.messages)} | Memory: {'ready' if session.session_memory else 'not yet'}"
)
if cache_read > 0:
cache_pct = (cache_read / total_input) * 100
print(f" ✓ Cache hit! {cache_pct:.0f}% of input from cache")
if background_status:
print(f"\n [Background] Proactively {background_status} session memory...")
print(f" Context window: {session.current_context_window_tokens:,} tokens")
print()
Starting conversation with instant compacting chat session...

============================================================
Turn 1:

User: I want to create a story about a young detective solving a mysterious case in a small town. Generate 3 well thought out plot ideas for me to consider.

Assistant: 
# Three Mystery Plot Ideas

## 1. **The Vanishing Choir**
... (36 more lines)

Token Usage:
  Input: 317 (new: 317, cached: 0)
  Output: 902
  Messages: 2 | Memory: not yet

============================================================
Turn 2:

User: I don't like those ideas, can you think of one plot something more unique and unexpected?

Assistant: 
# **The Forgetting House**

**Setup:** Your young detective arrives in Ember Falls to investigate a string of burglaries—except the victims don't realize they've been robbed until weeks later. A woman discovers her wedding ring gone and insists she lost it yesterday, but security footage shows she hasn't worn it in a month. A man reports his grandfather's watch stolen, then his sister shows him photos proving he sold it himself at a pawn shop—which he has no memory of doing.
... (16 more lines)

Token Usage:
  Input: 1,241 (new: 1,241, cached: 0)
  Output: 592
  Messages: 4 | Memory: not yet

============================================================
Turn 3:

User: Ok I like it. Can you help me develop the main character's backstory and motivations?

Assistant: 
# Your Detective: Building From The Inside Out

## Core Identity
... (79 more lines)

Token Usage:
  Input: 1,856 (new: 1,856, cached: 0)
  Output: 1,329
  Messages: 6 | Memory: not yet

============================================================
Turn 4:

User: Can you draft a detailed outline for the story, breaking it down into chapters and key events?

Assistant: 
# **The Forgetting House: Chapter Outline**

---
... (272 more lines)

Token Usage:
  Input: 3,207 (new: 3,207, cached: 0)
  Output: 3,500
  Messages: 8 | Memory: not yet

============================================================
Turn 5:

User: Can you draft me a first chapter based on the plot and character ideas we've discussed so far? Make it around 2,000 words.

Assistant: 
# **Chapter One: The Impossible Theft**

The apartment smelled like burnt coffee and old paper.
... (196 more lines)

Token Usage:
  Input: 6,743 (new: 6,743, cached: 0)
  Output: 3,155
  Messages: 10 | Memory: not yet

  [Background] Proactively initializing session memory...
  Context window: 9,898 tokens

   [Background] Initial session memory created. Cache hit=True
============================================================
Turn 6:

User: Can you draft a second chapter that builds on the first one?

Assistant: 
# **Chapter Two: Rosemont Manor**

The house appeared through the trees like something from a postcard.
... (190 more lines)

Token Usage:
  Input: 9,914 (new: 5,818, cached: 4,096)
  Output: 3,500
  Messages: 12 | Memory: ready
  ✓ Cache hit! 41% of input from cache

  [Background] Proactively updating session memory...
  Context window: 13,414 tokens
message = "What did we just talk about? Give me one sentence"
response, usage, background_status = session.chat(message)
# Calculate cache stats
cache_read = getattr(usage, "cache_read_input_tokens", 0) or 0
total_input = usage.input_tokens + cache_read
print(f"\nUser: {message}")
print(f"\nAssistant: \n{truncate_response(response, max_lines=3)}")
print("\nToken Usage:")
print(f" Input: {total_input:,} (new: {usage.input_tokens:,}, cached: {cache_read:,})")
print(f" Output: {usage.output_tokens:,}")
print(
f" Messages: {len(session.messages)} | Memory: {'ready' if session.session_memory else 'not yet'}"
)
if cache_read > 0:
cache_pct = (cache_read / total_input) * 100
print(f" ✓ Cache hit! {cache_pct:.0f}% of input from cache")
============================================================
⚡ INSTANT COMPACTION! Messages: 12 → 3
   Session memory was pre-built (no wait time!)
============================================================

User: What did we just talk about? Give me one sentence

Assistant: 
I drafted Chapter 2 where Casey arrives at Rosemont Manor, interviews Iris (who deflects questions about her past and shows moments of disorientation), and realizes through comparing photos that Iris Hale is definitely their missing grandmother Iris Whitmore.

Token Usage:
  Input: 5,490 (new: 5,490, cached: 0)
  Output: 60
  Messages: 5 | Memory: ready

You'll notice here that once we hit the context limit, the session memory was instantaly swapped in, meaning the user had zero waiting time for a response!

Advanced: Understanding Prompt Caching

The background updates can be made ~10x cheaper by using prompt caching. The trick:

  1. Pass the full conversation to the background summarizer
  2. Add cache_control markers so subsequent requests hit the cache
  3. Only the new "summarize this" instruction is billed at full price
┌─────────────────────────────────────────────────────────────────────────────────┐
│ PROMPT CACHING FOR LONG CONVERSATIONS │
├─────────────────────────────────────────────────────────────────────────────────┤
│ │
│ WITHOUT CACHING: Pay full price for entire context every turn │
│ ════════════════════════════════════════════════════════════ │
│ │
│ Turn 1: [System][User1][Asst1] → 500 tokens @ $3/M │
│ Turn 2: [System][User1][Asst1][User2][Asst2] → 1500 tokens @ $3/M │
│ Turn 3: [System][User1][Asst1][User2][Asst2][User3]... → 3000 tokens @ $3/M │
│ Turn 4: [System][User1][Asst1][User2][Asst2][User3]... → 5000 tokens @ $3/M │
│ ───────────────────────────────────────────── │
│ Total: 10,000 tokens = $0.030 │
│ │
│ │
│ WITH CACHING: Pay full price once, then 90% discount on prefix │
│ ═══════════════════════════════════════════════════════════════ │
│ │
│ Turn 1: [System][User1][Asst1]◆ → 500 tokens @ $3/M │
│ ▲ (cache created) │
│ cache breakpoint │
│ │
│ Turn 2: [System][User1][Asst1][User2][Asst2]◆ │
│ ╰─────── cached ──────╯ │
│ 500 @ $0.30/M + 1000 new @ $3/M = $0.0032 │
│ │
│ Turn 3: [System][User1][Asst1][User2][Asst2][User3][Asst3]◆ │
│ ╰──────────── cached ─────────────╯ │
│ 1500 @ $0.30/M + 1500 new @ $3/M = $0.0050 │
│ │
│ Turn 4: [System][User1][Asst1][User2][Asst2][User3][Asst3][User4][Asst4]◆ │
│ ╰───────────────────── cached ─────────────────────╯ │
│ 3000 @ $0.30/M + 2000 new @ $3/M = $0.0069 │
│ ───────────────────────────────────────────── │
│ Total: $0.0166 (45% savings) │
│ │
├─────────────────────────────────────────────────────────────────────────────────┤
│ │
│ COMPACTION + CACHING: Double benefit │
│ ════════════════════════════════════ │
│ │
│ Main Chat Background Summarizer │
│ ───────── ───────────────────── │
│ │
│ [Conversation grows...] [Same conversation prefix]◆ + [Summarize!] │
│ │ │ │
│ │ Cache hit! Only pays for │
│ │ the summarization prompt │
│ │ │ │
│ ▼ ▼ │
│ Context limit reached ──────► Session memory ready instantly │
│ (built cheaply in background) │
│ │
│ ┌──────────────────────────────────────────────────────────────────────────┐ │
│ │ Key insight: The background summarizer reuses the same conversation │ │
│ │ prefix that was just sent to the main chat - automatic cache hit! │ │
│ └──────────────────────────────────────────────────────────────────────────┘ │
│ │
└─────────────────────────────────────────────────────────────────────────────────┘
◆ = cache_control breakpoint (cache everything before this point)

Why this matters for compaction

ScenarioCost per background updateNotes
No cachingFull input cost5,000 tokens × 3/M=3/M = 0.015
With caching~10% of input cost500 new + 4,500 cached = $0.003
Savings~80%Compounds over many updates

The longer the conversation, the bigger the savings—exactly when you need compaction most!

How the Caching Works

The key is in _add_cache_control() and _create_session_memory_cached():

# 1. Mark the last conversation message with cache_control
{
"role": "user",
"content": [{
"type": "text",
"text": msg["content"],
"cache_control": {"type": "ephemeral"} # <-- This creates a cache breakpoint
}]
}
# 2. Also mark the system prompt
system=[{
"type": "text",
"text": "You are a session memory agent...",
"cache_control": {"type": "ephemeral"}
}]

Why this works:

  • The first background update creates a cache entry for [System + Messages]
  • Subsequent updates with the same message prefix get cache hits
  • Only the new summarization instruction is billed at full price
  • Cache entries have a 5-minute TTL, so rapid updates benefit most

Cost math:

  • Without caching: 5,000 tokens × 3.00/1M=3.00/1M = 0.015 per update
  • With caching: 500 new tokens × 3.00/1M+4,500cached×3.00/1M + 4,500 cached × 0.30/1M = $0.00285
  • Savings: ~80% on background summarization costs

Conclusion

In this cookbook, you learned how to manage long-running Claude conversations through session memory compaction.

What We Covered

✅ Effective compaction prompts - Structure your session memory to preserve user intent, completed work, errors, active work, and key references while discarding filler

✅ Instant compaction - Use background threading to proactively build session memory, eliminating user wait time when context limits are reached

✅ Prompt caching for cost savings - Reduce background update costs by ~80% by reusing the conversation prefix cache

✅ Traditional vs. instant patterns - Understand when to use each approach based on your application needs

Key Takeaways

  1. Weight recency heavily - The end of a conversation is the active working context
  2. Preserve user corrections verbatim - Prevents the model from reverting to old behaviors
  3. Build memory proactively - Don't wait for context limits; start background updates early
  4. Leverage prompt caching - Background summarization can share cache with the main conversation

Next Steps

  • For agentic workflows: See Automatic Context Compaction for SDK-based automatic compaction with tool use
  • For production: Consider persisting session memory to disk rather than keeping it in memory
  • For optimization: Experiment with update frequency thresholds to balance cost vs. freshness
Was this page helpful?