Claude Cookbook

Speculative prompt caching

Reduce time-to-first-token by warming cache speculatively while users formulate their queries.

Anthropic
Anthropic
@Anthropic
Published on May 15, 2025
Was this page helpful?

Speculative Prompt Caching

This cookbook demonstrates "Speculative Prompt Caching" - a pattern that reduces time-to-first-token (TTFT) by warming up the cache while users are still formulating their queries.

Without Speculative Caching:

  1. User types their question (3 seconds)
  2. User submits question
  3. API loads context into cache AND generates response

With Speculative Caching:

  1. User starts typing (cache warming begins immediately)
  2. User continues typing (cache warming completes in background)
  3. User submits question
  4. API uses warm cache to generate response

Setup

First, let's install the required packages:

%pip install anthropic httpx --quiet
Note: you may need to restart the kernel to use updated packages.
import asyncio
import copy
import datetime
import time
import httpx
from anthropic import AsyncAnthropic
# Configuration constants
MODEL = "claude-sonnet-5-5"
SQLITE_SOURCES = {
"btree.h": "https://sqlite.org/src/raw/18e5e7b2124c23426a283523e5f31a4bff029131b795bb82391f9d2f3136fc50?at=btree.h",
"btree.c": "https://sqlite.org/src/raw/63ca6b647342e8cef643863cd0962a542f133e1069460725ba4461dcda92b03c?at=btree.c",
}
DEFAULT_CLIENT_ARGS = {
"system": "You are an expert systems programmer helping analyze database internals.",
"max_tokens": 4096,
}

Helper Functions

Let's set up the functions to download our large context and prepare messages:

async def get_sqlite_sources() -> dict[str, str]:
print("Downloading SQLite source files...")
source_files = {}
start_time = time.time()
async with httpx.AsyncClient(timeout=30.0) as client:
tasks = []
async def download_file(filename: str, url: str) -> tuple[str, str]:
response = await client.get(url, follow_redirects=True)
response.raise_for_status()
print(f"Successfully downloaded {filename}")
return filename, response.text
for filename, url in SQLITE_SOURCES.items():
tasks.append(download_file(filename, url))
results = await asyncio.gather(*tasks)
source_files = dict(results)
duration = time.time() - start_time
print(f"Downloaded {len(source_files)} files in {duration:.2f} seconds")
return source_files
async def create_initial_message():
sources = await get_sqlite_sources()
# Prepare the initial message with the source code as context.
# A Timestamp is included to prevent cache sharing across different runs.
initial_message = {
"role": "user",
"content": [
{
"type": "text",
"text": f"""
Current time: {datetime.datetime.now().strftime("%Y-%m-%d %H:%M:%S")}
Source to Analyze:
btree.h:
```c
{sources["btree.h"]}
```
btree.c:
```c
{sources["btree.c"]}
```""",
"cache_control": {"type": "ephemeral"},
}
],
}
return initial_message
async def sample_one_token(client: AsyncAnthropic, messages: list):
"""Send a single-token request to warm up the cache"""
args = copy.deepcopy(DEFAULT_CLIENT_ARGS)
args["max_tokens"] = 1
await client.messages.create(
messages=messages,
model=MODEL,
**args,
)
def print_query_statistics(response, query_type: str) -> None:
print(f"\n{query_type} query statistics:")
print(f"\tInput tokens: {response.usage.input_tokens}")
print(f"\tOutput tokens: {response.usage.output_tokens}")
print(f"\tCache read input tokens: {getattr(response.usage, 'cache_read_input_tokens', '---')}")
print(
f"\tCache creation input tokens: {getattr(response.usage, 'cache_creation_input_tokens', '---')}"
)

Example 1: Standard Prompt Caching (Without Speculative Caching)

First, let's see how standard prompt caching works. The user types their question, then we send the entire context + question to the API:

async def standard_prompt_caching_demo():
client = AsyncAnthropic()
# Prepare the large context
initial_message = await create_initial_message()
# Simulate user typing time (in real app, this would be actual user input)
print("User is typing their question...")
await asyncio.sleep(3) # Simulate 3 seconds of typing
user_question = "What is the purpose of the BtShared structure?"
print(f"User submitted: {user_question}")
# Now send the full request (context + question)
full_message = copy.deepcopy(initial_message)
full_message["content"].append(
{"type": "text", "text": f"Answer the user's question: {user_question}"}
)
print("\nSending request to API...")
start_time = time.time()
# Measure time to first token
first_token_time = None
async with client.messages.stream(
messages=[full_message],
model=MODEL,
**DEFAULT_CLIENT_ARGS,
) as stream:
async for text in stream.text_stream:
if first_token_time is None and text.strip():
first_token_time = time.time() - start_time
print(f"\n🕐 Time to first token: {first_token_time:.2f} seconds")
break
# Get the full response
response = await stream.get_final_message()
total_time = time.time() - start_time
print(f"Total response time: {total_time:.2f} seconds")
print_query_statistics(response, "Standard Caching")
return first_token_time, total_time
# Run the standard demo
standard_ttft, standard_total = await standard_prompt_caching_demo()
Downloading SQLite source files...
Successfully downloaded btree.h
Successfully downloaded btree.c
Downloaded 2 files in 0.30 seconds
User is typing their question...
User submitted: What is the purpose of the BtShared structure?

Sending request to API...

🕐 Time to first token: 20.87 seconds
Total response time: 28.32 seconds

Standard Caching query statistics:
	Input tokens: 22
	Output tokens: 362
	Cache read input tokens: 0
	Cache creation input tokens: 151629

Example 2: Speculative Prompt Caching

Now let's see how speculative prompt caching improves TTFT by warming the cache while the user is typing:

async def speculative_prompt_caching_demo():
client = AsyncAnthropic()
# The user has a large amount of context they want to interact with,
# in this case it's the sqlite b-tree implementation (~150k tokens).
initial_message = await create_initial_message()
# Start speculative caching while user is typing
print("User is typing their question...")
print("🔥 Starting cache warming in background...")
# While the user is typing out their question, we sample a single token
# from the context the user is going to be interacting with with explicit
# prompt caching turned on to warm up the cache.
cache_task = asyncio.create_task(sample_one_token(client, [initial_message]))
# Simulate user typing time
await asyncio.sleep(3) # Simulate 3 seconds of typing
user_question = "What is the purpose of the BtShared structure?"
print(f"User submitted: {user_question}")
# Ensure cache warming is complete
await cache_task
print("✅ Cache warming completed!")
# Prepare messages for cached query. We make sure we
# reuse the same initial message as was cached to ensure we have a cache hit.
cached_message = copy.deepcopy(initial_message)
cached_message["content"].append(
{"type": "text", "text": f"Answer the user's question: {user_question}"}
)
print("\nSending request to API (with warm cache)...")
start_time = time.time()
# Measure time to first token
first_token_time = None
async with client.messages.stream(
messages=[cached_message],
model=MODEL,
**DEFAULT_CLIENT_ARGS,
) as stream:
async for text in stream.text_stream:
if first_token_time is None and text.strip():
first_token_time = time.time() - start_time
print(f"\n🚀 Time to first token: {first_token_time:.2f} seconds")
break
# Get the full response
response = await stream.get_final_message()
total_time = time.time() - start_time
print(f"Total response time: {total_time:.2f} seconds")
print_query_statistics(response, "Speculative Caching")
return first_token_time, total_time
# Run the speculative caching demo
speculative_ttft, speculative_total = await speculative_prompt_caching_demo()
Downloading SQLite source files...
Successfully downloaded btree.h
Successfully downloaded btree.c
Downloaded 2 files in 0.36 seconds
User is typing their question...
🔥 Starting cache warming in background...
User submitted: What is the purpose of the BtShared structure?
✅ Cache warming completed!

Sending request to API (with warm cache)...

🚀 Time to first token: 1.94 seconds
Total response time: 8.40 seconds

Speculative Caching query statistics:
	Input tokens: 22
	Output tokens: 330
	Cache read input tokens: 151629
	Cache creation input tokens: 0

Performance Comparison

Let's compare the results to see the benefit of speculative caching:

print("=" * 60)
print("PERFORMANCE COMPARISON")
print("=" * 60)
print("\nStandard Prompt Caching:")
print(f" Time to First Token: {standard_ttft:.2f} seconds")
print(f" Total Response Time: {standard_total:.2f} seconds")
print("\nSpeculative Prompt Caching:")
print(f" Time to First Token: {speculative_ttft:.2f} seconds")
print(f" Total Response Time: {speculative_total:.2f} seconds")
ttft_improvement = (standard_ttft - speculative_ttft) / standard_ttft * 100
total_improvement = (standard_total - speculative_total) / standard_total * 100
print("\n🎯 IMPROVEMENTS:")
print(
f" TTFT Improvement: {ttft_improvement:.1f}% ({standard_ttft - speculative_ttft:.2f}s faster)"
)
print(
f" Total Time Improvement: {total_improvement:.1f}% ({standard_total - speculative_total:.2f}s faster)"
)
============================================================
PERFORMANCE COMPARISON
============================================================

Standard Prompt Caching:
  Time to First Token: 20.87 seconds
  Total Response Time: 28.32 seconds

Speculative Prompt Caching:
  Time to First Token: 1.94 seconds
  Total Response Time: 8.40 seconds

🎯 IMPROVEMENTS:
  TTFT Improvement: 90.7% (18.93s faster)
  Total Time Improvement: 70.4% (19.92s faster)

Key Takeaways

  1. Speculative caching dramatically reduces TTFT by warming the cache while users are typing
  2. The pattern is most effective with large contexts (>1000 tokens) that are reused across queries
  3. Implementation is simple - just send a 1-token request while the user is typing
  4. Cache warming happens in parallel with user input, effectively "hiding" the cache creation time

Best Practices

  • Start cache warming as early as possible (e.g., when a user focuses an input field)
  • Use exactly the same context for warming and actual requests to ensure cache hits
  • Monitor cache_read_input_tokens to verify cache hits
  • Add timestamps to prevent unwanted cache sharing across sessions
Was this page helpful?