Claude Cookbook

Citations

Enable Claude to provide detailed source citations when answering document-based questions for verification.

Anthropic
Anthropic
@Anthropic
Published on March 14, 2024
Was this page helpful?

Citations

The Claude API features citation support that enables Claude to provide detailed citations when answering questions about documents. Citations are a valuable affordance in many LLM powered applications to help users track and verify the sources of information in responses.

Citations are supported on all current Claude models; see the citations documentation for the list. This notebook uses claude-sonnet-5-5.

The citations feature is an alternative to prompt-based citation techniques. Using this featue has the following advantages:

  • Prompt-based techniques often require Claude to output full quotes from the source document it intends to cite. This increases output tokens and therefore cost.
  • The citation feature will not return citations pointing to documents or locations that were not provided as valid sources.
  • While testing we found the citation feature to generate citations with higher recall and percision than prompt based techniques.

The documentation for citations can be found here.

Setup

First, let's install the required libraries and initalize our Anthropic client.

%pip install anthropic pymupdf --quiet
import json
import os
import anthropic
ANTHROPIC_API_KEY = os.environ.get("ANTHROPIC_API_KEY")
# ANTHROPIC_API_KEY = "" # Put your API key here!
client = anthropic.Anthropic(api_key=ANTHROPIC_API_KEY)
MODEL = "claude-sonnet-5-5"

Document Types

Citations support three different document types. The type of citation outputted depends on the type of document being cited from:

  • Plain text document citation → char location format
  • PDF document citation → page location format
  • Custom content document citation → content block location format

We will explore working with each of these in the examples below.

Plain Text Documents

With plain text document citations you provide your document as raw text to the model. You can provide one or multiple documents. This text will get automatically chunked into sentences. The model will cite these sentences as appropriate. The model is able to cite multiple sentences together at once in a single citation but will not cite text smaller than a sentence.

Along with the outputted text the API response will include structured data for all citations.

Let's see a complete example using a help center customer chatbot for a made up company PetWorld.

# Read all help center articles and create a list of documents
articles_dir = "./data/help_center_articles"
documents = []
for filename in sorted(os.listdir(articles_dir)):
if filename.endswith(".txt"):
with open(os.path.join(articles_dir, filename)) as f:
content = f.read()
# Split into title and body
title_line, body = content.split("\n", 1)
title = title_line.replace("title: ", "")
documents.append(
{
"type": "document",
"source": {"type": "text", "media_type": "text/plain", "data": body},
"title": title,
"citations": {"enabled": True},
}
)
QUESTION = "I just checked out, where is my order tracking number? Track package is not available on the website yet for my order."
# Add the question to the content
content = documents
response = client.messages.create(
model=MODEL,
max_tokens=2048,
system="You are a customer support bot working for PetWorld. Your task is to provide short, helpful answers to user questions. Since you are in a chat interface avoid providing extra details. You will be given access to PetWorld's help center articles to help you answer questions.",
messages=[
{"role": "user", "content": documents},
{
"role": "user",
"content": [{"type": "text", "text": f"Here is the user's question: {QUESTION}"}],
},
],
)
def visualize_raw_response(response):
raw_response = {"content": []}
print("\n" + "=" * 80 + "\nRaw response:\n" + "=" * 80)
for content in response.content:
if content.type == "text":
block = {"type": "text", "text": content.text}
if hasattr(content, "citations") and content.citations:
block["citations"] = []
for citation in content.citations:
citation_dict = {
"type": citation.type,
"cited_text": citation.cited_text,
"document_title": citation.document_title,
}
if citation.type == "page_location":
citation_dict.update(
{
"start_page_number": citation.start_page_number,
"end_page_number": citation.end_page_number,
}
)
block["citations"].append(citation_dict)
raw_response["content"].append(block)
return json.dumps(raw_response, indent=2)
print(visualize_raw_response(response))
================================================================================
Raw response:
================================================================================
{
  "content": [
    {
      "type": "text",
      "text": "Based on the documentation, I can explain why you don't see tracking yet: "
    },
    {
      "type": "text",
      "text": "You'll receive an email with your tracking number once your order ships. If you don't receive a tracking number within 48 hours of your order confirmation, please contact our customer support team for assistance.",
      "citations": [
        {
          "type": "char_location",
          "cited_text": "Once your order ships, you'll receive an email with a tracking number. ",
          "document_title": "Order Tracking Information"
        },
        {
          "type": "char_location",
          "cited_text": "If you haven't received a tracking number within 48 hours of your order confirmation, please contact our customer support team.",
          "document_title": "Order Tracking Information"
        }
      ]
    },
    {
      "type": "text",
      "text": "\n\nSince you just checked out, your order likely hasn't shipped yet. Once it ships, you'll receive the tracking information via email."
    }
  ]
}

Visualizing Citations

By leveraging the citation data, we can create UIs that:

  1. Show users exactly where information comes from
  2. Link directly to source documents
  3. Highlight cited text in context
  4. Build trust through transparent sourcing

Below is a simple visualization function that transforms Claude's structured citations into a readable format with numbered references, similar to academic papers.

The function takes Claude's response object and outputs:

  • Text with numbered citation markers (e.g., "The answer [1] includes this fact [2]")
  • A numbered reference list showing each cited text and its source document
def visualize_citations(response):
"""
Takes a response object and returns a string with numbered citations.
Example output: "here is the plain text answer [1][2] here is some more text [3]"
with a list of citations below.
"""
# Dictionary to store unique citations
citations_dict = {}
citation_counter = 1
# Final formatted text
formatted_text = ""
citations_list = []
print("\n" + "=" * 80 + "\nFormatted response:\n" + "=" * 80)
for content in response.content:
if content.type == "text":
text = content.text
if hasattr(content, "citations") and content.citations:
# Sort citations by their appearance in the text
def get_sort_key(citation):
if hasattr(citation, "start_char_index"):
return citation.start_char_index
elif hasattr(citation, "start_page_number"):
return citation.start_page_number
elif hasattr(citation, "start_block_index"):
return citation.start_block_index
return 0 # fallback
sorted_citations = sorted(content.citations, key=get_sort_key)
# Process each citation
for citation in sorted_citations:
doc_title = citation.document_title
cited_text = citation.cited_text.replace("\n", " ").replace("\r", " ")
# Remove any multiple spaces that might have been created
cited_text = " ".join(cited_text.split())
# Create a unique key for this citation
citation_key = f"{doc_title}:{cited_text}"
# If this is a new citation, add it to our dictionary
if citation_key not in citations_dict:
citations_dict[citation_key] = citation_counter
citations_list.append(
f'[{citation_counter}] "{cited_text}" found in "{doc_title}"'
)
citation_counter += 1
# Add the citation number to the text
citation_num = citations_dict[citation_key]
text += f" [{citation_num}]"
formatted_text += text
# Combine the formatted text with the citations list
final_output = formatted_text + "\n\n" + "\n".join(citations_list)
return final_output
formatted_response = visualize_citations(response)
print(formatted_response)
================================================================================
Formatted response:
================================================================================
Based on the documentation, I can explain why you don't see tracking yet: You'll receive an email with your tracking number once your order ships. If you don't receive a tracking number within 48 hours of your order confirmation, please contact our customer support team for assistance. [1] [2]

Since you just checked out, your order likely hasn't shipped yet. Once it ships, you'll receive the tracking information via email.

[1] "Once your order ships, you'll receive an email with a tracking number." found in "Order Tracking Information"
[2] "If you haven't received a tracking number within 48 hours of your order confirmation, please contact our customer support team." found in "Order Tracking Information"

PDF Documents

When working with PDFs, Claude can provide citations that reference specific page numbers, making it easy to track information sources. Here's how PDF citations work:

  • PDF document content is provided as base64-encoded data
  • Text is automatically chunked into sentences
  • Citations include page numbers (1-indexed) where the information was found
  • The model can cite multiple sentences together in a single citation but won't cite text smaller than a sentence
  • While images are processed, only text content can be cited at this time

Below is an example using the Constitutional AI paper to demonstrate PDF citations:

import base64
import json
# Read and encode the PDF
pdf_path = "data/Constitutional AI.pdf"
with open(pdf_path, "rb") as f:
pdf_data = base64.b64encode(f.read()).decode()
pdf_response = client.messages.create(
model=MODEL,
max_tokens=2048,
messages=[
{
"role": "user",
"content": [
{
"type": "document",
"source": {"type": "base64", "media_type": "application/pdf", "data": pdf_data},
"title": "Constitutional AI Paper",
"citations": {"enabled": True},
},
{"type": "text", "text": "What is the main idea of Constitutional AI?"},
],
}
],
)
print(visualize_raw_response(pdf_response))
print(visualize_citations(pdf_response))
================================================================================
Raw response:
================================================================================
{
  "content": [
    {
      "type": "text",
      "text": "Based on the paper, here are the key aspects of Constitutional AI:\n\n"
    },
    {
      "type": "text",
      "text": "Constitutional AI is a method for training a harmless AI assistant through self-improvement, without any human labels identifying harmful outputs. The only human oversight is provided through a list of rules or principles, hence the name \"Constitutional AI\".",
      "citations": [
        {
          "type": "page_location",
          "cited_text": "We experiment with methods for training a harmless AI assistant through self\u0002improvement, without any human labels identifying harmful outputs. The only human\r\noversight is provided through a list of rules or principles, and so we refer to the method as\r\n\u2018Constitutional AI\u2019. ",
          "document_title": "Constitutional AI Paper",
          "start_page_number": 1,
          "end_page_number": 2
        }
      ]
    },
    {
      "type": "text",
      "text": "\n\nThe process involves two main phases:\n\n1. Supervised Learning Phase:\n"
    },
    {
      "type": "text",
      "text": "In this phase, they sample from an initial model, generate self-critiques and revisions, and then finetune the original model on revised responses.",
      "citations": [
        {
          "type": "page_location",
          "cited_text": "In the supervised phase we sample from an initial model, then generate\r\nself-critiques and revisions, and then finetune the original model on revised responses. ",
          "document_title": "Constitutional AI Paper",
          "start_page_number": 1,
          "end_page_number": 2
        }
      ]
    },
    {
      "type": "text",
      "text": "\n\n2. Reinforcement Learning Phase:\n"
    },
    {
      "type": "text",
      "text": "In this phase, they:\n- Sample from the finetuned model\n- Use a model to evaluate which of two samples is better\n- Train a preference model from this dataset of AI preferences\n- Use \"RL from AI Feedback\" (RLAIF)",
      "citations": [
        {
          "type": "page_location",
          "cited_text": "In\r\nthe RL phase, we sample from the finetuned model, use a model to evaluate which of the\r\ntwo samples is better, and then train a preference model from this dataset of AI prefer\u0002ences. We then train with RL using the preference model as the reward signal, i.e. we\r\nuse \u2018RL from AI Feedback\u2019 (RLAIF). ",
          "document_title": "Constitutional AI Paper",
          "start_page_number": 1,
          "end_page_number": 2
        }
      ]
    },
    {
      "type": "text",
      "text": "\n\nThe key outcomes are:\n\n"
    },
    {
      "type": "text",
      "text": "- They are able to train a harmless but non-evasive AI assistant that engages with harmful queries by explaining its objections to them\n- Both the SL and RL methods can leverage chain-of-thought style reasoning to improve human-judged performance and transparency of AI decision making\n- These methods make it possible to control AI behavior more precisely and with far fewer human labels",
      "citations": [
        {
          "type": "page_location",
          "cited_text": "As a result we are able to train a harmless but non\u0002evasive AI assistant that engages with harmful queries by explaining its objections to them.\r\nBoth the SL and RL methods can leverage chain-of-thought style reasoning to improve the\r\nhuman-judged performance and transparency of AI decision making. These methods make\r\nit possible to control AI behavior more precisely and with far fewer human labels.\r\n",
          "document_title": "Constitutional AI Paper",
          "start_page_number": 1,
          "end_page_number": 2
        }
      ]
    },
    {
      "type": "text",
      "text": "\n\n"
    },
    {
      "type": "text",
      "text": "The ultimate goal is not to completely remove human supervision, but rather to make it more efficient, transparent and targeted. While this work reduces reliance on human supervision for harmlessness, they still relied on human supervision in the form of helpfulness labels. The researchers expect it is possible to achieve helpfulness and instruction-following without human feedback, starting from only a pretrained LM and extensive prompting, but leave this for future work.",
      "citations": [
        {
          "type": "page_location",
          "cited_text": "By removing human feedback labels for harmlessness, we have moved further away from reliance on human\r\nsupervision, and closer to the possibility of a self-supervised approach to alignment. However, in this work\r\nwe still relied on human supervision in the form of helpfulness labels. We expect it is possible to achieve help\u0002fulness and instruction-following without human feedback, starting from only a pretrained LM and extensive\r\nprompting, but we leave this for future work.\r\nOur ultimate goal is not to remove human supervision entirely, but to make it more efficient, transparent, and\r\ntargeted. ",
          "document_title": "Constitutional AI Paper",
          "start_page_number": 15,
          "end_page_number": 16
        }
      ]
    }
  ]
}

================================================================================
Formatted response:
================================================================================
Based on the paper, here are the key aspects of Constitutional AI:

Constitutional AI is a method for training a harmless AI assistant through self-improvement, without any human labels identifying harmful outputs. The only human oversight is provided through a list of rules or principles, hence the name "Constitutional AI". [1]

The process involves two main phases:

1. Supervised Learning Phase:
In this phase, they sample from an initial model, generate self-critiques and revisions, and then finetune the original model on revised responses. [2]

2. Reinforcement Learning Phase:
In this phase, they:
- Sample from the finetuned model
- Use a model to evaluate which of two samples is better
- Train a preference model from this dataset of AI preferences
- Use "RL from AI Feedback" (RLAIF) [3]

The key outcomes are:

- They are able to train a harmless but non-evasive AI assistant that engages with harmful queries by explaining its objections to them
- Both the SL and RL methods can leverage chain-of-thought style reasoning to improve human-judged performance and transparency of AI decision making
- These methods make it possible to control AI behavior more precisely and with far fewer human labels [4]

The ultimate goal is not to completely remove human supervision, but rather to make it more efficient, transparent and targeted. While this work reduces reliance on human supervision for harmlessness, they still relied on human supervision in the form of helpfulness labels. The researchers expect it is possible to achieve helpfulness and instruction-following without human feedback, starting from only a pretrained LM and extensive prompting, but leave this for future work. [5]

[1] "We experiment with methods for training a harmless AI assistant through selfimprovement, without any human labels identifying harmful outputs. The only human oversight is provided through a list of rules or principles, and so we refer to the method as ‘Constitutional AI’." found in "Constitutional AI Paper"
[2] "In the supervised phase we sample from an initial model, then generate self-critiques and revisions, and then finetune the original model on revised responses." found in "Constitutional AI Paper"
[3] "In the RL phase, we sample from the finetuned model, use a model to evaluate which of the two samples is better, and then train a preference model from this dataset of AI preferences. We then train with RL using the preference model as the reward signal, i.e. we use ‘RL from AI Feedback’ (RLAIF)." found in "Constitutional AI Paper"
[4] "As a result we are able to train a harmless but nonevasive AI assistant that engages with harmful queries by explaining its objections to them. Both the SL and RL methods can leverage chain-of-thought style reasoning to improve the human-judged performance and transparency of AI decision making. These methods make it possible to control AI behavior more precisely and with far fewer human labels." found in "Constitutional AI Paper"
[5] "By removing human feedback labels for harmlessness, we have moved further away from reliance on human supervision, and closer to the possibility of a self-supervised approach to alignment. However, in this work we still relied on human supervision in the form of helpfulness labels. We expect it is possible to achieve helpfulness and instruction-following without human feedback, starting from only a pretrained LM and extensive prompting, but we leave this for future work. Our ultimate goal is not to remove human supervision entirely, but to make it more efficient, transparent, and targeted." found in "Constitutional AI Paper"

Custom Content Documents

While plain text documents are automatically chunked into sentences, custom content documents give you complete control over citation granularity. This API shape allows you to:

  • Define your own chunks of any size
  • Control the minimum citation unit
  • Optimize for documents that don't work well with sentence chunking

In the example below, we use the same help center articles as the plain text example above, but instead of allowing sentence-level citations, we'll treat each article as a single chunk. This demonstrates how the choice of document type affects citation behavior and granularity. You will notice that the cited_text is the entire article in contrast to a sentence from the source article.

# Read all help center articles and create a list of custom content documents
articles_dir = "./data/help_center_articles"
documents = []
for filename in sorted(os.listdir(articles_dir)):
if filename.endswith(".txt"):
with open(os.path.join(articles_dir, filename)) as f:
content = f.read()
# Split into title and body
title_line, body = content.split("\n", 1)
title = title_line.replace("title: ", "")
documents.append(
{
"type": "document",
"source": {"type": "content", "content": [{"type": "text", "text": body}]},
"title": title,
"citations": {"enabled": True},
}
)
QUESTION = "I just checked out, where is my order tracking number? Track package is not available on the website yet for my order."
custom_content_response = client.messages.create(
model=MODEL,
max_tokens=2048,
system="You are a customer support bot working for PetWorld. Your task is to provide short, helpful answers to user questions. Since you are in a chat interface avoid providing extra details. You will be given access to PetWorld's help center articles to help you answer questions.",
messages=[
{"role": "user", "content": documents},
{
"role": "user",
"content": [{"type": "text", "text": f"Here is the user's question: {QUESTION}"}],
},
],
)
print(visualize_raw_response(custom_content_response))
print(visualize_citations(custom_content_response))
================================================================================
Raw response:
================================================================================
{
  "content": [
    {
      "type": "text",
      "text": "You should receive an email with your tracking number once your order ships. If it's been less than 48 hours since your order confirmation, please wait as the tracking number may not be available yet. If you haven't received a tracking number after 48 hours, please contact our customer support team for assistance.",
      "citations": [
        {
          "type": "content_block_location",
          "cited_text": "Once your order ships, you'll receive an email with a tracking number. To track your package, log in to your PetWorld account and go to \"Order History.\" Click on the order you want to track and select \"Track Package.\" This will show you the current status and estimated delivery date. You can also enter the tracking number directly on our shipping partner's website for more detailed information. If you haven't received a tracking number within 48 hours of your order confirmation, please contact our customer support team.",
          "document_title": "Order Tracking Information"
        }
      ]
    }
  ]
}

================================================================================
Formatted response:
================================================================================
You should receive an email with your tracking number once your order ships. If it's been less than 48 hours since your order confirmation, please wait as the tracking number may not be available yet. If you haven't received a tracking number after 48 hours, please contact our customer support team for assistance. [1]

[1] "Once your order ships, you'll receive an email with a tracking number. To track your package, log in to your PetWorld account and go to "Order History." Click on the order you want to track and select "Track Package." This will show you the current status and estimated delivery date. You can also enter the tracking number directly on our shipping partner's website for more detailed information. If you haven't received a tracking number within 48 hours of your order confirmation, please contact our customer support team." found in "Order Tracking Information"

Using the Context Field

The context field allows you to provide additional information about a document that Claude can use when generating responses, but that won't be cited. This is useful for:

In the example below, we provide a loyalty program article with a warning in the context field. Notice how Claude can use the information in the context to inform its response but the context field content is not available for citation.

import json
# Create a document with context field
document = {
"type": "document",
"source": {
"type": "text",
"media_type": "text/plain",
"data": "PetWorld offers a loyalty program where customers earn 1 point for every dollar spent. Once you accumulate 100 points, you'll receive a $5 reward that can be used on your next purchase. Points expire 12 months after they are earned. You can check your point balance in your account dashboard or by asking customer service.",
},
"title": "Loyalty Program Details",
"context": "WARNING: This article has not been updated in 12 months. Content may be out of date. Be sure to inform the user this content may be incorrect after providing guidance.",
"citations": {"enabled": True},
}
QUESTION = "How does PetWorld's loyalty program work? When do points expire?"
context_response = client.messages.create(
model=MODEL,
max_tokens=2048,
messages=[{"role": "user", "content": [document, {"type": "text", "text": QUESTION}]}],
)
print(visualize_raw_response(context_response))
print(visualize_citations(context_response))
================================================================================
Raw response:
================================================================================
{
  "content": [
    {
      "type": "text",
      "text": "Let me explain PetWorld's loyalty program based on the provided information:\n\n"
    },
    {
      "type": "text",
      "text": "PetWorld's loyalty program is straightforward - you earn 1 point for every dollar you spend. These points can be redeemed once you reach 100 points, which will get you a $5 reward that you can use on your next purchase.",
      "citations": [
        {
          "type": "char_location",
          "cited_text": "PetWorld offers a loyalty program where customers earn 1 point for every dollar spent. Once you accumulate 100 points, you'll receive a $5 reward that can be used on your next purchase. ",
          "document_title": "Loyalty Program Details"
        }
      ]
    },
    {
      "type": "text",
      "text": "\n\n"
    },
    {
      "type": "text",
      "text": "Points have an expiration period of 12 months from the date they are earned.",
      "citations": [
        {
          "type": "char_location",
          "cited_text": "Points expire 12 months after they are earned. ",
          "document_title": "Loyalty Program Details"
        }
      ]
    },
    {
      "type": "text",
      "text": "\n\n"
    },
    {
      "type": "text",
      "text": "You can easily keep track of your points by either checking your account dashboard or contacting customer service.",
      "citations": [
        {
          "type": "char_location",
          "cited_text": "You can check your point balance in your account dashboard or by asking customer service.",
          "document_title": "Loyalty Program Details"
        }
      ]
    },
    {
      "type": "text",
      "text": "\n\nPlease note that since this information is from an article that hasn't been updated in 12 months, some details of the program may have changed. It would be best to verify the current terms with PetWorld directly."
    }
  ]
}

================================================================================
Formatted response:
================================================================================
Let me explain PetWorld's loyalty program based on the provided information:

PetWorld's loyalty program is straightforward - you earn 1 point for every dollar you spend. These points can be redeemed once you reach 100 points, which will get you a $5 reward that you can use on your next purchase. [1]

Points have an expiration period of 12 months from the date they are earned. [2]

You can easily keep track of your points by either checking your account dashboard or contacting customer service. [3]

Please note that since this information is from an article that hasn't been updated in 12 months, some details of the program may have changed. It would be best to verify the current terms with PetWorld directly.

[1] "PetWorld offers a loyalty program where customers earn 1 point for every dollar spent. Once you accumulate 100 points, you'll receive a $5 reward that can be used on your next purchase." found in "Loyalty Program Details"
[2] "Points expire 12 months after they are earned." found in "Loyalty Program Details"
[3] "You can check your point balance in your account dashboard or by asking customer service." found in "Loyalty Program Details"

PDF Highlighting

One limitation with PDF citations is only the page numbers are returned. You can use third party libraries to match the returned cited text with page contents to draw attention to the cited content. This cell demonstrates PDF citation highlighting using Claude and PyMuPDF, creating a new annotated PDF:

import fitz # PyMuPDF
# Setup paths and read PDF
pdf_path = "data/Amazon-com-Inc-2023-Shareholder-Letter.pdf"
output_pdf_path = "data/Amazon-com-Inc-2023-Shareholder-Letter-highlighted.pdf"
# Read and encode the PDF
with open(pdf_path, "rb") as f:
pdf_data = base64.b64encode(f.read()).decode()
response = client.messages.create(
model=MODEL,
max_tokens=2048,
messages=[
{
"role": "user",
"content": [
{
"type": "document",
"source": {"type": "base64", "media_type": "application/pdf", "data": pdf_data},
"title": "Amazon 2023 Shareholder Letter",
"citations": {"enabled": True},
},
{
"type": "text",
"text": "What was Amazon's total revenue in 2023 and how much did it grow year-over-year?",
},
],
}
],
)
print(visualize_raw_response(response))
# Collect PDF citations
pdf_citations = []
for content in response.content:
if hasattr(content, "citations") and content.citations:
for citation in content.citations:
if citation.type == "page_location":
pdf_citations.append(citation)
doc = fitz.open(pdf_path)
# Process each citation
for citation in pdf_citations:
if citation.type == "page_location":
text_to_find = citation.cited_text.replace("\u0002", "")
start_page = citation.start_page_number - 1 # Convert to 0-based index
end_page = citation.end_page_number - 2
# Process each page in the citation range
for page_num in range(start_page, end_page + 1):
page = doc[page_num]
text_instances = page.search_for(text_to_find.strip())
if text_instances:
print(f"Found cited text on page {page_num + 1}")
for inst in text_instances:
highlight = page.add_highlight_annot(inst)
highlight.set_colors({"stroke": (1, 1, 0)}) # Yellow highlight
highlight.update()
else:
print(f"{text_to_find} not found on page {page_num + 1}")
# Save the new PDF
doc.save(output_pdf_path)
doc.close()
print(f"\nCreated highlighted PDF at: {output_pdf_path}")
================================================================================
Raw response:
================================================================================
{
  "content": [
    {
      "type": "text",
      "text": "According to the letter, "
    },
    {
      "type": "text",
      "text": "Amazon's total revenue grew 12% year-over-year (\"YoY\") from $514B to $575B in 2023",
      "citations": [
        {
          "type": "page_location",
          "cited_text": "In 2023, Amazon\u2019s total revenue grew 12% year-over-year (\u201cYoY\u201d) from $514B to $575B. ",
          "document_title": "Amazon 2023 Shareholder Letter",
          "start_page_number": 1,
          "end_page_number": 2
        }
      ]
    },
    {
      "type": "text",
      "text": ".\n\nBreaking this down by segment:\n"
    },
    {
      "type": "text",
      "text": "\n- North America revenue increased 12% YoY from $316B to $353B\n- International revenue grew 11% YoY from $118B to $131B  \n- AWS revenue increased 13% YoY from $80B to $91B",
      "citations": [
        {
          "type": "page_location",
          "cited_text": "By segment, North\r\nAmerica revenue increased 12% YoY from $316B to $353B, International revenue grew 11% YoY from\r\n$118B to $131B, and AWS revenue increased 13% YoY from $80B to $91B.\r\n",
          "document_title": "Amazon 2023 Shareholder Letter",
          "start_page_number": 1,
          "end_page_number": 2
        }
      ]
    }
  ]
}
Found cited text on page 1
Found cited text on page 1

Created highlighted PDF at: data/Amazon-com-Inc-2023-Shareholder-Letter-highlighted.pdf
Was this page helpful?