Claude Cookbook

Best practices for using vision with Claude

Tips and techniques for optimal image processing performance with Claude's vision capabilities.

Alex Albert
Alex Albert
@alexalbertt
Published on May 8, 2024
Was this page helpful?

Best practices for using vision with Claude

Vision allows for a new mode of interaction with Claude. We’ve compiled a few tips for getting the best performance on your images. Before we get to that, let's first setup the code we need to run the notebook.

%pip install anthropic IPython
import base64
from anthropic import Anthropic
from IPython.display import Image
client = Anthropic()
MODEL_NAME = "claude-opus-5-5"
def get_base64_encoded_image(image_path):
with open(image_path, "rb") as image_file:
binary_data = image_file.read()
base_64_encoded_data = base64.b64encode(binary_data)
base64_string = base_64_encoded_data.decode("utf-8")
return base64_string
def get_response_text(response):
# The response may lead with a thinking block, so read text blocks by type, not position.
return "".join(block.text for block in response.content if block.type == "text")

Applying traditional techniques to multimodal

You can fix hallucination issues with traditional prompt engineering techniques like role assignment. Let’s see an example of this:

Suppose I want Claude to count the number of dogs in this image:

Image(filename="../images/best_practices/nine_dogs.jpg")

Output image

message_list = [
{
"role": "user",
"content": [
{
"type": "image",
"source": {
"type": "base64",
"media_type": "image/jpeg",
"data": get_base64_encoded_image("../images/best_practices/nine_dogs.jpg"),
},
},
{"type": "text", "text": "How many dogs are in this picture?"},
],
}
]
response = client.messages.create(model=MODEL_NAME, max_tokens=2048, messages=message_list)
print(get_response_text(response))
The image shows a group of 10 dogs of various breeds sitting together in a grassy field with flowers in the background. The breeds appear to include Border Collies, an Australian Shepherd, and a Terrier mix, though I can't say for certain. The dogs have different colored coats including black, white, brown, and gray. They are all attentively facing the camera, likely posing for the photo.

There's only 9 dogs but Claude thinks there is 10! Let’s apply a little prompt engineering and and try again.

message_list = [
{
"role": "user",
"content": [
{
"type": "image",
"source": {
"type": "base64",
"media_type": "image/jpeg",
"data": get_base64_encoded_image("../images/best_practices/nine_dogs.jpg"),
},
},
{
"type": "text",
"text": "You have perfect vision and pay great attention to detail which makes you an expert at counting objects in images. How many dogs are in this picture? Before providing the answer in <answer> tags, think step by step in <thinking> tags and analyze every part of the image.",
},
],
}
]
response = client.messages.create(model=MODEL_NAME, max_tokens=2048, messages=message_list)
print(get_response_text(response))
<thinking>
To accurately count the number of dogs in this image, I'll visually scan the image from left to right, focusing on each individual dog.

Starting on the left side, I see two black dogs standing next to each other. Moving to the right, there's a white and gray dog, then a brown and white dog, then a predominantly black dog with white markings.

Continuing to the right, I see a mostly black dog, then a black and white border collie type dog, then another dog with black and white fur.

Scanning the remaining right portion of the image, I see one more brown and white dog.

After carefully examining each dog in the photo, it appears I have accounted for all the dogs present.
</thinking>

<answer>There are 9 dogs total in this image of a diverse group of dogs sitting together in grass with some flowers in the background.</answer>

Great! After applying some prompt engineering to the prompt, we see that Claude now counts correctly that there is 9 dogs.

Visual prompting

Images as input allows for prompts to now be given within the image itself. Let’s take a look at some examples.

In this image, we write some text and draw an arrow on it. Let’s just pass this in to Claude with no accompanying text prompt.

Image(filename="../images/best_practices/circle.png")

Output image

message_list = [
{
"role": "user",
"content": [
{
"type": "image",
"source": {
"type": "base64",
"media_type": "image/png",
"data": get_base64_encoded_image("../images/best_practices/circle.png"),
},
},
],
}
]
response = client.messages.create(model=MODEL_NAME, max_tokens=2048, messages=message_list)
print(get_response_text(response))
The image shows a simple black circle outline on a white background. Inside the circle, there is a straight horizontal line segment that does not touch the circle's edges. The circle and line are both drawn with thin, black strokes, giving the appearance of a basic geometric diagram or symbol.

As you can see, Claude tried to describe the image as we didn’t give it a question. Let’s add a question to the image and pass it in again.

Image(filename="../images/best_practices/labeled_circle.png")

Output image

message_list = [
{
"role": "user",
"content": [
{
"type": "image",
"source": {
"type": "base64",
"media_type": "image/png",
"data": get_base64_encoded_image("../images/best_practices/labeled_circle.png"),
},
},
],
}
]
response = client.messages.create(model=MODEL_NAME, max_tokens=2048, messages=message_list)
print(get_response_text(response))
The area of the circle is πr^2, where r is the radius of the circle. The question states that the radius is 12, so the area would be π(12)^2 = 144π square units.

We can also highlight specific parts of the image and ask questions about it.

What’s the difference between these two numbers?

Image(filename="../images/best_practices/table.png")

Output image

message_list = [
{
"role": "user",
"content": [
{
"type": "image",
"source": {
"type": "base64",
"media_type": "image/png",
"data": get_base64_encoded_image("../images/best_practices/table.png"),
},
},
{"type": "text", "text": "What’s the difference between these two numbers?"},
],
}
]
response = client.messages.create(model=MODEL_NAME, max_tokens=2048, messages=message_list)
print(get_response_text(response))
The difference between North America's net sales for the twelve months ended December 31, 2023 ($352,828) and December 31, 2022 ($315,880) is $36,948.

Few-shot examples

Adding examples to prompts still improves accuracy with visual tasks as well. Let’s ask Claude to read a picture of a speedometer.

Image(filename="../images/best_practices/140.png")

Output image

message_list = [
{
"role": "user",
"content": [
{
"type": "image",
"source": {
"type": "base64",
"media_type": "image/png",
"data": get_base64_encoded_image("../images/best_practices/140.png"),
},
},
{"type": "text", "text": "What speed am I going?"},
],
}
]
response = client.messages.create(model=MODEL_NAME, max_tokens=2048, messages=message_list)
print(get_response_text(response))
The speedometer in the image is showing a speed of 140 kilometers/hour (or about 87 miles/hour).

Claude’s answer doesn’t look quite right here, it thinks we are going 140km/hour and not 140 miles/hour! Let’s try again but this time let’s add some examples to the prompt.

message_list = [
{
"role": "user",
"content": [
{
"type": "image",
"source": {
"type": "base64",
"media_type": "image/png",
"data": get_base64_encoded_image("../images/best_practices/70.png"),
},
},
{"type": "text", "text": "What speed am I going?"},
],
},
{
"role": "assistant",
"content": [{"type": "text", "text": "You are going 70 miles per hour."}],
},
{
"role": "user",
"content": [
{
"type": "image",
"source": {
"type": "base64",
"media_type": "image/png",
"data": get_base64_encoded_image("../images/best_practices/100.png"),
},
},
{"type": "text", "text": "What speed am I going?"},
],
},
{
"role": "assistant",
"content": [{"type": "text", "text": "You are going 100 miles per hour."}],
},
{
"role": "user",
"content": [
{
"type": "image",
"source": {
"type": "base64",
"media_type": "image/png",
"data": get_base64_encoded_image("../images/best_practices/140.png"),
},
},
{"type": "text", "text": "What speed am I going?"},
],
},
]
response = client.messages.create(model=MODEL_NAME, max_tokens=2048, messages=message_list)
print(get_response_text(response))
The speedometer in the image shows that you are going 140 miles per hour.

Perfect! With those examples, Claude learned how to read the speed on the speedometer. Note though that few-shot prompting with images doesn't always work but it is worth trying on your use case.

Multiple images as input

Claude can also accept and reason over multiple images at once within the prompt as well! For example, let’s say you had a really large image - like an image of a long receipt! We can split that image up into chunks and feed each one of those chunks into Claude.

Image(filename="../images/best_practices/receipt1.png")

Output image

Image(filename="../images/best_practices/receipt2.png")

Output image

message_list = [
{
"role": "user",
"content": [
{
"type": "image",
"source": {
"type": "base64",
"media_type": "image/png",
"data": get_base64_encoded_image("../images/best_practices/receipt1.png"),
},
},
{
"type": "image",
"source": {
"type": "base64",
"media_type": "image/png",
"data": get_base64_encoded_image("../images/best_practices/receipt2.png"),
},
},
{"type": "text", "text": "Output the name of the restaurant and the total."},
],
}
]
response = client.messages.create(model=MODEL_NAME, max_tokens=2048, messages=message_list)
print(get_response_text(response))
The name of the restaurant is The Breakfast Club and the total amount on the receipt is $78.86.

Object identification from examples

With image input, you can pass in other images to the prompt and Claude will use that information to answer questions. Let’s see an example of this.

Suppose we were trying to identify the type of pant in an image. We can provide Claude some examples of different types of pants in the prompt.

Image(filename="../images/best_practices/officer_example.png")

Output image

message_list = [
{
"role": "user",
"content": [
{
"type": "image",
"source": {
"type": "base64",
"media_type": "image/png",
"data": get_base64_encoded_image("../images/best_practices/wrinkle.png"),
},
},
{
"type": "image",
"source": {
"type": "base64",
"media_type": "image/png",
"data": get_base64_encoded_image("../images/best_practices/officer.png"),
},
},
{
"type": "image",
"source": {
"type": "base64",
"media_type": "image/png",
"data": get_base64_encoded_image("../images/best_practices/chinos.png"),
},
},
{
"type": "image",
"source": {
"type": "base64",
"media_type": "image/png",
"data": get_base64_encoded_image(
"../images/best_practices/officer_example.png"
),
},
},
{
"type": "text",
"text": "These pants are (in order) WRINKLE-RESISTANT DRESS PANT, ITALIAN MELTON OFFICER PANT, SLIM RAPID MOVEMENT CHINO. What pant is shown in the last image?",
},
],
}
]
response = client.messages.create(model=MODEL_NAME, max_tokens=2048, messages=message_list)
print(get_response_text(response))
The last image shows a person wearing light gray wool dress pants or trousers paired with brown leather dress shoes or loafers. Based on the texture and drape of the fabric, these appear to be the Italian Melton Officer pants that were shown in the second product image.
Was this page helpful?