Claude Cookbook

Giving Claude a zoom tool for reading fine image detail

Give Claude a zoom tool that crops a region and magnifies it for detailed analysis of charts, documents, and diagrams.

Nadine Yasser
Nadine Yasser
@nadine-anthropic
Brad Abrams
Brad Abrams
@bradabrams
Published on November 22, 2025
Was this page helpful?

Giving Claude a Zoom Tool for Reading Fine Image Detail

Introduction

When a detail in an image is too small to make out, you lean in and look closer. Claude can't do that on its own: it sees an image once, at a fixed effective resolution, and when a chart label or a pair of closely spaced lines is too small at that resolution, no amount of prompting recovers it.

The zoom tool gives Claude the lean-in move.

When Claude asks for a closer look at a region, the tool crops that region out of the full-resolution original image and returns it magnified, so the small thing becomes legible. This notebook builds that tool, and on a public chart-reading benchmark it more than doubles accuracy (results below). Why magnification works, in terms of how Claude actually sees images, comes a little later.

By the end of this cookbook, you'll be able to:

  • Pre-resize images with the public docs' resized_size() reference implementation, so the pixel coordinates Claude emits map 1:1 onto the image you hold
  • Define a self-contained zoom tool — absolute pixel coordinates in, a budget-filling magnified crop out — you can lift into any project
  • Run the agentic loop around it, including the stop-reason handling that keeps long, thinking-heavy turns from silently truncating

Charts are this notebook's running example, but the same pattern applies anywhere detail is small relative to the image: dense documents, UI screenshots, schematics, scanned forms, photos of labels.

The zoom-tool loop: one user message carries the question and the chart image to Claude; Claude sees the image in 28-by-28-pixel patches, and when a detail is too small it calls zoom(x1, y1, x2, y2) in pixel coordinates; your handle_zoom() implementation crops that region from the full-resolution original and returns it magnified; the exchange repeats until Claude answers — here, that the Widget-E line is higher.

The Results, Up Front

An example problem

A dense six-series line chart of monthly production by product line, with a tiny peak annotation and several close crossings.

At month 48, which product line has the higher value: Widget-A or Widget-E? At that month the two lines sit about 26 units apart — roughly 8 pixels in this rendering — right next to a genuine crossing. (This is a demonstration problem this notebook generates for itself, in the style of the dense real-world charts the benchmark below uses; the benchmark's own questions are a held-out evaluation set and are not reproduced here.)

With and without the tool

Asked cold, the model answers Widget-A — confidently, usually narrating the nearby crossing as if it had already happened — and it is wrong in 36 of 40 recorded attempts (90%). Given the zoom tool, it zooms in on the crossing repeatedly, each crop tighter than the last, reads the ordering from the magnified view, and answers Widget-E — correctly, in 40 of 40 recorded attempts (100%) with exactly the code this notebook builds. (Those are repeated runs of this one demonstration problem; the benchmark numbers below are a separate, single-pass measurement.) You will run exactly this exchange yourself later in the notebook.

The numbers

The same pattern, measured on Chartography — a public benchmark from Surge AI of 100 chart-reading questions over dense, real-world charts — by asking every question twice per model (with and without the tool) and grading free-form answers with a model judge per the dataset card. Each bar below is one model in one condition — accuracy over all 100 questions — and the arrows mark what adding the tool changes; mean per-question costs are in the figure note. The tool buys its accuracy with extra tokens: each zoom call re-sends the conversation plus a magnified crop.

Grouped bar chart of accuracy on Chartography: for each model, a translucent bar for the no-tool condition and a solid bar for the zoom-tool condition, with an arrow marking the improvement. claude-fable-5 rises from 29% to 73% (+44 points); claude-sonnet-5 from 13% to 44% (+31 points). The figure note lists mean cost per question: claude-fable-5 0.08 without the tool and 0.95 with it; claude-sonnet-5 0.02 and 0.64.

These numbers come from running the benchmark against the public Claude API with the models named on the chart: accuracy over all 100 questions per model per condition (2026-07-18), and cost as the mean of a 30-question usage sample (2026-07-19) at public API prices (Sonnet 5 at its introductory price), judge excluded. The zoom arms were measured with prompt caching and the no-tool arms as single uncached calls, since caching does not apply to one-shot requests; the loop's wrap-up call misses the cache, so an optimized client runs slightly cheaper.

Note: Chartography is a held-out evaluation set — don't use it for training (the dataset card ships a canary string for exactly that purpose). Prompts, golden answers, and metadata are © Surge AI, CC BY 4.0. Chart images sourced from the web remain the property of their original rights holders; this cookbook redistributes nothing from the dataset.

Prerequisites

Required Knowledge:

Required Tools:

Setup

%pip install -q anthropic pillow matplotlib
Note: you may need to restart the kernel to use updated packages.
import base64
from collections.abc import Iterable, Mapping
from io import BytesIO
from typing import Any, cast
from anthropic import Anthropic
from IPython.display import Image, display
from PIL import Image as PILImage
client = Anthropic()
MODEL = "claude-fable-5"

Create a Demo Chart

We'll draw the kind of chart the zoom tool exists for: six series, a dense grid, and the answer to our question printed in deliberately tiny type. Generating it ourselves means we know the ground truth exactly — and that the annotation is genuinely too small to read in the full view.

import matplotlib.pyplot as plt
import numpy as np
rng = np.random.default_rng(12)
months = np.arange(60)
fig, ax = plt.subplots(figsize=(16, 9), dpi=100)
series = {}
for name, base, amp in [
("Widget-A", 5200, 420),
("Widget-B", 4800, 380),
("Widget-C", 5600, 450),
("Widget-D", 4400, 300),
("Widget-E", 5014, 340),
("Widget-F", 4600, 410),
]:
y = base + amp * np.sin(months / 7 + base % 7) + rng.normal(0, 90, months.size).cumsum() / 4
series[name] = y
ax.plot(months, y, lw=1.0, label=name)
# The detail our question hinges on: a tiny annotation at Widget-C's peak
peak_x = int(np.argmax(series["Widget-C"]))
peak_y = float(series["Widget-C"][peak_x])
ax.scatter([peak_x], [peak_y], s=12, color="crimson", zorder=3)
ax.annotate(
f"peak: {peak_y:,.0f} units",
(peak_x, peak_y),
textcoords="offset points",
xytext=(5, 4),
fontsize=5,
)
ax.set_title("Monthly production by product line")
ax.set_xlabel("Month")
ax.set_ylabel("Units")
ax.grid(True, lw=0.3, alpha=0.6)
ax.legend(fontsize=7, ncols=3)
# Hand the figure to the rest of the notebook as a PIL image
buffer = BytesIO()
fig.savefig(buffer, format="PNG", bbox_inches="tight")
plt.close(fig)
buffer.seek(0)
chart_image = PILImage.open(buffer)
question = "What exact value is annotated at the peak of the Widget-C line?"
answer = f"peak: {peak_y:,.0f} units"
print(f"Chart size: {chart_image.size}")
print(f"Question: {question}")
_buf = BytesIO()
chart_image.save(_buf, format="PNG")
display(Image(data=_buf.getvalue(), width=560))
Chart size: (1325, 777)
Question: What exact value is annotated at the peak of the Widget-C line?

Output image

How Claude Sees Images — and Why Pixel Coordinates

Two facts about how Claude processes images shape the design of the tool:

  1. Images are measured in visual tokens. An image costs one visual token per 28×28-pixel patch, and each model has an image budget: on the standard resolution tier, no side may exceed 1568 pixels and an image may cost at most 1568 visual tokens; high-resolution-tier models (such as claude-fable-5 and claude-sonnet-5) allow 2576 pixels and 4784 visual tokens. Images over the limits are automatically scaled down before Claude sees them — and small details scale down with them.

  2. Claude works best with absolute pixel coordinates. The vision coordinates guide recommends asking for pixel coordinates explicitly, and recommends against normalized (0–1) coordinates. One catch: the coordinates Claude uses are pixel positions in the image Claude saw — after any automatic downscaling. The fix is to resize the image yourself before uploading, so the image you hold is exactly the image Claude sees, and every coordinate maps 1:1.

The coordinates guide provides a reference implementation, resized_size(), that computes the exact size Claude resizes an image to. We copy it below and use it twice:

  • Before uploading: resize the image we show Claude, so that the zoom coordinates it sends us map 1:1 onto the image we have.
  • When zooming: scale the cropped region up to the largest size within the budget, so every element in it gets as many patches as possible.

Define the Zoom Tool

The flow for each zoom call:

  1. Claude requests a region as pixel coordinates (x1, y1)–(x2, y2), with the origin (0, 0) at the top-left corner (x increases to the right, y increases downward).
  2. We map those coordinates onto the full-resolution original (which may be larger than the copy Claude saw) and crop the region from it.
  3. We scale the crop up to the largest size the image budget allows and return it.

Cropping from the original rather than from the downscaled copy means the zoom works with every pixel the source image has.

One practical detail: zoomed crops are returned as JPEG rather than PNG. Tool results accumulate in the conversation, and a few full-budget PNG crops of a detailed chart can exceed the API's 32 MB request size limit. (For conversations that accumulate many large images, the Files API keeps request payloads small regardless of history length.)

The next cell is self-contained — schema and implementation, no other cells needed — so you can copy it directly into your own project.

# The zoom tool: schema + implementation. This cell is self-contained (it needs
# only Pillow, plus the anthropic SDK for its type annotations), so you can copy it
# straight into your own project.
import base64
import math
from io import BytesIO
from anthropic.types import ImageBlockParam, TextBlockParam, ToolParam
from PIL import Image as PILImage
# Image limits for the model you're using — see "Resolution and token cost":
# https://platform.claude.com/docs/en/build-with-claude/vision#evaluate-image-size
MAX_EDGE = 2576 # high-resolution tier; use 1568 for standard-tier models
MAX_TOKENS = 4784 # high-resolution tier; use 1568 for standard-tier models
def count_image_tokens(width: int, height: int) -> int:
"""Visual tokens consumed by an image: one token per 28x28 pixel patch."""
return math.ceil(width / 28) * math.ceil(height / 28)
# Reference implementation from the vision coordinates guide ("Resize your image
# before uploading"):
# https://platform.claude.com/docs/en/build-with-claude/vision-coordinates#resize-your-image-before-uploading
def resized_size(
width: int,
height: int,
max_edge: int = MAX_EDGE,
max_tokens: int = MAX_TOKENS,
) -> tuple[int, int]:
"""The size Claude resizes an image to before padding.
Images that already fit within the limits are returned unchanged.
"""
def fits(w: int, h: int) -> bool:
return (
math.ceil(w / 28) * 28 <= max_edge
and math.ceil(h / 28) * 28 <= max_edge
and count_image_tokens(w, h) <= max_tokens
)
if fits(width, height):
return (width, height)
if height > width:
resized_h, resized_w = resized_size(height, width, max_edge, max_tokens)
return (resized_w, resized_h)
# Binary search along the long edge for the largest aspect-preserving
# size that fits.
aspect_ratio = width / height
lo, hi = 1, width # lo always fits; hi never fits
while lo + 1 < hi:
mid = (lo + hi) // 2
if fits(mid, max(round(mid / aspect_ratio), 1)):
lo = mid
else:
hi = mid
return (lo, max(round(lo / aspect_ratio), 1))
def prepare_image(image: PILImage.Image) -> PILImage.Image:
"""Resize an image to exactly the size Claude will see.
The pixel coordinates Claude uses refer to the image it saw — after any
automatic server-side downscaling. Doing the same resize client-side first
means Claude's coordinates map 1:1 onto the image we hold.
"""
target = resized_size(image.width, image.height)
if (image.width, image.height) == target:
return image
return image.resize(target, PILImage.Resampling.LANCZOS)
def zoom_size(width: int, height: int) -> tuple[int, int]:
"""The largest aspect-preserving size within the image limits.
This is the upscale target for a zoomed crop: the larger the crop is drawn,
the more 28x28 patches each element inside it covers. resized_size() finds
the largest size that fits whenever its input is over the limits, so we
scale the crop's size far past the limits and let the search come back down.
"""
return resized_size(width * 10_000, height * 10_000)
def pil_to_base64(image: PILImage.Image, format: str = "PNG") -> str:
"""Convert PIL Image to base64 string.
Transparency is composited onto white: a bare .convert("RGB") would
flatten transparent backgrounds (common in web charts) to black.
"""
if image.mode != "RGB":
rgba = image.convert("RGBA")
background = PILImage.new("RGB", rgba.size, "white")
background.paste(rgba, mask=rgba.getchannel("A"))
image = background
buffer = BytesIO()
# subsampling=0 keeps full chroma resolution: 4:2:0 subsampling halves color
# detail, which can smear 1-2px colored chart lines in a magnified crop.
image.save(
buffer, format=format, **({"quality": 92, "subsampling": 0} if format == "JPEG" else {})
)
return base64.standard_b64encode(buffer.getvalue()).decode("utf-8")
# Tool definition for the Anthropic API
ZOOM_TOOL: ToolParam = {
"name": "zoom",
"description": (
"Zoom into a rectangular region of an image. Returns the region cropped "
"from the full-resolution original and magnified, so that small details "
"become legible."
),
"input_schema": {
"type": "object",
"properties": {
"x1": {
"type": "integer",
"description": "Left edge of the region, in pixels (the origin is the image's top-left corner)",
},
"y1": {
"type": "integer",
"description": "Top edge of the region, in pixels",
},
"x2": {
"type": "integer",
"description": "Right edge of the region, in pixels (must be greater than x1)",
},
"y2": {
"type": "integer",
"description": "Bottom edge of the region, in pixels (must be greater than y1)",
},
"image_index": {
"type": "integer",
"description": "Which image to zoom into, counting images in the conversation from 0. Omit when there is only one image.",
},
},
"required": ["x1", "y1", "x2", "y2"],
},
}
def handle_zoom(
original: PILImage.Image, view_size: tuple[int, int], x1: int, y1: int, x2: int, y2: int
) -> list[TextBlockParam | ImageBlockParam]:
"""Execute a zoom call and return the tool result content for Claude.
original is the full-resolution image; view_size is the size of the copy
Claude saw (the output of prepare_image()), which is the coordinate space
of x1/y1/x2/y2.
"""
view_w, view_h = view_size
x1, x2 = max(0, min(x1, view_w)), max(0, min(x2, view_w))
y1, y2 = max(0, min(y1, view_h)), max(0, min(y2, view_h))
if x1 >= x2 or y1 >= y2:
return [
{
"type": "text",
"text": "Error: invalid region (need x1 < x2 and y1 < y2, within the image)",
}
]
# Map view coordinates onto the original. The resize preserved the aspect
# ratio, so one scale factor covers both axes.
scale = original.width / view_w
box = (round(x1 * scale), round(y1 * scale), round(x2 * scale), round(y2 * scale))
cropped = original.crop(box)
zoomed = cropped.resize(zoom_size(cropped.width, cropped.height), PILImage.Resampling.LANCZOS)
# Zoomed crops go back as JPEG: every tool result stays in the conversation,
# and a few full-budget PNGs of detailed charts can exceed the API's 32 MB
# request size limit. JPEG keeps each zoom to a fraction of that.
return [
{
"type": "text",
"text": (
f"Zoomed into ({x1},{y1})-({x2},{y2}) of the image you see at "
f"{view_w}x{view_h}px: a {cropped.width}x{cropped.height}px region "
f"of the original, returned magnified to {zoomed.width}x{zoomed.height}px."
),
},
{
"type": "image",
"source": {
"type": "base64",
"media_type": "image/jpeg",
"data": pil_to_base64(zoomed, "JPEG"),
},
},
]

Let's test the zoom tool manually before handing it to Claude — zooming into the upper region of the chart where the peak annotation sits:

def show_tool_result(blocks: Iterable[Mapping[str, Any]], show_text: bool = True) -> None:
"""Print the text and display the images among a tool result's content blocks.
A notebook convenience for inspecting what a zoom call returns. It reads the
blocks loosely (they are plain dicts on their way to the API), so it is not
part of the tool itself.
"""
for block in blocks:
if block.get("type") == "text" and show_text:
print(block["text"])
elif block.get("type") == "image":
display(Image(data=base64.b64decode(block["source"]["data"]), width=400))
view = prepare_image(chart_image)
print(f"Original size: {chart_image.size}, size Claude sees: {view.size}")
# Zoom into the upper-middle band of the chart
result = handle_zoom(chart_image, view.size, x1=0, y1=0, x2=view.width, y2=int(view.height * 0.3))
show_tool_result(result)
Original size: (1325, 777), size Claude sees: (1325, 777)
Zoomed into (0,0)-(1325,233) of the image you see at 1325x777px: a 1325x233px region of the original, returned magnified to 2576x453px.

Output image

The Agentic Loop

Now we connect everything: send the image to Claude with the zoom tool available, and let Claude call it until it has an answer. The SDK's tool_runner drives the exchange — it calls our zoom function whenever the model asks, feeds the magnified crop back, and stops when the model answers (or after max_iterations, a guard against runaway loops).

Three details matter here:

  • We keep both the full-resolution original (for the tool to crop from) and the pre-resized copy that Claude actually sees (whose size defines the coordinate space). The zoom function closes over both.
  • The prompt states each image's dimensions and the coordinate convention, so Claude knows exactly which pixel space it is working in.
  • @beta_tool builds the tool's schema from the function's signature and docstring — to add a second tool, decorate another function and add it to the tools list; the runner dispatches by name.

One wrinkle: the API can pause a very long turn server-side (stop_reason == "pause_turn"), and the runner does not yet resume these itself — the small loop around it below replays the transcript and continues when that happens.

from anthropic import beta_tool
from anthropic.types.beta import BetaContentBlockParam, BetaMessageParam
def ask_with_zoom_tool(images, question: str, verbose: bool = True, model: str = MODEL):
"""Ask Claude a question about one or more images, with the zoom tool available."""
if not isinstance(images, list):
images = [images]
originals = images
views = [prepare_image(image) for image in originals]
@beta_tool
def zoom(x1: int, y1: int, x2: int, y2: int, image_index: int = 0) -> list:
"""Zoom into a rectangular region of an image to see it magnified.
Use this whenever text, numbers, lines, or details are too small to read
confidently in the full view. The region is cropped from the image's
full-resolution original and scaled up to fill the image budget, so
small elements become much easier to read. Coordinates are absolute
pixels in the image as you see it, origin at the top-left corner.
Zoom again on the result for even finer detail.
Args:
x1: Left edge of the region in pixels (origin is the image's top-left corner).
y1: Top edge of the region in pixels.
x2: Right edge of the region in pixels (must be greater than x1).
y2: Bottom edge of the region in pixels (must be greater than y1).
image_index: Which image to zoom into (0 for the first image, 1 for the second).
"""
if not 0 <= image_index < len(originals):
return [{"type": "text", "text": f"Error: image_index {image_index} is out of range"}]
return handle_zoom(originals[image_index], views[image_index].size, x1, y1, x2, y2)
content: list[BetaContentBlockParam] = []
for i, view in enumerate(views):
content.append({"type": "text", "text": f"Image {i} ({view.width}x{view.height} pixels):"})
content.append(
{
"type": "image",
"source": {
"type": "base64",
"media_type": "image/png",
"data": pil_to_base64(view),
},
}
)
content.append(
{
"type": "text",
"text": (
f"Answer the following question about the image{'s' if len(views) > 1 else ''} "
f"above. Coordinates are absolute pixels with the origin at the top-left corner. "
f"Use the zoom tool to examine any detail that is too small to read confidently."
f"\n\nThe question is: {question}"
),
}
)
messages: list[BetaMessageParam] = [{"role": "user", "content": content}]
runner = final = None # bound before the loop for the type checker; the body always runs
for _reentry in range(5): # pause_turn re-entries are bounded, like the tool loop itself
runner = client.beta.messages.tool_runner(
model=model,
max_tokens=8192,
tools=[zoom],
messages=messages,
max_iterations=20,
)
for message in runner:
called = [block for block in message.content if block.type == "tool_use"]
if verbose:
for block in called:
print(f"[Tool] {block.name}({block.input})")
if called:
# The runner caches this response and reuses it internally, so
# peeking at it here does not re-run the tool. It is the
# tool_result message the runner sends next; its blocks are the
# plain dicts handle_zoom() built, so read them as such.
peek = cast(Any, runner.generate_tool_call_response())
for tool_result in peek["content"] if peek else []:
# An errored tool call carries a plain string instead
# of blocks; only successful zooms have images to show.
if isinstance(tool_result["content"], list):
show_tool_result(tool_result["content"], show_text=False)
final = runner.until_done()
if final.stop_reason != "pause_turn":
break
# The server paused a long turn; the runner doesn't resume these itself,
# so replay the transcript so far and continue where it left off. The
# counter records how often that happened.
globals().setdefault("PAUSE_TURN_RESUMES", []).append(_reentry + 1)
snapshot = {}
runner.set_messages_params(lambda params, _out=snapshot: (_out.update(params), params)[1])
messages = [*snapshot["messages"], {"role": "assistant", "content": final.content}]
assert runner is not None and final is not None # the loop ran at least once
answer = "\n".join(block.text for block in final.content if block.type == "text")
if not answer.strip():
# The run ended without a text answer - usually the iteration budget ran
# out mid-zoom. Give the model one plain turn to answer from what it has
# (the same wrap-up the hand-written loop in the appendix uses). When the
# budget ran out, the runner has already appended the final assistant
# message and its tool results to the transcript, so we only append the
# wrap-up request itself (appending the final message again would
# duplicate its tool calls and the API would reject the transcript).
snapshot = {}
runner.set_messages_params(lambda params, _out=snapshot: (_out.update(params), params)[1])
transcript = list(snapshot["messages"])
if not (transcript and transcript[-1]["role"] == "user"):
transcript.append({"role": "assistant", "content": final.content})
transcript.append(
{
"role": "user",
"content": (
"You have used your zoom budget. Answer the original question now, "
"based on everything you have seen."
),
}
)
wrap_up = client.beta.messages.create(model=model, max_tokens=8192, messages=transcript)
final = wrap_up
answer = "\n".join(block.text for block in final.content if block.type == "text")
if verbose:
for block in final.content:
if block.type == "text":
print(f"[Assistant] {block.text}")
# Join every text block: long answers can arrive in several, and the
# answer is not always in the last one.
return answer

Demo: Chart Analysis

Let's ask Claude to analyze our chart. Watch how it uses the zoom tool to examine specific regions.

print(f"Question: {question}\n")
print("Claude's analysis:\n")
final_answer = ask_with_zoom_tool(chart_image, question)
print(f"\nGround truth (we drew it): {answer}")
Question: What exact value is annotated at the peak of the Widget-C line?

Claude's analysis:


[Tool] zoom({'x1': 260, 'y1': 35, 'x2': 450, 'y2': 80})

[Assistant] The annotation at the peak of the Widget-C line reads **"peak: 6,053 units"** — so the exact annotated value is **6,053 units**.

Ground truth (we drew it): peak: 6,053 units

Output image

When the Full View Lies

Reading small text is only half the failure mode — the other half is geometry. At month 48 of this same chart, the Widget-A and Widget-E lines sit about 26 units apart: roughly 8 pixels in this rendering, a fraction of one 28×28 patch, with a genuine crossing nearby to confuse matters further. An ordering question at that separation physically cannot be resolved at patch granularity.

Ask without the tool, and Claude confidently picks the wrong line — in 36 of 40 recorded runs. With the zoom tool, it magnifies the crossing region (zooming in repeatedly, each crop tighter than the last) and gets it right — in 40 of 40.

Note: this near-tie contrast is tuned for claude-fable-5, the strongest chart reader in the benchmark above. Smaller models miss it much more often even with the tool — in our runs, claude-sonnet-5 called this crossing correctly only once in 10 attempts with the tool available. The zoom recovers the pixels; calling an almost-touching crossing still takes the model's best visual reasoning.

question_2 = "At month 48, which product line has the higher value: Widget-A or Widget-E?"
# Without the tool: one plain Messages call, same image
view = prepare_image(chart_image)
response = client.messages.create(
model=MODEL,
max_tokens=8192,
messages=[
{
"role": "user",
"content": [
{
"type": "text",
"text": f"Answer the following question about the image below.\n\nThe question is: {question_2}",
},
{
"type": "image",
"source": {
"type": "base64",
"media_type": "image/png",
"data": pil_to_base64(view),
},
},
],
}
],
)
print("WITHOUT the tool:")
print("".join(block.text for block in response.content if block.type == "text"))
print("\nWITH the zoom tool:")
ask_with_zoom_tool(chart_image, question_2)
higher = "Widget-E" if series["Widget-E"][48] > series["Widget-A"][48] else "Widget-A"
gap = abs(series["Widget-E"][48] - series["Widget-A"][48])
print(f"\nGround truth (from the data): {higher} is higher at month 48, by about {gap:.0f} units.")
WITHOUT the tool:
**Widget-A** has the higher value at month 48. The blue Widget-A line is rising steeply at that point (around ~5,350 units), having just crossed above the purple Widget-E line, which is declining (around ~5,300 units). The two lines cross at roughly month 47, so by month 48 Widget-A is slightly above Widget-E.

WITH the zoom tool:

[Tool] zoom({'x1': 980, 'y1': 230, 'x2': 1120, 'y2': 360})

[Tool] zoom({'x1': 1025, 'y1': 270, 'x2': 1075, 'y2': 320})

[Assistant] **Widget-E** has the higher value at month 48.

Zooming in on that region shows the purple Widget-E line (around ~5,310 units) sits just above the blue Widget-A line (around ~5,290 units) at month 48. The two lines cross shortly after — at roughly month 48–49 — after which Widget-A overtakes Widget-E, but at exactly month 48, Widget-E is still slightly higher.

Ground truth (from the data): Widget-E is higher at month 48, by about 26 units.

Output image

Output image

Here is that exchange in motion — the full view, the model's zoom call, and the magnified crop where the two lines finally separate:

Animated walkthrough of the zoom exchange: the full chart appears with the question; without the tool, the model answers Widget-A, marked wrong; the view then zooms in twice, each crop tighter than the last, until the magnified crossing shows the Widget-E line still above Widget-A at month 48; with the tool, the model answers Widget-E, marked correct.

Multi-Image Conversations

When a conversation contains several images, the tool needs to know which image to zoom into. The schema above already includes an optional image_index parameter (0 for the first image, 1 for the second, and so on), and ask_with_zoom_tool() accepts a list:

ask_with_zoom_tool([chart_image, other_chart], "Which of the two charts has more categories?")

Each image is labeled with its index and pixel dimensions in the prompt, so Claude can name the image it wants and use the right coordinate space for it.

Summary

The zoom tool pattern:

  1. Pre-resize the image you send with resized_size(), so Claude's pixel coordinates map 1:1 onto the image you have — and state the dimensions and the top-left origin in your prompt.
  2. Define a zoom tool that takes absolute pixel coordinates.
  3. Crop from the full-resolution original, not from the downscaled copy, and scale the crop up to the model's image budget, so small elements get enough visual tokens to be read.
  4. Let Claude decide when and where to zoom.

This works because Claude can see the full image first, identify the regions that need closer inspection, and re-read them magnified. The trade-off: each zoom call adds a model round-trip and the zoomed image costs visual tokens, so expect better accuracy on detail-bound questions in exchange for higher latency and token usage. (And if you run Claude in an agent framework with code execution, you may not need to build any of this: an agent that can run code will typically write its own crop-and-magnify script on demand — the same pattern, self-served.)

Appendix: The Loop, By Hand

tool_runner is a convenience; everything it does can be written out with plain client.messages.create calls, and seeing the mechanics once is worth it — this is also where you control every edge case yourself: executing tool calls whenever they appear (even on a token-capped turn), resuming server-paused turns, giving the model one plain turn to answer when a token-capped turn produced neither a tool call nor any text, and dispatching tool names explicitly (unknown names get an error result back, so a model that hallucinates a tool can recover).

The version below is equivalent to the runner version in the common path, with two deliberate differences: the runner bounds iterations at 20 and pause-turn re-entries at 5, while this version runs until the model stops — add your own cap for production use.

from anthropic.types import (
ContentBlockParam,
ImageBlockParam,
MessageParam,
TextBlockParam,
ToolResultBlockParam,
)
def ask_with_zoom_tool_manual(
images, question: str, verbose: bool = True, model: str = MODEL
) -> str:
"""Ask Claude a question about one or more images, with the zoom tool available.
Accepts a single PIL image or a list of them. Returns Claude's final text.
"""
originals = images if isinstance(images, list) else [images]
views = [prepare_image(image) for image in originals]
content: list[ContentBlockParam] = [
{
"type": "text",
"text": f"Answer the following question about the image below.\n\nThe question is: {question}",
}
]
for i, view in enumerate(views):
label = f"Image {i}" if len(views) > 1 else "The image"
content.append({"type": "text", "text": f"\n{label} is {view.width}x{view.height} pixels:"})
content.append(
{
"type": "image",
"source": {
"type": "base64",
"media_type": "image/png",
"data": pil_to_base64(view),
},
}
)
content.append(
{
"type": "text",
"text": (
"\nPixel coordinates start at (0, 0) in the top-left corner, with x increasing "
"to the right and y increasing downward. Use the zoom tool to examine small "
"details like legends, axis labels, and closely spaced values."
),
}
)
messages: list[MessageParam] = [{"role": "user", "content": content}]
nudged = False
while True:
response = client.messages.create(
model=model, max_tokens=8192, tools=[ZOOM_TOOL], messages=messages
)
if verbose:
for block in response.content:
if block.type == "text":
print(f"[Assistant] {block.text}")
elif block.type == "tool_use":
print(f"[Tool] zoom({block.input})")
if response.stop_reason == "pause_turn":
# The model paused a long turn; hand it back as-is and let it continue.
messages.append({"role": "assistant", "content": response.content})
continue
tool_calls = [block for block in response.content if block.type == "tool_use"]
if tool_calls:
# Execute the tool calls and continue — keyed on the presence of the
# calls rather than on stop_reason, so a turn that emitted a complete
# call and then hit the token cap still gets its tool result.
messages.append({"role": "assistant", "content": response.content})
tool_results: list[ToolResultBlockParam] = []
for block in tool_calls:
if block.name != "zoom":
# Dispatch by name: when you add more tools, route each name
# to its handler here. Unknown names get an error result.
tool_results.append(
{
"type": "tool_result",
"tool_use_id": block.id,
"content": f"Unknown tool: {block.name}",
"is_error": True,
}
)
continue
# block.input is typed loosely; the tool call's arguments arrive as a dict.
inputs = dict(cast(Mapping[str, Any], block.input))
image_index = inputs.pop("image_index", 0)
if not 0 <= image_index < len(originals):
result: list[TextBlockParam | ImageBlockParam] = [
{
"type": "text",
"text": f"Error: image_index {image_index} is out of range",
}
]
else:
try:
result = handle_zoom(
originals[image_index], views[image_index].size, **inputs
)
except TypeError as e:
# A malformed call (e.g. a missing coordinate, possible when a
# turn is cut off mid-call) gets an error result back, so the
# model can correct itself instead of crashing the loop.
result = [{"type": "text", "text": f"Error: invalid zoom arguments ({e})"}]
if verbose:
show_tool_result(result, show_text=False)
tool_results.append(
{"type": "tool_result", "tool_use_id": block.id, "content": result}
)
messages.append({"role": "user", "content": tool_results})
continue
if (
response.stop_reason == "max_tokens"
and not any(block.type == "text" for block in response.content)
and response.content
and not nudged
):
# The turn hit the token cap mid-thought: no answer text, no tool call.
# Hand the partial turn back and ask for a concise wrap-up (once).
nudged = True
messages.append({"role": "assistant", "content": response.content})
messages.append(
{
"role": "user",
"content": "You ran out of output tokens. State your final answer concisely now.",
}
)
continue
# Join every text block of the final turn: models that think can emit
# several, and the answer is not always in the last one.
return "\n".join(block.text for block in response.content if block.type == "text")
Was this page helpful?