Claude Cookbook

How to transcribe documents with Claude

Extract and structure unstructured text from images and PDFs using Claude's vision.

Alex Albert
Alex Albert
@alexalbertt
Published on March 3, 2024
Was this page helpful?

How to transcribe documents with Claude

Claude is great at reading unstructured text and information within images and PDFs and turning it into structured text. We'll take a look at a few examples but first let's setup the code we need to run the notebook.

%pip install anthropic IPython
import base64
from anthropic import Anthropic
client = Anthropic()
MODEL_NAME = "claude-opus-5-5"
def get_base64_encoded_image(image_path):
with open(image_path, "rb") as image_file:
binary_data = image_file.read()
base_64_encoded_data = base64.b64encode(binary_data)
base64_string = base_64_encoded_data.decode("utf-8")
return base64_string
def get_response_text(response):
# The response may lead with a thinking block, so read text blocks by type, not position.
return "".join(block.text for block in response.content if block.type == "text")

Transcribing typed text

The advantage of using Claude over traditional OCR systems is that you can specify exactly what you want to transcribe due to Claude's advanced reasoning capabilities. For this image, let’s transcribe just the code in the answer.

from IPython.display import Image
Image(filename="../images/transcribe/stack_overflow.png")

Output image

message_list = [
{
"role": "user",
"content": [
{
"type": "image",
"source": {
"type": "base64",
"media_type": "image/png",
"data": get_base64_encoded_image("../images/transcribe/stack_overflow.png"),
},
},
{"type": "text", "text": "Transcribe the code in the answer. Only output the code."},
],
}
]
response = client.messages.create(model=MODEL_NAME, max_tokens=2048, messages=message_list)
print(get_response_text(response))
import os
import base64

image = 'test.jpg'

encoded_string = ""
with open(image, "rb") as image_file:
    encoded_string = base64.b64encode(image_file.read())
file = encoded_string

Transcribing handwritten text

That's good but let's try something a little harder. Claude excels at transcribing handwritten text as well. Let's ask Claude to transcribe this handwritten prescription note.

Image(filename="../images/transcribe/school_notes.png")

Output image

message_list = [
{
"role": "user",
"content": [
{
"type": "image",
"source": {
"type": "base64",
"media_type": "image/png",
"data": get_base64_encoded_image("../images/transcribe/school_notes.png"),
},
},
{
"type": "text",
"text": "Transcribe this text. Only output the text and nothing else.",
},
],
}
]
response = client.messages.create(model=MODEL_NAME, max_tokens=2048, messages=message_list)
print(get_response_text(response))
Levels of Cellular Organization
1) Cells group together to make tissue.
2) Tissues group together to make an organ.
3) Organs group together to make an organ system
4) Organ systems group together to make an organism

Organism -> a living thing that can
carry out life processes by itself.

- Multicellular organisms have specialized
cells to perform specific functions.
> This makes them more efficient
and typically have a longer life span.

Tissue = a group of similar cells
that perform a common function.
1) Animals are made of four
basic types of tissue
> nervous, epithelial, connective,
and muscle
2) Plants have three types
of tissue
> transport, protective, and
ground

Transcribing forms

How about we try a combination of typed and handwritten text? This is common across a variety of documents like insurance and report forms.

Image(filename="../images/transcribe/vehicle_form.jpg")

Output image

message_list = [
{
"role": "user",
"content": [
{
"type": "image",
"source": {
"type": "base64",
"media_type": "image/jpeg",
"data": get_base64_encoded_image("../images/transcribe/vehicle_form.jpg"),
},
},
{"type": "text", "text": "Transcribe this form exactly."},
],
}
]
response = client.messages.create(model=MODEL_NAME, max_tokens=2048, messages=message_list)
print(get_response_text(response))
VEHICLE INCIDENT REPORT FORM

Use this form to report accidents, injuries, medical situations, criminal activities, traffic incidents, or student behavior incidents. If possible, a report should be completed within 24 hours of the event.

Date of Report: 02/29, 2024

PERSON INVOLVED

Full Name: John Doe Address: 123 Main St

Identification: ■ Driver's License No. 474921 □ Passport No. ___________
□ Other: ____________________

Phone: (678) 999-8212 E-Mail: john@gmail.com

THE INCIDENT

Date of Incident: 02/29/2024 ■ Time: 9:01 ■ AM □ PM

Location: Corner of 2nd and 3rd

Describe the Incident: Red car t-boned blue car
_______________________________________________________
_______________________________________________________

INJURIES

Was anyone injured? □ Yes ■ No

If yes, describe the injuries: ________________________________________
_______________________________________________________________
_______________________________________________________________

WITNESSES

Were there witnesses to the incident? □ Yes ■ No

If yes, enter the witnesses' names and contact info: __________________________
_______________________________________________________________
_______________________________________________________________

Page 1 of 2

Complicated document QA

With Claude we can go beyond just transcription and ask specific questions about our information in our unstructured documents.

Image(filename="../images/transcribe/page.jpeg")

Output image

message_list = [
{
"role": "user",
"content": [
{
"type": "image",
"source": {
"type": "base64",
"media_type": "image/jpeg",
"data": get_base64_encoded_image("../images/transcribe/page.jpeg"),
},
},
{"type": "text", "text": "Which is the most critical issue for live rep support?"},
],
}
]
response = client.messages.create(model=MODEL_NAME, max_tokens=2048, messages=message_list)
print(get_response_text(response))
According to the hierarchy of importance pyramid for Live Rep Support shown in the image, the most critical issue is Product Quality/Liability Issues. This is positioned at the very bottom of the pyramid, indicating it is the most critical or important issue for live rep support to handle.

Unstructured information -> JSON

Let's take a look at how you can use Claude to turn unstructured information in an image into a structured JSON output.

Image(filename="../images/transcribe/org_chart.jpeg")

Output image

message_list = [
{
"role": "user",
"content": [
{
"type": "image",
"source": {
"type": "base64",
"media_type": "image/jpeg",
"data": get_base64_encoded_image("../images/transcribe/org_chart.jpeg"),
},
},
{
"type": "text",
"text": "Turn this org chart into JSON indicating who reports to who. Only output the JSON and nothing else.",
},
],
}
]
response = client.messages.create(model=MODEL_NAME, max_tokens=2048, messages=message_list)
print(get_response_text(response))
{
  "President": {
    "name": "John Smith",
    "directReports": [
      {
        "name": "Susan Jones",
        "title": "VP Marketing",
        "directReports": [
          {
            "name": "Alice Johnson",
            "title": "Manager"
          },
          {
            "name": "Tim Moore",
            "title": "Manager"
          }
        ]
      },
      {
        "name": "Rachel Parker",
        "title": "VP Sales",
        "directReports": [
          {
            "name": "Michael Gross",
            "title": "Manager"
          },
          {
            "name": "Kim Dole",
            "title": "Manager"
          }
        ]
      },
      {
        "name": "Tom Allen",
        "title": "VP Production",
        "directReports": [
          {
            "name": "Kathy Roberts",
            "title": "Manager"
          },
          {
            "name": "Betsy Foster",
            "title": "Manager"
          }
        ]
      }
    ]
  }
}
Was this page helpful?