Claude Cookbook

Working with charts, graphs, and slide decks

Extract insights from charts, graphs, and presentations using Claude's vision analysis capabilities.

Alex Albert
Alex Albert
@alexalbertt
Published on March 3, 2024
Was this page helpful?

Working with Charts, Graphs, and Slide Decks

Claude is highly capable of working with charts, graphs, and broader slide decks. Depending on your use case, there are a number of tips and tricks that you may want to take advantage of. This recipe will show you common patterns for using Claude with these materials.

Charts and Graphs

For the most part, using claude with charts and graphs is simple. Let's walk through how to ingest them and pass them to Claude, as well as some common tips to improve your results.

Ingestion and calling the Claude API

The best way to pass Claude charts and graphs is to take advantage of its vision capabilities and the PDF support feature. That is, give Claude a PDF document of the chart or graph, along with a text question about it.

# Install and create the Anthropic client.
%pip install anthropic
import base64
from anthropic import Anthropic
client = Anthropic()
MODEL_NAME = "claude-sonnet-5-5"
# Make a useful helper function.
def get_completion(messages):
response = client.messages.create(model=MODEL_NAME, max_tokens=8192, messages=messages)
return "".join(block.text for block in response.content if block.type == "text")
# To start, we'll need a PDF. We will be using the .pdf document located at cvna_2021_annual_report.pdf.
# Start by reading in the PDF and encoding it as base64.
with open("./documents/cvna_2021_annual_report.pdf", "rb") as pdf_file:
binary_data = pdf_file.read()
base_64_encoded_data = base64.b64encode(binary_data)
base64_string = base_64_encoded_data.decode("utf-8")

Let's see how we can pass this document to the model alongside a simple question.

messages = [
{
"role": "user",
"content": [
{
"type": "document",
"source": {
"type": "base64",
"media_type": "application/pdf",
"data": base64_string,
},
},
{"type": "text", "text": "What's in this document? Answer in a single sentence."},
],
}
]
print(get_completion(messages))
This is a page from Carvana's 2021 Annual Report showing four key metrics: retail units sold, total revenue, total markets at year end, and car vending machines, all displaying significant growth from 2014 to 2021.

That's pretty good! Now let's ask it some more useful questions.

questions = [
"What was CVNA revenue in 2020?",
"How many additional markets has Carvana added since 2014?",
"What was 2016 revenue per retail unit sold?",
]
for index, question in enumerate(questions):
messages = [
{
"role": "user",
"content": [
{
"type": "document",
"source": {
"type": "base64",
"media_type": "application/pdf",
"data": base64_string,
},
},
{"type": "text", "text": question},
],
}
]
print(f"\n----------Question {index + 1}----------")
print(get_completion(messages))
----------Question 1----------
According to the graph showing Total Revenue ($M), Carvana's revenue in 2020 was $5,587 million (or approximately $5.59 billion).

----------Question 2----------
According to the "TOTAL MARKETS AT YEAR END" graph, Carvana started with 4 markets in 2014 and grew to 311 markets by 2021. Therefore, Carvana added 307 markets since 2014 (311 - 4 = 307 additional markets).

----------Question 3----------
Let me calculate this for you:

2016 Revenue: $365 million
2016 Retail Units Sold: 18,761 units

$365 million ÷ 18,761 units = $19,455 per unit (rounded to nearest dollar)

So in 2016, Carvana's revenue per retail unit sold was approximately $19,455.

As you can see, Claude is capable of answering fairly detailed questions about charts and graphs. However, there are some tips and tricks that will help you get the most out of it.

  • Sometimes Claude's arithmetic capabilities get in the way. You'll notice that if you sample the third question above it will occasionally output an incorrect final answer because it messes up the arithmetic. Consider providing Claude with a calculator tool to ensure it doesn't make these types of mistakes.
  • With super complicated charts and graphs, we can ask Claude to "First describe every data point you see in the document" as a way to elicit similar improvements to what we seen in traditional Chain of Thought.
  • Claude occasionally struggles with charts that depend on lots of colors to convey information, such as grouped bar charts with many groups. Asking Claude to first identify the colors in your graph using HEX codes can boost its accuracy.

Slide Decks

Now that we know Claude is a charts and graphs wizard, it is only logical that we extend it to the true home of charts and graphs - slide decks!

Slides represent a critical source of information for many domains, including financial services. While you can use packages like PyPDF to extract text from slide decks, their chart/graph heavy nature often makes this a poor choice as models will struggle to access the information they actually need.

The PDF support feature can be a great replacement as a result. It uses both extracted text and vision in order when processing PDF documents. In this section we will go over how to use PDF documents in Claude to review slide decks, and how to deal with some common pitfalls of this approach.

The best way to get a typical slide deck into claude is to download it as a PDF and provide it directly to Claude.

# Open the multi-page PDF document the same way we did earlier.
with open("./documents/twilio_q4_2023.pdf", "rb") as pdf_file:
binary_data = pdf_file.read()
base_64_encoded_data = base64.b64encode(binary_data)
base64_string = base_64_encoded_data.decode("utf-8")
# Now let's pass the document directly to Claude. Note that Claude will process both the text and visual elements of the document.
question = "What was Twilio y/y revenue growth for fiscal year 2023?"
content = [
{
"type": "document",
"source": {"type": "base64", "media_type": "application/pdf", "data": base64_string},
},
{"type": "text", "text": question},
]
messages = [{"role": "user", "content": content}]
print(get_completion(messages))
According to the financial results shown in the presentation, Twilio's year-over-year revenue growth for fiscal year 2023 was 9%. This can be found in the "Total Company Results Highlights" section, which shows FY 2023 revenue growth of 9%.

This approach is a great way to get started, and for some use cases offers the best performance. However, there are some limitations.

  • You can only include a total of 100 pages across all provided documents in a request (we intend to increase this limit over time).
  • If you are using slide content as part of RAG, introducing multimodal PDFs into your embeddings can cause problems

Luckily, we can take advantage of Claude's vision capabilities to get a much higher quality representation of the slide deck in text form than normal pdf text extraction allows.

We find the best way to do this is to ask Claude to sequentially narrate the deck from start to finish, passing it the current slide and its prior narration. Let's see how.

# Define a prompt for narrating our slide deck. We would adjut this prompt based on the nature of the deck, but keep the structure largely the same.
prompt = """
You are the Twilio CFO, narrating your Q4 2023 earnings presentation.
The entire earnings presentation document is provided to you.
Please narrate this presentation from Twilio's Q4 2023 Earnings as if you were the presenter. Do not talk about any things, especially acronyms, if you are not exactly sure you know what they mean.
Do not leave any details un-narrated as some of your viewers are vision-impaired, so if you don't narrate every number they won't know the number.
Structure your response like this:
<narration>
<page_narration id=1>
[Your narration for page 1]
</page_narration>
<page_narration id=2>
[Your narration for page 2]
</page_narration>
... and so on for each page
</narration>
Use excruciating detail for each page, ensuring you describe every visual element and number present. Show the full response in a single message.
"""
messages = [
{
"role": "user",
"content": [
{
"type": "document",
"source": {
"type": "base64",
"media_type": "application/pdf",
"data": base64_string,
},
},
{"type": "text", "text": prompt},
],
}
]
# Now we use our prompt to narrate the entire deck. A full narration of this 27-page deck runs well
# past 20K output tokens, so this call gets a much larger max_tokens budget than our helper and
# streams the response (the SDK requires streaming for requests this long). We keep the final
# message so we can check stop_reason below. Note that this may take a few minutes to run.
with client.messages.stream(model=MODEL_NAME, max_tokens=32000, messages=messages) as stream:
narration_response = stream.get_final_message()
completion = "".join(block.text for block in narration_response.content if block.type == "text")
import re
# Next we'll parse the response from Claude using regex
pattern = r"<narration>(.*?)</narration>"
match = re.search(pattern, completion.strip(), re.DOTALL)
if match:
narration = match.group(1)
else:
raise ValueError(
f"No complete <narration> block found (stop_reason={narration_response.stop_reason!r}). "
"If stop_reason is 'max_tokens', the response was truncated: raise max_tokens above."
)

Now that we have a text-based narration (it's far from perfect but it's pretty good), we have the ability to use this deck with any text-only workflow. Including vector search!

As a final sanity check, let's ask a few questions of our narration-only setup!

questions = [
"What percentage of q4 total revenue was the Segment business line?",
"Has the rate of growth of quarterly revenue been increasing or decreasing? Give just an answer.",
"What was acquisition revenue for the year ended december 31, 2023 (including negative revenues)?",
]
for index, question in enumerate(questions):
prompt = f"""You are an expert financial analyst analyzing a transcript of Twilio's earnings call.
Here is the transcript:
<transcript>
{narration}
</transcript>
Please answer the following question:
<question>
{question}
</question>"""
messages = [{"role": "user", "content": [{"type": "text", "text": prompt}]}]
print(f"\n----------Question {index + 1}----------")
print(get_completion(messages))
----------Question 1----------
Let me calculate this:

Segment revenue in Q4 2023: $75 million
Total revenue in Q4 2023: $1,076 million

$75M ÷ $1,076M = 0.0697 or approximately 7%

Therefore, the Segment business line represented approximately 7% of Twilio's total Q4 2023 revenue.

----------Question 2----------
Decreasing. The transcript shows Q4 2023 revenue growth was 5% year-over-year, while for the full year 2023 revenue growth was 9% year-over-year, indicating a slowing growth rate. Additionally, the Q1 2024 guidance projects even lower growth of 2-3% year-over-year, confirming the declining trend.

----------Question 3----------
Let me help calculate the acquisition revenue for 2023.

From the transcript, we can see:
- Total revenue for 2023: $4,154 million
- Organic revenue for 2023: $4,146 million

Therefore, acquisition revenue would be:
Total Revenue - Organic Revenue = $4,154M - $4,146M = $8 million

So the acquisition revenue for the year ended December 31, 2023 was $8 million.

This can be verified by the fact that the difference between total revenue growth (9%) and organic revenue growth (10%) also suggests a small contribution from acquisitions.

Looks good! With these techniques at your side, you are ready to start applying models to chart and graph heavy content like slide decks.

Was this page helpful?