Claude Cookbook

Using Haiku as a sub-agent

Analyze financial reports using Haiku sub-agents for extraction and Opus for synthesis.

Alex Albert
Alex Albert
@alexalbertt
Published on March 13, 2024
Was this page helpful?

Using Haiku as a sub-agent

In this recipe, we'll demonstrate how to analyze Apple's 2023 financial earnings reports using Claude Haiku 5.5 sub-agent models to extract relevant information from earnings release PDFs. We'll then use Claude Opus 5.5 to generate a response to our question and create a graph using matplotlib to accompany its response.

Step 1: Set up the environment

First, let's install the required libraries and set up the Claude API client.

%pip install anthropic IPython PyMuPDF matplotlib
# Import the required libraries
import base64
import io
import os
from concurrent.futures import ThreadPoolExecutor
import fitz
import requests
from anthropic import Anthropic
from PIL import Image
# Set up the Claude API client
client = Anthropic()
MODEL_NAME = "claude-haiku-5-5"

Step 2: Gather our documents and ask a question

For this example, we will be using all Apple's financial statements from the 2023 financial year and asking about the net sales over the year.

# List of Apple's earnings release PDF URLs
pdf_urls = [
"https://www.apple.com/newsroom/pdfs/fy2023-q4/FY23_Q4_Consolidated_Financial_Statements.pdf",
"https://www.apple.com/newsroom/pdfs/fy2023-q3/FY23_Q3_Consolidated_Financial_Statements.pdf",
"https://www.apple.com/newsroom/pdfs/FY23_Q2_Consolidated_Financial_Statements.pdf",
"https://www.apple.com/newsroom/pdfs/FY23_Q1_Consolidated_Financial_Statements.pdf",
]
# User's question
QUESTION = "How did Apple's net sales change quarter to quarter in the 2023 financial year and what were the key contributors to the changes?"

Step 3: Download and convert PDFs to images

Next, we'll define functions to download the earnings release PDFs and convert them to base64-encoded PNG images. We have to do this because these PDFs are full of tables that are hard to parse with traditional PDF parsers. It's easier if we just convert them to images and pass the images to Haiku.

The download_pdf function downloads a PDF file from a given URL and saves it to the specified folder. The pdf_to_base64_pngs function converts a PDF to a list of base64-encoded PNG images.

# Function to download a PDF file from a URL and save it to a specified folder
def download_pdf(url, folder):
response = requests.get(url, timeout=60)
if response.status_code == 200:
file_name = os.path.join(folder, url.split("/")[-1])
with open(file_name, "wb") as file:
file.write(response.content)
return file_name
else:
print(f"Failed to download PDF from {url}")
return None
# Define the function to convert a PDF to a list of base64-encoded PNG images
def pdf_to_base64_pngs(pdf_path, quality=75, max_size=(1024, 1024)):
# Open the PDF file
doc = fitz.open(pdf_path)
base64_encoded_pngs = []
# Iterate through each page of the PDF
for page_num in range(doc.page_count):
# Load the page
page = doc.load_page(page_num)
# Render the page as a PNG image
pix = page.get_pixmap(matrix=fitz.Matrix(300 / 72, 300 / 72))
# Convert the pixmap to a PIL Image
image = Image.frombytes("RGB", [pix.width, pix.height], pix.samples)
# Resize the image if it exceeds the maximum size
if image.size[0] > max_size[0] or image.size[1] > max_size[1]:
image.thumbnail(max_size, Image.Resampling.LANCZOS)
# Convert the PIL Image to base64-encoded PNG
image_data = io.BytesIO()
image.save(image_data, format="PNG", optimize=True, quality=quality)
image_data.seek(0)
base64_encoded = base64.b64encode(image_data.getvalue()).decode("utf-8")
base64_encoded_pngs.append(base64_encoded)
# Close the PDF document
doc.close()
return base64_encoded_pngs
# Folder to save the downloaded PDFs
folder = "../images/using_sub_agents"
# Create the directory if it doesn't exist
os.makedirs(folder, exist_ok=True)
# Download the PDFs concurrently
with ThreadPoolExecutor() as executor:
pdf_paths = list(executor.map(download_pdf, pdf_urls, [folder] * len(pdf_urls)))
# Remove any None values (failed downloads) from pdf_paths
pdf_paths = [path for path in pdf_paths if path is not None]

We use ThreadPoolExecutor to download the PDFs concurrently and store the file paths in pdf_paths.

Step 4: Generate a specific prompt for Haiku using Opus

Let's use Opus as an orchestrator and have it write a specific prompt for each Haiku sub-agent based on the user provided question.

def generate_haiku_prompt(question):
messages = [
{
"role": "user",
"content": [
{
"type": "text",
"text": f"Based on the following question, please generate a specific prompt for an LLM sub-agent to extract relevant information from an earning's report PDF. Each sub-agent only has access to a single quarter's earnings report. Output only the prompt and nothing else.\n\nQuestion: {question}",
}
],
}
]
response = client.messages.create(model="claude-opus-5-5", max_tokens=2048, messages=messages)
return "".join(block.text for block in response.content if block.type == "text")
haiku_prompt = generate_haiku_prompt(QUESTION)
print(haiku_prompt)
You are analyzing a single Apple Inc. earnings document, such as a Form 10-Q, a Form 10-K, or a quarterly earnings press release. Your output will be combined with other agents' extractions from the other quarters of Apple's fiscal year 2023 to answer this question: "How did Apple's net sales change quarter to quarter in the 2023 financial year and what were the key contributors to the changes?"

Apple's fiscal year 2023 ran from September 25, 2022 to September 30, 2023:
- Q1 FY23 ended December 31, 2022
- Q2 FY23 ended April 1, 2023
- Q3 FY23 ended July 1, 2023
- Q4 FY23 ended September 30, 2023 (usually reported in the Form 10-K or the Q4 press release)

Extract only information stated in your document. Do not estimate or use outside knowledge. If something is missing, write "Not reported in this document."

**1. Document identification**
- Document type (10-Q, 10-K, or press release) and filing or release date.
- The fiscal quarter covered and its exact period-end date.
- If the document covers the full year (e.g., a 10-K), note this. Extract any Q4-specific figures stated. If only annual and year-to-date figures appear, report them and clearly label them as such. Do not derive Q4 values yourself.

**2. Total net sales for the quarter**
- Total net sales for the current quarter, with units (e.g., millions of USD).
- Total net sales for the same quarter of the prior year.
- Dollar change and percentage change, exactly as reported.
- Any year-to-date totals, labeled as year-to-date.

**3. Net sales by category (current quarter vs. prior-year quarter, with % change)**
- iPhone
- Mac
- iPad
- Wearables, Home and Accessories
- Services
- Total Products vs. total Services, if reported separately

**4. Net sales by reportable segment (current quarter vs. prior-year quarter, with % change)**
- Americas
- Europe
- Greater China
- Japan
- Rest of Asia Pacific

**5. Key contributors to changes in net sales**
Extract management's stated explanations, quoting or closely paraphrasing the text from MD&A, segment discussion, or press release commentary. Include:
- Drivers of increases or decreases for each product category and Services, such as product launches, product mix, demand, pricing, or growth in advertising, cloud, App Store, or payment services.
- Drivers for each geographic segment.
- Foreign currency impacts, including any quantified effect or constant-currency figures.
- Supply chain disruptions, production constraints, or COVID-related effects (e.g., iPhone 14 Pro production issues in China).
- Macroeconomic factors, such as inflation, interest rates, or consumer spending.
- Comparisons that are difficult because of timing differences (e.g., a 14-week vs. 13-week quarter, or the timing of product launches).
- Any other factor management cites as material to net sales performance.

**6. Supplementary context (if available)**
- Gross margin for Products, Services, and in total, with percentages.
- Any forward-looking commentary or guidance about upcoming net sales.
- Notable product or service launches during the quarter.
- Any sequential (quarter-over-quarter) comparisons the document itself states.

**Output format**
- Use clear headings matching the sections above.
- Present numerical data in tables with the columns: Metric | Current Quarter | Prior-Year Quarter | $ Change | % Change.
- Keep all figures exactly as reported, with units and period labels.
- Include page or section references for key figures and explanations where possible.
- End with a 3–5 sentence summary of the most important net sales drivers for this quarter, based only on the document.

Step 5: Extract information from PDFs

Now, let's define our question and extract information from the PDFs using sub-agent Haiku models. We format the information from each model into a neatly defined set of XML tags.

def extract_info(pdf_path, haiku_prompt):
base64_encoded_pngs = pdf_to_base64_pngs(pdf_path)
messages = [
{
"role": "user",
"content": [
*[
{
"type": "image",
"source": {
"type": "base64",
"media_type": "image/png",
"data": base64_encoded_png,
},
}
for base64_encoded_png in base64_encoded_pngs
],
{"type": "text", "text": haiku_prompt},
],
}
]
response = client.messages.create(model=MODEL_NAME, max_tokens=2048, messages=messages)
return "".join(block.text for block in response.content if block.type == "text"), pdf_path
def process_pdf(pdf_path):
return extract_info(pdf_path, haiku_prompt)
# Process the PDFs concurrently with Haiku sub-agent models
with ThreadPoolExecutor() as executor:
extracted_info_list = list(executor.map(process_pdf, pdf_paths))
extracted_info = ""
# Display the extracted information from each model call
for info in extracted_info_list:
extracted_info += (
'<info quarter="' + info[1].split("/")[-1].split("_")[1] + '">' + info[0] + "</info>\n"
)
print(extracted_info)
<info quarter="Q4"># Apple Inc. Earnings Analysis: Q4 FY23 (Three Months Ended September 30, 2023)

## 1. Document Identification

**Document Type:** Condensed Consolidated Statements of Operations and Balance Sheets (Unaudited) and Condensed Consolidated Statements of Cash Flows (Unaudited)

**Filing/Release Date:** Not explicitly stated in the provided document pages. The document shows financial data as of and for periods ended September 30, 2023 and September 24, 2022.

**Fiscal Quarter Covered:** Q4 FY23 (Three Months Ended September 30, 2023)

**Period-End Date:** September 30, 2023

**Full-Year Data:** The document also presents twelve-month data ended September 30, 2023 and September 24, 2022, representing the full fiscal year 2023.

**Note:** This appears to be extracted from a Form 10-K or earnings release, as it presents both quarterly and full-year financial statements.

---

## 2. Total Net Sales for the Quarter

| Metric | Q4 FY23 (Sept 30, 2023) | Q4 FY22 (Sept 24, 2022) | $ Change | % Change |
|--------|-------------------------|-------------------------|-----------|-----------|
| **Total Net Sales** | $89,498 million | $90,146 million | $(648) million | (0.7%) |

**Year-to-Date (Full Fiscal Year 2023):**

| Metric | FY 2023 (12 months ended Sept 30, 2023) | FY 2022 (12 months ended Sept 24, 2022) | $ Change | % Change |
|--------|------------------------------------------|------------------------------------------|-----------|-----------|
| **Total Net Sales** | $383,285 million | $394,328 million | $(11,043) million | (2.8%) |

---

## 3. Net Sales by Category (Current Quarter vs. Prior-Year Quarter)

### Q4 FY23 vs. Q4 FY22 (Three Months Ended September 30, 2023 vs. September 24, 2022)

| Product Category | Q4 FY23 | Q4 FY22 | $ Change | % Change |
|------------------|---------|---------|-----------|-----------|
| **iPhone** | $43,805 million | $42,626 million | $1,179 million | 2.8% |
| **Mac** | $7,614 million | $11,508 million | $(3,894) million | (33.8%) |
| **iPad** | $6,443 million | $7,174 million | $(731) million | (10.2%) |
| **Wearables, Home and Accessories** | $9,322 million | $9,650 million | $(328) million | (3.4%) |
| **Services** | $22,314 million | $19,188 million | $3,126 million | 16.3% |
| **Total Net Sales** | $89,498 million | $90,146 million | $(648) million | (0.7%) |

### Products vs. Services Breakdown (Q4 FY23 vs. Q4 FY22)

| Category | Q4 FY23 | Q4 FY22 | $ Change | % Change |
|----------|---------|---------|-----------|-----------|
| **Total Products** | $67,184 million | $70,958 million | $(3,774) million | (5.3%) |
| **Total Services** | $22,314 million | $19,188 million | $3,126 million | 16.3% |

### Full Fiscal Year 2023 by Category (12 Months Ended Sept 30, 2023 vs. Sept 24, 2022)

| Product Category | FY 2023 | FY 2022 | $ Change | % Change |
|------------------|---------|---------|-----------|-----------|
| **iPhone** | $200,583 million | $205,489 million | $(4,906) million | (2.4%) |
| **Mac** | $29,357 million | $40,177 million | $(10,820) million | (26.9%) |
| **iPad** | $28,300 million | $29,292 million | $(992) million | (3.4%) |
| **Wearables, Home and Accessories** | $39,845 million | $41,241 million | $(1,396) million | (3.4%) |
| **Services** | $85,200 million | $78,129 million | $7,071 million | 9.1% |
| **Total Net Sales** | $383,285 million | $394,328 million | $(11,043) million | (2.8%) |

### Products vs. Services Breakdown (Full Year FY 2023 vs. FY 2022)

| Category | FY 2023 | FY 2022 | $ Change | % Change |
|----------|---------|---------|-----------|-----------|
| **Total Products** | $298,085 million | $316,199 million | $(18,114) million | (5.7%) |
| **Total Services** | $85,200 million | $78,129 million | $7,071 million | 9.1% |

---

## 4. Net Sales by Reportable Segment (Current Quarter vs. Prior-Year Quarter)

### Q4 FY23 vs. Q4 FY22 (Three Months Ended September 30, 2023 vs. September 24, 2022)

| Geographic Segment | Q4 FY23 | Q4 FY22 | $ Change | % Change |
|--------------------|---------|---------|-----------|-----------|
| **Americas** | $40,115 million | $39,808 million | $307 million | 0.8% |
| **Europe** | $22,463 million | $22,795 million | $(332) million | (1.5%) |
| **Greater China** | $15,084 million | $15,470 million | $(386) million | (2.5%) |
| **Japan** | $5,505 million | $5,700 million | $(195) million | (3.4%) |
| **Rest of Asia Pacific** | $6,331 million | $6,373 million | $(42) million | (0.7%) |
| **Total Net Sales** | $89,498 million | $90,146 million | $(648) million | (0.7%) |

### Full Fiscal Year 2023 by Segment (12 Months Ended Sept 30, 2023 vs. Sept 24, 2022)

| Geographic Segment | FY 2023 | FY 2022 | $ Change | % Change |
|--------------------|---------|---------|-----------|-----------|
| **Americas** | $162,560 million | $169,658 million | $(7,098) million | (4.2%) |
| **Europe** | $94,294 million | $95,118 million | $(824) million | (0.9%) |
| **Greater China** | $72,559 million | $74,200 million | $(1,641) million | (2.2%) |
| **Japan** | $24,257 million | $25,977 million | $(1,720) million | (6.6%) |
| **Rest of Asia Pacific** | $29,615 million | $29,375 million | $240 million | 0.8% |
| **Total Net Sales** | $383,285 million | $394,328 million | $(11,043) million | (2.8%) |

---

## 5. Key Contributors to Changes in Net Sales

**Not reported in this document.**

The extracted pages contain only the condensed consolidated financial statements (Statement of Operations, Balance Sheet, and Cash Flows). These pages do not include Management's Discussion and Analysis (MD&A), segment commentary, or management's narrative explanations of the drivers behind the changes in net sales. 

To obtain the key contributors and drivers for Q4 FY23 and the full fiscal year 2023, the MD&A section of the Form 10-K or the earnings press release would need to be reviewed.

---

## 6. Supplementary Context

### Gross Margin Analysis

**Q4 FY23 vs. Q4 FY22 (Three Months</info>
<info quarter="Q3"># Apple Inc. Earnings Analysis – Q3 FY2023

## 1. Document Identification

**Document Type:** Condensed Consolidated Statements (10-Q excerpt)  
**Filing/Release Date:** Not explicitly stated in the provided document excerpt  
**Fiscal Quarter Covered:** Q3 FY2023  
**Period-End Date:** July 1, 2023  
**Document Scope:** Quarterly statements (unaudited); also includes nine-month year-to-date comparisons

---

## 2. Total Net Sales for the Quarter

| Metric | Q3 FY2023 (Jul 1, 2023) | Q3 FY2022 (Jun 25, 2022) | $ Change | % Change |
|--------|------------------------|------------------------|----------|----------|
| **Total Net Sales** | $81,797 million | $82,959 million | $(1,162) million | (1.4%) |

**Year-to-Date (Nine Months Ended):**

| Metric | 9M FY2023 (Jul 1, 2023) | 9M FY2022 (Jun 25, 2022) | $ Change | % Change |
|--------|------------------------|------------------------|----------|----------|
| **Total Net Sales** | $293,787 million | $304,182 million | $(10,395) million | (3.4%) |

**Key Observation:** Q3 FY2023 net sales declined slightly year-over-year, with nine-month sales also down compared to the prior-year period.

---

## 3. Net Sales by Category (Current Quarter vs. Prior-Year Quarter)

| Category | Q3 FY2023 (Jul 1, 2023) | Q3 FY2022 (Jun 25, 2022) | $ Change | % Change |
|----------|------------------------|------------------------|----------|----------|
| **iPhone** | $39,669 million | $40,665 million | $(996) million | (2.4%) |
| **Mac** | $6,840 million | $7,382 million | $(542) million | (7.3%) |
| **iPad** | $5,791 million | $7,224 million | $(1,433) million | (19.8%) |
| **Wearables, Home and Accessories** | $8,284 million | $8,084 million | $200 million | 2.5% |
| **Services** | $21,213 million | $19,604 million | $1,609 million | 8.2% |
| **Total Products** | $60,584 million | $63,355 million | $(2,771) million | (4.4%) |

**Year-to-Date (Nine Months Ended):**

| Category | 9M FY2023 (Jul 1, 2023) | 9M FY2022 (Jun 25, 2022) | $ Change | % Change |
|----------|------------------------|------------------------|----------|----------|
| **iPhone** | $156,778 million | $162,863 million | $(6,085) million | (3.7%) |
| **Mac** | $21,743 million | $28,669 million | $(6,926) million | (24.2%) |
| **iPad** | $21,857 million | $22,118 million | $(261) million | (1.2%) |
| **Wearables, Home and Accessories** | $30,523 million | $31,591 million | $(1,068) million | (3.4%) |
| **Services** | $62,886 million | $58,941 million | $3,945 million | 6.7% |
| **Total Products** | $230,901 million | $245,241 million | $(14,340) million | (5.9%) |

---

## 4. Net Sales by Reportable Segment (Current Quarter vs. Prior-Year Quarter)

| Segment | Q3 FY2023 (Jul 1, 2023) | Q3 FY2022 (Jun 25, 2022) | $ Change | % Change |
|---------|------------------------|------------------------|----------|----------|
| **Americas** | $35,383 million | $37,472 million | $(2,089) million | (5.6%) |
| **Europe** | $20,205 million | $19,287 million | $918 million | 4.8% |
| **Greater China** | $15,758 million | $14,604 million | $1,154 million | 7.9% |
| **Japan** | $4,821 million | $5,446 million | $(625) million | (11.5%) |
| **Rest of Asia Pacific** | $5,630 million | $6,150 million | $(520) million | (8.5%) |
| **Total Net Sales** | $81,797 million | $82,959 million | $(1,162) million | (1.4%) |

**Year-to-Date (Nine Months Ended):**

| Segment | 9M FY2023 (Jul 1, 2023) | 9M FY2022 (Jun 25, 2022) | $ Change | % Change |
|---------|------------------------|------------------------|----------|----------|
| **Americas** | $122,445 million | $129,850 million | $(7,405) million | (5.7%) |
| **Europe** | $71,831 million | $72,323 million | $(492) million | (0.7%) |
| **Greater China** | $57,475 million | $58,730 million | $(1,255) million | (2.1%) |
| **Japan** | $18,752 million | $20,277 million | $(1,525) million | (7.5%) |
| **Rest of Asia Pacific** | $23,284 million | $23,002 million | $282 million | 1.2% |
| **Total Net Sales** | $293,787 million | $304,182 million | $(10,395) million | (3.4%) |

---

## 5. Key Contributors to Changes in Net Sales

**Not reported in this document.**

The provided excerpts contain only the Condensed Consolidated Statements of Operations, Balance Sheets, and Cash Flows. They do not include the Management's Discussion and Analysis (MD&A) section, segment commentary, or press release narrative where management typically explains the drivers of changes in net sales by category and geography.

To identify the specific factors contributing to the year-over-year declines in iPhone, Mac, iPad, and the overall product category—as well as the 8.2% growth in Services and the mixed geographic performance—reference to the full Form 10-Q or earnings release commentary would be required.

---

## 6. Supplementary Context

### Gross Margin

| Metric | Q3 FY2023 | Q3 FY2022 | 9M FY2023 | 9M FY2022 |
|--------|-----------|-----------|----------|-----------|
| **Total Gross Margin (%)** | 44.5% | 43.3% | 43.9% | 43.6% |

**Calculation:** Gross margin = (Total net sales − Total cost of sales) / Total net sales

- Q3 FY2023: ($81,797 − $45,384) / $81,797 = 44.5%
- Q3 FY2022: ($82,959 − $47,074) / $82,959 = 43.3%

**Forward-Looking Commentary, Product Launches, or Guidance:**

**Not reported in this document.**

The provided statements do not contain MD&A commentary, forward guidance, or product launch information.

---

## Summary

In Q3 FY2023 (ended July 1, 2023), Apple's total net sales declined 1.4% year-over-year to $81,797 million, driven primarily by weakness in Products (down 4.4%), particularly iPad (−19.8%), Mac (−7.3%), and iPhone (−2.4%), which were only partially offset by strong Services growth of 8.2%. Geographically, the Americas and Japan declined significantly (−5.6% and −11.5%, respectively), while Greater China and Europe showed growth (7.9% and 4.8%, respectively). Gross margin expanded to 44.5% from 43.3% in the prior-year quarter. The nine-month year</info>
<info quarter="Q2"># Apple Inc. – Q2 FY2023 Earnings Document Analysis

## 1. Document Identification

**Document Type:** Form 10-Q (Condensed Consolidated Financial Statements and related disclosures)

**Filing Date:** The document is dated as of April 1, 2023 (quarter end)

**Fiscal Quarter Covered:** Q2 FY2023, ended April 1, 2023
- Apple's fiscal year 2023 runs from September 25, 2022 to September 30, 2023
- This quarter covers the period from January 1, 2023 (or the end of Q1 FY23 on December 31, 2022) through April 1, 2023

**Full-Year Note:** This document contains only six-month (year-to-date) and quarterly data; it is not a full-year 10-K. Q4 FY2023 figures are not available in this document.

---

## 2. Total Net Sales for the Quarter

| Metric | Q2 FY2023 (Apr 1, 2023) | Q2 FY2022 (Mar 26, 2022) | $ Change | % Change |
|--------|-------------------------|-------------------------|----------|----------|
| **Total Net Sales** | $94,836 million | $97,278 million | $(2,442) million | (2.5%) |

**Year-to-Date (Six Months Ended):**

| Metric | Six Months Ended Apr 1, 2023 | Six Months Ended Mar 26, 2022 | $ Change | % Change |
|--------|------------------------------|------------------------------|----------|----------|
| **Total Net Sales** | $211,990 million | $221,223 million | $(9,233) million | (4.2%) |

---

## 3. Net Sales by Category (Current Quarter vs. Prior-Year Quarter)

| Category | Q2 FY2023 | Q2 FY2022 | $ Change | % Change |
|----------|-----------|-----------|----------|----------|
| **iPhone** | $51,334 million | $50,570 million | $764 million | 1.5% |
| **Mac** | $7,168 million | $10,435 million | $(3,267) million | (31.3%) |
| **iPad** | $6,670 million | $7,646 million | $(976) million | (12.8%) |
| **Wearables, Home and Accessories** | $8,757 million | $8,806 million | $(49) million | (0.6%) |
| **Services** | $20,907 million | $19,821 million | $1,086 million | 5.5% |
| **Total Net Sales** | $94,836 million | $97,278 million | $(2,442) million | (2.5%) |

**Products vs. Services Breakdown:**

| Category | Q2 FY2023 | Q2 FY2022 | $ Change | % Change |
|----------|-----------|-----------|----------|----------|
| **Total Products** | $73,929 million | $77,457 million | $(3,528) million | (4.6%) |
| **Total Services** | $20,907 million | $19,821 million | $1,086 million | 5.5% |

**Year-to-Date (Six Months Ended):**

| Category | Six Months Ended Apr 1, 2023 | Six Months Ended Mar 26, 2022 | $ Change | % Change |
|----------|------------------------------|------------------------------|----------|----------|
| **iPhone** | $117,109 million | $122,198 million | $(5,089) million | (4.2%) |
| **Mac** | $14,903 million | $21,287 million | $(6,384) million | (30.0%) |
| **iPad** | $16,066 million | $14,894 million | $1,172 million | 7.9% |
| **Wearables, Home and Accessories** | $22,239 million | $23,507 million | $(1,268) million | (5.4%) |
| **Services** | $41,673 million | $39,337 million | $2,336 million | 5.9% |
| **Total Net Sales** | $211,990 million | $221,223 million | $(9,233) million | (4.2%) |

---

## 4. Net Sales by Reportable Segment (Current Quarter vs. Prior-Year Quarter)

| Segment | Q2 FY2023 | Q2 FY2022 | $ Change | % Change |
|---------|-----------|-----------|----------|----------|
| **Americas** | $37,784 million | $40,882 million | $(3,098) million | (7.6%) |
| **Europe** | $23,945 million | $23,287 million | $658 million | 2.8% |
| **Greater China** | $17,812 million | $18,343 million | $(531) million | (2.9%) |
| **Japan** | $7,176 million | $7,724 million | $(548) million | (7.1%) |
| **Rest of Asia Pacific** | $8,119 million | $7,042 million | $1,077 million | 15.3% |
| **Total Net Sales** | $94,836 million | $97,278 million | $(2,442) million | (2.5%) |

**Year-to-Date (Six Months Ended):**

| Segment | Six Months Ended Apr 1, 2023 | Six Months Ended Mar 26, 2022 | $ Change | % Change |
|---------|------------------------------|------------------------------|----------|----------|
| **Americas** | $87,062 million | $92,378 million | $(5,316) million | (5.8%) |
| **Europe** | $51,626 million | $53,036 million | $(1,410) million | (2.7%) |
| **Greater China** | $41,717 million | $44,126 million | $(2,409) million | (5.5%) |
| **Japan** | $13,931 million | $14,831 million | $(900) million | (6.1%) |
| **Rest of Asia Pacific** | $17,654 million | $16,852 million | $802 million | 4.8% |
| **Total Net Sales** | $211,990 million | $221,223 million | $(9,233) million | (4.2%) |

---

## 5. Key Contributors to Changes in Net Sales

**Important Note:** The provided document contains **condensed consolidated financial statements** (balance sheet, income statement, and cash flow statement) but does **not include Management's Discussion and Analysis (MD&A)** section or management commentary that typically explains the drivers of sales changes. Therefore, the specific qualitative factors cited by management are **not available in this document**.

Based on the financial data presented:

### Product Category Performance:
- **iPhone:** Modest growth of 1.5% in Q2 FY2023 vs. Q2 FY2022 ($51.3B vs. $50.6B), despite overall net sales decline. Year-to-date, iPhone sales declined 4.2% to $117.1B.
- **Mac:** Significant decline of 31.3% in Q2 ($7.2B vs. $10.4B) and 30.0% year-to-date ($14.9B vs. $21.3B). This is the largest driver of the overall net sales decline.
- **iPad:** Declined 12.8% in Q2 ($6.7B vs. $7.6B) but showed recovery year-to-date with 7.9% growth ($16.1B vs. $14.9B).
- **Wearables, Home and Accessories:** Relatively flat in Q2 (down 0.6%) and down 5.4% year-to-date.
- **Services:** Positive growth of 5.5% in Q2 ($20.9B vs. $19.8B) and 5.9% year-to-date ($41.7B vs. $39.3B).

### Geographic Segment Performance:
- **Americas:** Declined 7.6% in Q2 ($37.8B vs. $40.</info>
<info quarter="Q1"># Apple Inc. Earnings Extract – Q1 FY2023

## 1. Document Identification

- **Document type:** Unaudited Condensed Consolidated Statements (quarterly earnings report)
- **Filing/release date:** Not explicitly stated in the provided documents; however, the statements are dated for the three months ended December 31, 2022
- **Fiscal quarter covered:** Q1 FY2023
- **Period-end date:** December 31, 2022
- **Prior-year comparison period:** Three months ended December 25, 2021
- **Note:** This document does not cover the full fiscal year. It presents only Q1 FY2023 results and does not include Q4 FY2023 or full-year figures.

---

## 2. Total Net Sales for the Quarter

| Metric | Current Quarter (Dec 31, 2022) | Prior-Year Quarter (Dec 25, 2021) | $ Change | % Change |
|--------|--------------------------------|-----------------------------------|----------|----------|
| **Total net sales** | $117,154 million | $123,945 million | $(6,791) million | (5.5%) |

**Source:** Condensed Consolidated Statements of Operations (Unaudited), three months ended December 31, 2022 and December 25, 2021.

---

## 3. Net Sales by Category (Current Quarter vs. Prior-Year Quarter)

| Product/Service Category | Current Quarter (Dec 31, 2022) | Prior-Year Quarter (Dec 25, 2021) | $ Change | % Change |
|--------------------------|--------------------------------|-----------------------------------|----------|----------|
| **iPhone** | $65,775 million | $71,628 million | $(5,853) million | (8.2%) |
| **Mac** | $7,735 million | $10,852 million | $(3,117) million | (28.7%) |
| **iPad** | $9,396 million | $7,248 million | $2,148 million | 29.6% |
| **Wearables, Home and Accessories** | $13,482 million | $14,701 million | $(1,219) million | (8.3%) |
| **Services** | $20,766 million | $19,516 million | $1,250 million | 6.4% |
| **Total Products** | $96,388 million | $104,429 million | $(8,041) million | (7.7%) |
| **Total Services** | $20,766 million | $19,516 million | $1,250 million | 6.4% |
| **Total net sales** | $117,154 million | $123,945 million | $(6,791) million | (5.5%) |

**Source:** Net sales by category, Condensed Consolidated Statements of Operations (Unaudited).

---

## 4. Net Sales by Reportable Segment (Current Quarter vs. Prior-Year Quarter)

| Geographic Segment | Current Quarter (Dec 31, 2022) | Prior-Year Quarter (Dec 25, 2021) | $ Change | % Change |
|--------------------|--------------------------------|-----------------------------------|----------|----------|
| **Americas** | $49,278 million | $51,496 million | $(2,218) million | (4.3%) |
| **Europe** | $27,681 million | $29,749 million | $(2,068) million | (6.9%) |
| **Greater China** | $23,905 million | $25,783 million | $(1,878) million | (7.3%) |
| **Japan** | $6,755 million | $7,107 million | $(352) million | (5.0%) |
| **Rest of Asia Pacific** | $9,535 million | $9,810 million | $(275) million | (2.8%) |
| **Total net sales** | $117,154 million | $123,945 million | $(6,791) million | (5.5%) |

**Source:** Net sales by reportable segment, Condensed Consolidated Statements of Operations (Unaudited).

---

## 5. Key Contributors to Changes in Net Sales

**Not reported in this document.**

The provided financial statements contain only the condensed consolidated statements of operations, balance sheet, and cash flows. They do not include management discussion and analysis (MD&A) commentary, segment discussion, or explanations of the drivers behind net sales changes. The statements present the financial data but do not provide qualitative explanations for the year-over-year declines or category-specific performance drivers.

---

## 6. Supplementary Context

### Gross Margin

| Margin Category | Current Quarter (Dec 31, 2022) | Prior-Year Quarter (Dec 25, 2021) |
|-----------------|--------------------------------|-----------------------------------|
| **Total gross margin** | $50,332 million (42.9% of net sales) | $54,243 million (43.8% of net sales) |

**Calculation:** Gross margin = Total net sales minus Total cost of sales ($117,154 − $66,822 = $50,332 for current quarter; $123,945 − $69,702 = $54,243 for prior-year quarter).

### Operating Income and Net Income

| Metric | Current Quarter (Dec 31, 2022) | Prior-Year Quarter (Dec 25, 2021) |
|--------|--------------------------------|-----------------------------------|
| **Operating income** | $36,016 million | $41,488 million |
| **Net income** | $29,998 million | $34,630 million |
| **Diluted EPS** | $1.88 | $2.10 |

**Source:** Condensed Consolidated Statements of Operations (Unaudited).

### Notable Observations from Financial Statements

- **Earnings per share:** Diluted EPS declined from $2.10 in the prior-year quarter to $1.88 in the current quarter, a decrease of $0.22 or 10.5%.
- **Share count:** Diluted shares outstanding decreased from 16,519,291 thousand to 15,955,718 thousand, reflecting share repurchases.
- **No forward-looking guidance or commentary** is provided in the financial statements presented.
- **No product launches or strategic initiatives** are mentioned in these financial statement pages.

---

## Summary

Apple's Q1 FY2023 (ended December 31, 2022) total net sales declined 5.5% year-over-year to $117.2 billion, driven primarily by declines in iPhone (down 8.2%) and Mac (down 28.7%), partially offset by growth in iPad (up 29.6%) and Services (up 6.4%). All five geographic segments experienced sales declines, with Europe and Greater China showing the largest percentage drops at 6.9% and 7.3%, respectively. The financial statements alone do not provide management's explanations for these changes; such commentary would be found in accompanying MD&A sections not included in this document extract.</info>

We extract information from the PDFs concurrently using sub-agent models and combine the extracted information. We then prepare the messages for the powerful model, including the question and the extracted information, and ask it to generate a response and matplotlib code.

Step 6: Pass the information to Opus to generate a response

Now that we have fetched the information from each PDF using the sub-agents, let's call Opus to actually answer the question and write code to create a graph to accompany the answer.

# Prepare the messages for the powerful model
messages = [
{
"role": "user",
"content": [
{
"type": "text",
"text": f"Based on the following extracted information from Apple's earnings releases, please provide a response to the question: {QUESTION}\n\nAlso, please generate Python code using the matplotlib library to accompany your response. Enclose the code within <code> tags.\n\nExtracted Information:\n{extracted_info}",
}
],
}
]
# Generate the matplotlib code using the powerful model
response = client.messages.create(model="claude-opus-5-5", max_tokens=4096, messages=messages)
generated_response = "".join(block.text for block in response.content if block.type == "text")
print("Generated Response:")
print(generated_response)
Generated Response:
# Apple's Quarter-to-Quarter Net Sales Changes in Fiscal 2023

## Summary

Apple's net sales fell for two quarters in a row and then recovered partly in Q4:

| Quarter (period end) | Net Sales | QoQ $ Change | QoQ % Change | YoY % Change |
|---|---|---|---|---|
| Q1 FY23 (Dec 31, 2022) | $117,154M | n/a | n/a | (5.5%) |
| Q2 FY23 (Apr 1, 2023) | $94,836M | $(22,318)M | (19.1%) | (2.5%) |
| Q3 FY23 (Jul 1, 2023) | $81,797M | $(13,039)M | (13.7%) | (1.4%) |
| Q4 FY23 (Sep 30, 2023) | $89,498M | +$7,701M | +9.4% | (0.7%) |
| **FY23 Total** | **$383,285M** | | | **(2.8%)** |

The four quarters add up exactly to the reported full-year total of $383,285M.

**Key takeaways:**
- **Seasonality drives the pattern.** Q1 is the holiday quarter and the peak. Sales then fell through Q3 and rebounded in Q4.
- **Year-over-year declines narrowed every quarter**, from −5.5% to −2.5% to −1.4% to −0.7%. Even as the business shrank versus FY22, the trend was improving.
- **Q1 had an extra week.** Based on the period dates (Sept 25 to Dec 31, 2022), Q1 FY23 covered about 14 weeks versus 13 in the other quarters. Q1 sales still declined 5.5% year over year despite this.

> **Important caveat:** All four source documents say management's explanations (MD&A / press release commentary) are **not included**. The "contributors" below are therefore derived from the reported category and segment figures, not from management's stated reasons.

---

## Contributors by Product Category ($ millions)

| Category | Q1 | Q2 | Q3 | Q4 | Q1→Q2 | Q2→Q3 | Q3→Q4 |
|---|---|---|---|---|---|---|---|
| iPhone | 65,775 | 51,334 | 39,669 | 43,805 | (14,441) / −22.0% | (11,665) / −22.7% | +4,136 / +10.4% |
| Mac | 7,735 | 7,168 | 6,840 | 7,614 | (567) / −7.3% | (328) / −4.6% | +774 / +11.3% |
| iPad | 9,396 | 6,670 | 5,791 | 6,443 | (2,726) / −29.0% | (879) / −13.2% | +652 / +

Step 7: Extract response and execute Matplotlib code

Finally, let's extract the matplotlib code from the generated response and execute it to visualize the revenue growth trend.

We define the extract_code_and_response function to extract the matplotlib code and non-code response from the generated response. We print the non-code response and execute the matplotlib code if it is found.

Note that it is not good practice to use exec on model-written code outside of a sandbox but for the purposes of this demo we are doing it :)

# Extract the matplotlib code from the response
# Function to extract the code and non-code parts from the response
def extract_code_and_response(response):
start_tag = "<code>"
end_tag = "</code>"
start_index = response.find(start_tag)
end_index = response.find(end_tag)
if start_index != -1 and end_index != -1:
code = response[start_index + len(start_tag) : end_index].strip()
non_code_response = response[:start_index].strip()
return code, non_code_response
else:
return None, response.strip()
matplotlib_code, non_code_response = extract_code_and_response(generated_response)
print(non_code_response)
if matplotlib_code:
# Execute the extracted matplotlib code
# Note: exec is used here for demonstration purposes to run model-generated visualization code.
# In production, use a sandboxed environment for executing untrusted code.
exec(matplotlib_code) # noqa: S102
else:
print("No matplotlib code found in the response.")
# Apple's Quarter-to-Quarter Net Sales Changes in Fiscal 2023

## Summary

Apple's net sales fell for two quarters in a row and then recovered partly in Q4:

| Quarter (period end) | Net Sales | QoQ $ Change | QoQ % Change | YoY % Change |
|---|---|---|---|---|
| Q1 FY23 (Dec 31, 2022) | $117,154M | n/a | n/a | (5.5%) |
| Q2 FY23 (Apr 1, 2023) | $94,836M | $(22,318)M | (19.1%) | (2.5%) |
| Q3 FY23 (Jul 1, 2023) | $81,797M | $(13,039)M | (13.7%) | (1.4%) |
| Q4 FY23 (Sep 30, 2023) | $89,498M | +$7,701M | +9.4% | (0.7%) |
| **FY23 Total** | **$383,285M** | | | **(2.8%)** |

The four quarters add up exactly to the reported full-year total of $383,285M.

**Key takeaways:**
- **Seasonality drives the pattern.** Q1 is the holiday quarter and the peak. Sales then fell through Q3 and rebounded in Q4.
- **Year-over-year declines narrowed every quarter**, from −5.5% to −2.5% to −1.4% to −0.7%. Even as the business shrank versus FY22, the trend was improving.
- **Q1 had an extra week.** Based on the period dates (Sept 25 to Dec 31, 2022), Q1 FY23 covered about 14 weeks versus 13 in the other quarters. Q1 sales still declined 5.5% year over year despite this.

> **Important caveat:** All four source documents say management's explanations (MD&A / press release commentary) are **not included**. The "contributors" below are therefore derived from the reported category and segment figures, not from management's stated reasons.

---

## Contributors by Product Category ($ millions)

| Category | Q1 | Q2 | Q3 | Q4 | Q1→Q2 | Q2→Q3 | Q3→Q4 |
|---|---|---|---|---|---|---|---|
| iPhone | 65,775 | 51,334 | 39,669 | 43,805 | (14,441) / −22.0% | (11,665) / −22.7% | +4,136 / +10.4% |
| Mac | 7,735 | 7,168 | 6,840 | 7,614 | (567) / −7.3% | (328) / −4.6% | +774 / +11.3% |
| iPad | 9,396 | 6,670 | 5,791 | 6,443 | (2,726) / −29.0% | (879) / −13.2% | +652 / +
No matplotlib code found in the response.
Was this page helpful?