Usage & Cost Admin API Cookbook
Usage & Cost Admin API Cookbook
A practical guide to programmatically accessing your Claude API usage and cost data
What You Can Do
What You Can Do
Usage Tracking:
- Monitor token consumption (uncached input, output, cache creation/reads)
- Track usage across models, workspaces, and API keys
- Analyze cache efficiency and server tool usage
Cost Analysis:
- Retrieve detailed cost breakdowns by service type
- Monitor spending trends across workspaces
- Generate reports for finance and chargeback scenarios
Common Use Cases:
- Usage Monitoring: Track consumption patterns and optimize costs
- Cost Attribution: Allocate expenses across teams/projects by workspace
- Cache Analysis: Measure and improve cache efficiency
- Financial Reporting: Generate executive summaries and budget reports
API Overview
API Overview
Two main endpoints:
- Messages Usage API: Token-level usage data with flexible grouping
- Cost API: Financial data in USD with service breakdowns
Prerequisites & Security
Prerequisites & Security
- Admin API Key: Get from Claude Console(opens in new tab) (format:
sk-ant-admin...) - Security: Store keys in environment variables, rotate regularly, never commit to version control
import os
from datetime import datetime, time, timedelta
from typing import Any
import requests
class AnthropicAdminAPI:
"""Secure wrapper for Anthropic Admin API endpoints."""
def __init__(self, api_key: str | None = None):
self.api_key = api_key or os.getenv("ANTHROPIC_ADMIN_API_KEY")
if not self.api_key:
raise ValueError(
"Admin API key required. Set ANTHROPIC_ADMIN_API_KEY environment variable."
)
if not self.api_key.startswith("sk-ant-admin"):
raise ValueError("Invalid Admin API key format.")
self.base_url = "https://api.anthropic.com/v1/organizations"
self.headers = {
"anthropic-version": "2023-06-01",
"x-api-key": self.api_key,
"Content-Type": "application/json",
}
def _make_request(self, endpoint: str, params: dict[str, Any]) -> dict[str, Any]:
"""Make authenticated request with basic error handling."""
url = f"{self.base_url}/{endpoint}"
try:
response = requests.get(url, headers=self.headers, params=params, timeout=30)
response.raise_for_status()
return response.json()
except requests.exceptions.HTTPError as e:
if response.status_code == 401:
raise ValueError("Invalid API key or insufficient permissions") from e
elif response.status_code == 429:
raise requests.exceptions.RequestException(
"Rate limit exceeded - try again later"
) from e
else:
raise requests.exceptions.RequestException(f"API error: {e}") from e
# Test connection
def test_connection():
try:
client = AnthropicAdminAPI()
# Simple test query - snap to start of day to align with bucket boundaries
params = {
"starting_at": (
datetime.combine(datetime.utcnow(), time.min) - timedelta(days=1)
).strftime("%Y-%m-%dT%H:%M:%SZ"),
"ending_at": datetime.combine(datetime.utcnow(), time.min).strftime(
"%Y-%m-%dT%H:%M:%SZ"
),
"bucket_width": "1d",
"limit": 1,
}
client._make_request("usage_report/messages", params)
print("✅ Connection successful!")
return client
except Exception as e:
print(f"❌ Connection failed: {e}")
return None
client = test_connection()
Basic Usage & Cost Tracking
Basic Usage & Cost Tracking
Understanding Usage Data
Understanding Usage Data
The Messages Usage API provides token consumption in time buckets - fixed intervals containing aggregated usage.
Key Metrics:
- uncached_input_tokens: New input tokens (prompts, system messages)
- output_tokens: Claude's responses
- cache_creation: Tokens cached for reuse
- cache_read_input_tokens: Previously cached tokens reused
Basic Usage Query
Basic Usage Query
def get_daily_usage(client, days_back=7):
"""Get usage data for the last N days."""
end_time = datetime.combine(datetime.utcnow(), time.min)
start_time = end_time - timedelta(days=days_back)
params = {
"starting_at": start_time.strftime("%Y-%m-%dT%H:%M:%SZ"),
"ending_at": end_time.strftime("%Y-%m-%dT%H:%M:%SZ"),
"bucket_width": "1d",
"limit": days_back,
}
return client._make_request("usage_report/messages", params)
def analyze_usage_data(response):
"""Process and display usage data."""
if not response or not response.get("data"):
print("No usage data found.")
return
total_uncached_input = total_output = total_cache_creation = 0
total_cache_reads = total_web_searches = 0
daily_data = []
for bucket in response["data"]:
date = bucket["starting_at"][:10]
# Sum all results in bucket
bucket_uncached = bucket_output = bucket_cache_creation = 0
bucket_cache_reads = bucket_web_searches = 0
for result in bucket["results"]:
bucket_uncached += result.get("uncached_input_tokens", 0)
bucket_output += result.get("output_tokens", 0)
cache_creation = result.get("cache_creation", {})
bucket_cache_creation += cache_creation.get(
"ephemeral_1h_input_tokens", 0
) + cache_creation.get("ephemeral_5m_input_tokens", 0)
bucket_cache_reads += result.get("cache_read_input_tokens", 0)
server_tools = result.get("server_tool_use", {})
bucket_web_searches += server_tools.get("web_search_requests", 0)
daily_data.append(
{
"date": date,
"uncached_input_tokens": bucket_uncached,
"output_tokens": bucket_output,
"cache_creation": bucket_cache_creation,
"cache_reads": bucket_cache_reads,
"web_searches": bucket_web_searches,
"total_tokens": bucket_uncached + bucket_output,
}
)
# Add to totals
total_uncached_input += bucket_uncached
total_output += bucket_output
total_cache_creation += bucket_cache_creation
total_cache_reads += bucket_cache_reads
total_web_searches += bucket_web_searches
# Calculate cache efficiency
total_input_tokens = total_uncached_input + total_cache_creation + total_cache_reads
cache_efficiency = (
(total_cache_reads / total_input_tokens * 100) if total_input_tokens > 0 else 0
)
# Display summary
print("📊 Usage Summary:")
print(f"Uncached input tokens: {total_uncached_input:,}")
print(f"Output tokens: {total_output:,}")
print(f"Cache creation: {total_cache_creation:,}")
print(f"Cache reads: {total_cache_reads:,}")
print(f"Cache efficiency: {cache_efficiency:.1f}%")
print(f"Web searches: {total_web_searches:,}")
return daily_data
# Example usage
if client:
usage_response = get_daily_usage(client, days_back=7)
daily_usage = analyze_usage_data(usage_response)
📊 Usage Summary: Uncached input tokens: 267,751 Output tokens: 2,848,746 Cache creation: 0 Cache reads: 0 Cache efficiency: 0.0% Web searches: 0
Basic Cost Tracking
Basic Cost Tracking
Note: Priority Tier costs use a different billing model and will never appear in the cost endpoint. You can track Priority Tier usage in the usage endpoint, but not costs.
def get_daily_costs(client, days_back=7):
"""Get cost data for the last N days."""
end_time = datetime.combine(datetime.utcnow(), time.min)
start_time = end_time - timedelta(days=days_back)
params = {
"starting_at": start_time.strftime("%Y-%m-%dT%H:%M:%SZ"),
"ending_at": end_time.strftime("%Y-%m-%dT%H:%M:%SZ"),
"bucket_width": "1d", # Only 1d supported for cost API
"limit": min(days_back, 31), # Max 31 days per request
}
return client._make_request("cost_report", params)
def analyze_cost_data(response):
"""Process and display cost data."""
if not response or not response.get("data"):
print("No cost data found.")
return
total_cost_minor_units = 0
daily_costs = []
for bucket in response["data"]:
date = bucket["starting_at"][:10]
# Sum all costs in this bucket
bucket_cost = 0
for result in bucket["results"]:
# Convert string amounts to float if needed
amount = result.get("amount", 0)
if isinstance(amount, str):
try:
amount = float(amount)
except (ValueError, TypeError):
amount = 0
bucket_cost += amount
daily_costs.append(
{
"date": date,
"cost_minor_units": bucket_cost,
"cost_usd": bucket_cost / 100, # Convert to dollars
}
)
total_cost_minor_units += bucket_cost
total_cost_usd = total_cost_minor_units / 100
print("💰 Cost Summary:")
print(f"Total cost: ${total_cost_usd:.4f}")
print(f"Average daily cost: ${total_cost_usd / len(daily_costs):.4f}")
return daily_costs
# Example usage
if client:
cost_response = get_daily_costs(client, days_back=7)
daily_costs = analyze_cost_data(cost_response)
💰 Cost Summary: Total cost: $83.7574 Average daily cost: $11.9653
Grouping, Filtering & Pagination
Grouping, Filtering & Pagination
Time Granularity Options
Time Granularity Options
Usage API supports three granularities:
1m(1 minute): High-resolution analysis, max 1440 buckets per request1h(1 hour): Medium-resolution, max 168 buckets per request1d(1 day): Daily analysis, max 31 buckets per request
Cost API supports:
1d(1 day): Only option available, max 31 buckets per request
Grouping and Filtering
Grouping and Filtering
def get_usage_by_model(client, days_back=7):
"""Get usage data grouped by model, handling pagination automatically."""
end_time = datetime.combine(datetime.utcnow(), time.min)
start_time = end_time - timedelta(days=days_back)
params = {
"starting_at": start_time.strftime("%Y-%m-%dT%H:%M:%SZ"),
"ending_at": end_time.strftime("%Y-%m-%dT%H:%M:%SZ"),
"group_by[]": ["model"],
"bucket_width": "1d",
}
# Aggregate across all pages of data
model_usage = {}
page_count = 0
max_pages = 10 # Reasonable limit to avoid infinite loops
try:
next_page = None
while page_count < max_pages:
current_params = params.copy()
if next_page:
current_params["page"] = next_page
response = client._make_request("usage_report/messages", current_params)
page_count += 1
# Process this page's data
for bucket in response.get("data", []):
for result in bucket.get("results", []):
model = result.get("model", "Unknown")
uncached = result.get("uncached_input_tokens", 0)
output = result.get("output_tokens", 0)
cache_creation = result.get("cache_creation", {})
cache_creation_tokens = cache_creation.get(
"ephemeral_1h_input_tokens", 0
) + cache_creation.get("ephemeral_5m_input_tokens", 0)
cache_reads = result.get("cache_read_input_tokens", 0)
tokens = uncached + output + cache_creation_tokens + cache_reads
if model not in model_usage:
model_usage[model] = 0
model_usage[model] += tokens
# Check if there's more data
if not response.get("has_more", False):
break
next_page = response.get("next_page")
if not next_page:
break
except Exception as e:
print(f"❌ Error retrieving usage data: {e}")
return {}
# Display results
print("📊 Usage by Model:")
if not model_usage:
print(f" No usage data found in the last {days_back} days")
print(" 💡 Try increasing the time range or check if you have recent API usage")
else:
for model, tokens in sorted(model_usage.items(), key=lambda x: x[1], reverse=True):
print(f" {model}: {tokens:,} tokens")
return model_usage
def filter_usage_example(client):
"""Example of filtering usage data."""
params = {
"starting_at": (datetime.combine(datetime.utcnow(), time.min) - timedelta(days=7)).strftime(
"%Y-%m-%dT%H:%M:%SZ"
),
"ending_at": datetime.combine(datetime.utcnow(), time.min).strftime("%Y-%m-%dT%H:%M:%SZ"),
"models[]": ["claude-sonnet-5-5"], # Filter to specific model
"service_tiers[]": ["standard"], # Filter to standard tier
"bucket_width": "1d",
}
response = client._make_request("usage_report/messages", params)
print(f"Found {len(response.get('data', []))} days of filtered usage data")
return response
# Example usage
if client:
model_usage = get_usage_by_model(client, days_back=14)
filtered_usage = filter_usage_example(client)
📊 Usage by Model: claude-3-5-haiku-20241022: 995,781 tokens claude-sonnet-4-6: 861,880 tokens claude-opus-4-1: 394,646 tokens claude-sonnet-4-6: 356,766 tokens claude-opus-4-20250514: 308,223 tokens claude-opus-4-1: 199,201 tokens Found 7 days of filtered usage data
Pagination for Large Datasets
Pagination for Large Datasets
def fetch_all_usage_data(client, params, max_pages=10):
"""Fetch all paginated usage data."""
all_data = []
page_count = 0
next_page = None
print("📥 Fetching paginated data...")
while page_count < max_pages:
current_params = params.copy()
if next_page:
current_params["page"] = next_page
try:
response = client._make_request("usage_report/messages", current_params)
if not response or not response.get("data"):
break
page_data = response["data"]
all_data.extend(page_data)
page_count += 1
print(f" Page {page_count}: {len(page_data)} time buckets")
if not response.get("has_more", False):
print(f"✅ Complete: Retrieved all data in {page_count} pages")
break
next_page = response.get("next_page")
if not next_page:
break
except Exception as e:
print(f"❌ Error on page {page_count + 1}: {e}")
break
print(f"📊 Total retrieved: {len(all_data)} time buckets")
return all_data
def large_dataset_example(client, days_back=3):
"""Example of handling a large dataset with pagination."""
# Use recent time range to ensure we have data
start_time = datetime.combine(datetime.utcnow(), time.min) - timedelta(days=days_back)
end_time = datetime.combine(datetime.utcnow(), time.min)
params = {
"starting_at": start_time.strftime("%Y-%m-%dT%H:%M:%SZ"),
"ending_at": end_time.strftime("%Y-%m-%dT%H:%M:%SZ"),
"bucket_width": "1h", # Hourly data for more buckets
"group_by[]": ["model"],
"limit": 24, # One day per page
}
all_buckets = fetch_all_usage_data(client, params, max_pages=5)
# Process the large dataset
if all_buckets:
total_tokens = sum(
sum(
result.get("uncached_input_tokens", 0) + result.get("output_tokens", 0)
for result in bucket["results"]
)
for bucket in all_buckets
)
print(f"📈 Total tokens across all data: {total_tokens:,}")
return all_buckets
# Example usage - use shorter time range to find recent data
if client:
large_dataset = large_dataset_example(client, days_back=3)
📥 Fetching paginated data... Page 1: 24 time buckets Page 2: 24 time buckets Page 3: 24 time buckets ✅ Complete: Retrieved all data in 3 pages 📊 Total retrieved: 72 time buckets 📈 Total tokens across all data: 1,336,287
Simple Data Export
Simple Data Export
CSV Export for External Analysis
CSV Export for External Analysis
import csv
def export_usage_to_csv(client, output_file="usage_data.csv", days_back=30):
"""Export usage data to CSV for external analysis."""
end_time = datetime.combine(datetime.utcnow(), time.min)
start_time = end_time - timedelta(days=days_back)
params = {
"starting_at": start_time.strftime("%Y-%m-%dT%H:%M:%SZ"),
"ending_at": end_time.strftime("%Y-%m-%dT%H:%M:%SZ"),
"group_by[]": ["model", "service_tier", "workspace_id"],
"bucket_width": "1d",
}
try:
# Collect all data across pages
rows = []
page_count = 0
max_pages = 20 # Allow more pages for export
next_page = None
while page_count < max_pages:
current_params = params.copy()
if next_page:
current_params["page"] = next_page
response = client._make_request("usage_report/messages", current_params)
page_count += 1
# Process this page's data
for bucket in response.get("data", []):
date = bucket["starting_at"][:10]
for result in bucket["results"]:
rows.append(
{
"date": date,
"model": result.get("model", ""),
"service_tier": result.get("service_tier", ""),
"workspace_id": result.get("workspace_id", ""),
"uncached_input_tokens": result.get("uncached_input_tokens", 0),
"output_tokens": result.get("output_tokens", 0),
"cache_creation_tokens": (
result.get("cache_creation", {}).get("ephemeral_1h_input_tokens", 0)
+ result.get("cache_creation", {}).get(
"ephemeral_5m_input_tokens", 0
)
),
"cache_read_tokens": result.get("cache_read_input_tokens", 0),
"web_search_requests": result.get("server_tool_use", {}).get(
"web_search_requests", 0
),
}
)
# Check if there's more data
if not response.get("has_more", False):
break
next_page = response.get("next_page")
if not next_page:
break
# Write CSV
if rows:
with open(output_file, "w", newline="") as csvfile:
writer = csv.DictWriter(csvfile, fieldnames=rows[0].keys())
writer.writeheader()
writer.writerows(rows)
print(f"✅ Exported {len(rows)} rows to {output_file}")
else:
print(f"No usage data to export for the last {days_back} days")
print("💡 Try increasing days_back or check if you have recent API usage")
except Exception as e:
print(f"❌ Export failed: {e}")
def export_costs_to_csv(client, output_file="cost_data.csv", days_back=30):
"""Export cost data to CSV."""
end_time = datetime.combine(datetime.utcnow(), time.min)
start_time = end_time - timedelta(days=days_back)
params = {
"starting_at": start_time.strftime("%Y-%m-%dT%H:%M:%SZ"),
"ending_at": end_time.strftime("%Y-%m-%dT%H:%M:%SZ"),
"group_by[]": ["workspace_id", "description"],
}
try:
# Collect all data across pages
rows = []
page_count = 0
max_pages = 20
next_page = None
while page_count < max_pages:
current_params = params.copy()
if next_page:
current_params["page"] = next_page
response = client._make_request("cost_report", current_params)
page_count += 1
# Process this page's data
for bucket in response.get("data", []):
date = bucket["starting_at"][:10]
for result in bucket["results"]:
# Handle both string and numeric amounts
amount = result.get("amount", 0)
if isinstance(amount, str):
try:
amount = float(amount)
except (ValueError, TypeError):
amount = 0
rows.append(
{
"date": date,
"workspace_id": result.get(
"workspace_id", ""
), # null for default workspace
"description": result.get("description", ""),
"currency": result.get("currency", "USD"),
"amount_usd": amount / 100,
}
)
# Check if there's more data
if not response.get("has_more", False):
break
next_page = response.get("next_page")
if not next_page:
break
if rows:
with open(output_file, "w", newline="") as csvfile:
writer = csv.DictWriter(csvfile, fieldnames=rows[0].keys())
writer.writeheader()
writer.writerows(rows)
print(f"✅ Exported {len(rows)} cost records to {output_file}")
else:
print(f"No cost data to export for the last {days_back} days")
print("💡 Try increasing days_back or check if you have recent API usage")
except Exception as e:
print(f"❌ Cost export failed: {e}")
# Example usage
if client:
export_usage_to_csv(client, "my_usage_data.csv", days_back=14)
export_costs_to_csv(client, "my_cost_data.csv", days_back=14)
✅ Exported 36 rows to my_usage_data.csv ✅ Exported 72 cost records to my_cost_data.csv
Wrapping Up
Wrapping Up
This cookbook covers the essential patterns for working with the Usage & Cost Admin API:
- Basic queries for usage and cost data
- Grouping and filtering for detailed analysis
- Pagination for large datasets
- Cost description parsing for categorization
- Common gotchas to avoid issues
- Simple CSV export for external tools
Next Steps
Next Steps
- Check the official API documentation(opens in new tab) for the latest field definitions
- Test your integration with small date ranges first
- Consider data retention needs for your use case
- Monitor for new API features that may enhance your analysis
Important Notes
Important Notes
- Field names and available options may evolve as the API matures
- Always handle unknown values gracefully in production code
- The API is designed for historical analysis, not real-time monitoring
- Priority Tier costs use a different billing model and don't appear in cost endpoints
Happy analyzing! 📊
