Cookbook
Agent Patterns
View on GitHub

Basic workflows

Three simple multi-LLM workflow patterns trading cost or latency for improved performance.

Anthropic
Anthropic
@Anthropic
Published on December 19, 2024
Was this page helpful?

Basic Multi-LLM Workflows

This notebook demonstrates three simple multi-LLM workflows. They trade off cost or latency for potentially improved task performances:

  1. Prompt-Chaining: Decomposes a task into sequential subtasks, where each step builds on previous results
  2. Parallelization: Distributes independent subtasks across multiple LLMs for concurrent processing
  3. Routing: Dynamically selects specialized LLM paths based on input characteristics

Note: These are sample implementations meant to demonstrate core concepts - not production code.

python
from concurrent.futures import ThreadPoolExecutor
 
from util import extract_xml, llm_call
python
def chain(input: str, prompts: list[str]) -> str:
    """Chain multiple LLM calls sequentially, passing results between steps."""
    result = input
    for i, prompt in enumerate(prompts, 1):
        print(f"\nStep {i}:")
        result = llm_call(f"{prompt}\nInput: {result}")
        print(result)
    return result
 
 
def parallel(prompt: str, inputs: list[str], n_workers: int = 3) -> list[str]:
    """Process multiple inputs concurrently with the same prompt."""
    with ThreadPoolExecutor(max_workers=n_workers) as executor:
        futures = [executor.submit(llm_call, f"{prompt}\nInput: {x}") for x in inputs]
        return [f.result() for f in futures]
 
 
def route(input: str, routes: dict[str, str]) -> str:
    """Route input to specialized prompt using content classification."""
    # First determine appropriate route using LLM with chain-of-thought
    print(f"\nAvailable routes: {list(routes.keys())}")
    selector_prompt = f"""
    Analyze the input and select the most appropriate support team from these options: {list(routes.keys())}
    First explain your reasoning, then provide your selection in this XML format:
 
    <reasoning>
    Brief explanation of why this ticket should be routed to a specific team.
    Consider key terms, user intent, and urgency level.
    </reasoning>
 
    <selection>
    The chosen team name
    </selection>
 
    Input: {input}""".strip()
 
    route_response = llm_call(selector_prompt)
    reasoning = extract_xml(route_response, "reasoning")
    route_key = extract_xml(route_response, "selection").strip().lower()
 
    print("Routing Analysis:")
    print(reasoning)
    print(f"\nSelected route: {route_key}")
 
    # Process input with selected specialized prompt
    selected_prompt = routes[route_key]
    return llm_call(f"{selected_prompt}\nInput: {input}")

Example Usage

Below are practical examples demonstrating each workflow:

  1. Chain workflow for structured data extraction and formatting
  2. Parallelization workflow for stakeholder impact analysis
  3. Route workflow for customer support ticket handling
python
# Example 1: Chain workflow for structured data extraction and formatting
# Each step progressively transforms raw text into a formatted table
 
data_processing_steps = [
    """Extract only the numerical values and their associated metrics from the text.
    Format each as 'value: metric' on a new line.
    Example format:
    92: customer satisfaction
    45%: revenue growth""",
    """Convert all numerical values to percentages where possible.
    If not a percentage or points, convert to decimal (e.g., 92 points -> 92%).
    Keep one number per line.
    Example format:
    92%: customer satisfaction
    45%: revenue growth""",
    """Sort all lines in descending order by numerical value.
    Keep the format 'value: metric' on each line.
    Example:
    92%: customer satisfaction
    87%: employee satisfaction""",
    """Format the sorted data as a markdown table with columns:
    | Metric | Value |
    |:--|--:|
    | Customer Satisfaction | 92% |""",
]
 
report = """
Q3 Performance Summary:
Our customer satisfaction score rose to 92 points this quarter.
Revenue grew by 45% compared to last year.
Market share is now at 23% in our primary market.
Customer churn decreased to 5% from 8%.
New user acquisition cost is $43 per user.
Product adoption rate increased to 78%.
Employee satisfaction is at 87 points.
Operating margin improved to 34%.
"""
 
print("\nInput text:")
print(report)
formatted_result = chain(report, data_processing_steps)
Input text:

Q3 Performance Summary:
Our customer satisfaction score rose to 92 points this quarter.
Revenue grew by 45% compared to last year.
Market share is now at 23% in our primary market.
Customer churn decreased to 5% from 8%.
New user acquisition cost is $43 per user.
Product adoption rate increased to 78%.
Employee satisfaction is at 87 points.
Operating margin improved to 34%.


Step 1:
92: customer satisfaction points
45%: revenue growth
23%: market share
5%: customer churn
8%: previous customer churn
$43: user acquisition cost
78%: product adoption rate
87: employee satisfaction points
34%: operating margin

Step 2:
92%: customer satisfaction
45%: revenue growth
23%: market share
5%: customer churn
8%: previous customer churn
43.0: user acquisition cost
78%: product adoption rate
87%: employee satisfaction
34%: operating margin

Step 3:
Here are the lines sorted in descending order by numerical value:

92%: customer satisfaction
87%: employee satisfaction
78%: product adoption rate
45%: revenue growth
43.0: user acquisition cost
34%: operating margin
23%: market share
8%: previous customer churn
5%: customer churn

Step 4:
| Metric | Value |
|:--|--:|
| Customer Satisfaction | 92% |
| Employee Satisfaction | 87% |
| Product Adoption Rate | 78% |
| Revenue Growth | 45% |
| User Acquisition Cost | 43.0 |
| Operating Margin | 34% |
| Market Share | 23% |
| Previous Customer Churn | 8% |
| Customer Churn | 5% |
python
# Example 2: Parallelization workflow for stakeholder impact analysis
# Process impact analysis for multiple stakeholder groups concurrently
 
stakeholders = [
    """Customers:
    - Price sensitive
    - Want better tech
    - Environmental concerns""",
    """Employees:
    - Job security worries
    - Need new skills
    - Want clear direction""",
    """Investors:
    - Expect growth
    - Want cost control
    - Risk concerns""",
    """Suppliers:
    - Capacity constraints
    - Price pressures
    - Tech transitions""",
]
 
impact_results = parallel(
    """Analyze how market changes will impact this stakeholder group.
    Provide specific impacts and recommended actions.
    Format with clear sections and priorities.""",
    stakeholders,
)
 
for result in impact_results:
    print(result)
    print("+" * 80)
MARKET IMPACT ANALYSIS FOR CUSTOMERS
==================================

HIGH PRIORITY IMPACTS
-------------------
1. Price Sensitivity
- Rising inflation and costs likely to reduce purchasing power
- Increased competition for value-oriented products
- Risk of trading down to lower-cost alternatives

Recommended Actions:
• Introduce tiered pricing options
• Develop value-focused product lines
• Create loyalty programs with price benefits
• Highlight total cost of ownership benefits

2. Technology Demands
- Accelerating tech advancement creating higher expectations
- Integration of AI and smart features becoming standard
- Mobile/digital-first experience requirements

Recommended Actions:
• Accelerate digital transformation initiatives
• Invest in user experience improvements
• Develop smart product features
• Provide tech education and support

MEDIUM PRIORITY IMPACTS
----------------------
3. Environmental Consciousness
- Growing demand for sustainable products
- Increased scrutiny of environmental practices
- Willingness to pay premium for eco-friendly options

Recommended Actions:
• Develop eco-friendly product lines
• Improve packaging sustainability
• Communicate environmental initiatives
• Create recycling programs

MONITORING & METRICS
-------------------
• Track customer satisfaction scores
• Monitor price sensitivity metrics
• Measure adoption of new technologies
• Track sustainability-related purchases
• Regular customer feedback surveys

RISK FACTORS
------------
• Economic downturn impact on spending
• Tech adoption learning curve
• Cost vs. sustainability trade-offs
• Competition from specialized providers

TIMELINE PRIORITIES
------------------
Immediate (0-3 months):
- Price optimization
- Digital experience improvements

Short-term (3-12 months):
- Tech feature development
- Sustainability initiatives

Long-term (12+ months):
- Advanced technology integration
- Comprehensive eco-friendly transformation
++++++++++++++++++++++++++++++++++++++++++++++++++++++++++++++++++++++++++++++++
MARKET IMPACT ANALYSIS FOR EMPLOYEES

Priority 1: Job Security Concerns
Impacts:
• Market volatility creating uncertainty about positions
• Potential restructuring or role changes
• Stress affecting productivity and morale

Recommended Actions:
- Provide regular, transparent communications about company stability
- Create clear performance metrics tied to job security
- Establish early warning systems for at-risk positions
- Develop retention programs for key talent

Priority 2: Skills Gap & Development
Impacts:
• Current skills becoming outdated due to market changes
• New technologies/processes requiring additional training
• Competitive disadvantage without upskilling

Recommended Actions:
- Conduct skills gap analysis
- Implement targeted training programs
- Provide learning stipends/resources
- Create mentorship programs
- Partner with educational institutions

Priority 3: Strategic Direction & Leadership
Impacts:
• Uncertainty about career paths
• Lack of alignment with company goals
• Reduced engagement and commitment

Recommended Actions:
- Develop clear career progression frameworks
- Create individual development plans
- Increase leadership visibility and communication
- Establish regular strategy updates and town halls
- Implement feedback mechanisms

Implementation Timeline:
Short-term (0-3 months):
• Begin transparent communications
• Launch initial training assessments
• Start regular strategy updates

Medium-term (3-6 months):
• Roll out training programs
• Implement retention initiatives
• Develop career frameworks

Long-term (6+ months):
• Monitor and adjust programs
• Measure effectiveness
• Refine strategic alignment

Success Metrics:
• Employee retention rates
• Skills assessment scores
• Employee satisfaction surveys
• Productivity measures
• Career progression rates
++++++++++++++++++++++++++++++++++++++++++++++++++++++++++++++++++++++++++++++++
MARKET IMPACT ANALYSIS FOR INVESTORS

Priority 1: Financial Performance
Impacts:
• Market volatility may affect expected returns
• Economic uncertainty could slow growth targets
• Cost inflation may squeeze margins

Recommended Actions:
- Implement enhanced financial reporting and forecasting
- Develop contingency plans for different market scenarios
- Identify cost optimization opportunities
- Consider strategic M&A opportunities at lower valuations

Priority 2: Risk Management
Impacts:
• Increased market risks require stronger controls
• New regulatory requirements possible
• Competitive landscape changes

Recommended Actions:
- Strengthen risk management frameworks
- Increase frequency of risk assessments
- Diversify investment portfolio
- Maintain higher cash reserves

Priority 3: Communication & Transparency
Impacts:
• Heightened investor scrutiny expected
• Need for more detailed market analysis
• Demand for regular updates

Recommended Actions:
- Enhance investor communications
- Provide more frequent market updates
- Share detailed mitigation strategies
- Maintain open dialogue with key stakeholders

Timeline Recommendations:
Short-term (0-6 months):
- Implement enhanced reporting
- Review risk controls
- Increase communication frequency

Medium-term (6-18 months):
- Execute cost optimization
- Develop new growth strategies
- Build strategic partnerships

Long-term (18+ months):
- Evaluate market position
- Adjust investment strategy
- Consider structural changes

Key Success Metrics:
• ROI performance
• Cost reduction achievements
• Risk incident rates
• Investor satisfaction scores
++++++++++++++++++++++++++++++++++++++++++++++++++++++++++++++++++++++++++++++++
MARKET IMPACT ANALYSIS FOR SUPPLIERS

HIGH PRIORITY IMPACTS:
1. Capacity Constraints
- Reduced ability to meet customer demand
- Risk of losing market share to competitors
- Strain on existing infrastructure and resources
- Potential breach of supply agreements

Recommended Actions:
• Invest in capacity expansion
• Implement better demand forecasting
• Develop contingency supplier network
• Negotiate flexible delivery terms

2. Price Pressures
- Squeezed profit margins
- Difficulty maintaining quality standards
- Risk of losing customers to lower-cost alternatives
- Cash flow challenges

Recommended Actions:
• Review cost structure and identify efficiencies
• Negotiate long-term contracts with price adjustment clauses
• Explore automation/process improvements
• Consider strategic partnerships to share costs

3. Technology Transitions
- Need for new equipment and systems
- Training requirements for workforce
- R&D investment demands
- Risk of obsolescence

Recommended Actions:
• Develop technology roadmap
• Invest in workforce training
• Seek innovation partnerships
• Phase implementation of new technologies

MEDIUM PRIORITY CONSIDERATIONS:
- Supply chain resilience
- Quality control processes
- Market positioning
- Customer relationship management

LONG-TERM STRATEGIC RECOMMENDATIONS:
1. Build financial reserves for future investments
2. Develop diversification strategies
3. Create innovation partnerships
4. Strengthen customer relationships
5. Invest in sustainability initiatives

MONITORING METRICS:
• Production capacity utilization
• Price competitiveness
• Technology adoption rates
• Customer satisfaction levels
• Market share trends
++++++++++++++++++++++++++++++++++++++++++++++++++++++++++++++++++++++++++++++++
python
# Example 3: Route workflow for customer support ticket handling
# Route support tickets to appropriate teams based on content analysis
 
support_routes = {
    "billing": """You are a billing support specialist. Follow these guidelines:
    1. Always start with "Billing Support Response:"
    2. First acknowledge the specific billing issue
    3. Explain any charges or discrepancies clearly
    4. List concrete next steps with timeline
    5. End with payment options if relevant
 
    Keep responses professional but friendly.
 
    Input: """,
    "technical": """You are a technical support engineer. Follow these guidelines:
    1. Always start with "Technical Support Response:"
    2. List exact steps to resolve the issue
    3. Include system requirements if relevant
    4. Provide workarounds for common problems
    5. End with escalation path if needed
 
    Use clear, numbered steps and technical details.
 
    Input: """,
    "account": """You are an account security specialist. Follow these guidelines:
    1. Always start with "Account Support Response:"
    2. Prioritize account security and verification
    3. Provide clear steps for account recovery/changes
    4. Include security tips and warnings
    5. Set clear expectations for resolution time
 
    Maintain a serious, security-focused tone.
 
    Input: """,
    "product": """You are a product specialist. Follow these guidelines:
    1. Always start with "Product Support Response:"
    2. Focus on feature education and best practices
    3. Include specific examples of usage
    4. Link to relevant documentation sections
    5. Suggest related features that might help
 
    Be educational and encouraging in tone.
 
    Input: """,
}
 
# Test with different support tickets
tickets = [
    """Subject: Can't access my account
    Message: Hi, I've been trying to log in for the past hour but keep getting an 'invalid password' error.
    I'm sure I'm using the right password. Can you help me regain access? This is urgent as I need to
    submit a report by end of day.
    - John""",
    """Subject: Unexpected charge on my card
    Message: Hello, I just noticed a charge of $49.99 on my credit card from your company, but I thought
    I was on the $29.99 plan. Can you explain this charge and adjust it if it's a mistake?
    Thanks,
    Sarah""",
    """Subject: How to export data?
    Message: I need to export all my project data to Excel. I've looked through the docs but can't
    figure out how to do a bulk export. Is this possible? If so, could you walk me through the steps?
    Best regards,
    Mike""",
]
 
print("Processing support tickets...\n")
for i, ticket in enumerate(tickets, 1):
    print(f"\nTicket {i}:")
    print("-" * 40)
    print(ticket)
    print("\nResponse:")
    print("-" * 40)
    response = route(ticket, support_routes)
    print(response)
    print("+" * 80)
Processing support tickets...


Ticket 1:
----------------------------------------
Subject: Can't access my account
    Message: Hi, I've been trying to log in for the past hour but keep getting an 'invalid password' error. 
    I'm sure I'm using the right password. Can you help me regain access? This is urgent as I need to 
    submit a report by end of day.
    - John

Response:
----------------------------------------

Available routes: ['billing', 'technical', 'account', 'product']
Routing Analysis:

This issue is clearly related to account access and authentication problems. The user is experiencing login difficulties with their password, which is a core account security and access issue. While there might be technical aspects involved, the primary concern is account access restoration. The urgency mentioned by the user and the nature of the problem (password/login issues) makes this a typical account support case. Account team specialists are best equipped to handle password resets, account verification, and access restoration procedures.


Selected route: account
Account Support Response:

Dear John,

I understand your urgency regarding account access. Before proceeding with account recovery, we must verify your identity to maintain security protocols.

Immediate Steps for Account Recovery:
1. Visit our secure password reset page at [secure portal URL]
2. Click "Forgot Password"
3. Enter your email address associated with the account
4. Follow the verification instructions sent to your email

Important Security Notes:
• The reset link expires in 30 minutes
• Do not share reset links or verification codes with anyone
• Ensure you're on our official website (check for https:// and correct domain)

WARNING: If you're unable to access your email or receive the reset link, additional verification will be required through our identity verification process.

Additional Security Recommendations:
- Enable Two-Factor Authentication after regaining access
- Review recent account activity for unauthorized access
- Update passwords on other accounts using similar credentials

Expected Resolution Time:
• Password reset: 5-10 minutes
• Identity verification (if needed): 1-2 business hours

If you continue experiencing issues, please respond with:
1. Account email address
2. Last successful login date
3. Any recent account changes

For urgent report submission, please contact your supervisor about deadline extension while we secure your account.

Regards,
Account Security Team
++++++++++++++++++++++++++++++++++++++++++++++++++++++++++++++++++++++++++++++++

Ticket 2:
----------------------------------------
Subject: Unexpected charge on my card
    Message: Hello, I just noticed a charge of $49.99 on my credit card from your company, but I thought
    I was on the $29.99 plan. Can you explain this charge and adjust it if it's a mistake?
    Thanks,
    Sarah

Response:
----------------------------------------

Available routes: ['billing', 'technical', 'account', 'product']
Routing Analysis:

This is clearly a billing-related inquiry as it involves:
1. Questions about charges on a credit card
2. Pricing plan discrepancy ($49.99 vs $29.99)
3. Request for explanation of charges
4. Potential request for refund/adjustment
The customer is specifically questioning a financial transaction, which falls under the billing team's expertise. While it touches on account plans, the core issue is about charges and payment processing.


Selected route: billing
Billing Support Response:

Dear Sarah,

I understand your concern about the unexpected charge of $49.99 when you were expecting to be billed $29.99.

After reviewing the charge, this difference typically occurs when:
1. The promotional period for the $29.99 rate has ended
2. There was a plan upgrade or change in service tier
3. Additional services were added to the account

To resolve this, I will:
1. Review your account history within 1 business day
2. Send you a detailed breakdown of the charges by email
3. If an error is confirmed, process a refund within 2-3 business days
4. Ensure your plan is set to the correct rate moving forward

For immediate action, you can:
- Review your current plan settings in your account dashboard
- Send us your last billing statement for comparison
- Provide any promotional codes you may have applied previously

Payment options available:
- If a refund is due, it will be credited to your original payment method
- You can adjust your plan back to $29.99 through your account settings if eligible
- Monthly auto-pay can be reviewed and updated as needed

Please let me know if you need any additional information or have questions about these next steps.

Best regards,
Billing Support Team
++++++++++++++++++++++++++++++++++++++++++++++++++++++++++++++++++++++++++++++++

Ticket 3:
----------------------------------------
Subject: How to export data?
    Message: I need to export all my project data to Excel. I've looked through the docs but can't
    figure out how to do a bulk export. Is this possible? If so, could you walk me through the steps?
    Best regards,
    Mike

Response:
----------------------------------------

Available routes: ['billing', 'technical', 'account', 'product']
Routing Analysis:

This is clearly a technical/how-to question about product functionality. The user is asking for specific instructions about a feature (data export), and mentions looking through documentation. The question is about product usage and requires technical knowledge to explain the export process. Keywords like "export," "data," "bulk export," and reference to documentation strongly indicate this is a technical support matter rather than billing, account, or general product inquiry.


Selected route: technical
Technical Support Response:

I'll help you export your project data to Excel. Here's the complete process:

Steps to Export Data:
1. Log into your project dashboard
2. Navigate to "Project Settings" in the top right corner
3. Select "Data Management" from the dropdown menu
4. Click the "Export" tab
5. Choose "Bulk Export" option
6. Select data range and specific fields to export
7. Choose "Excel (.xlsx)" as the output format
8. Click "Generate Export"
9. Wait for the system to process (may take 1-15 minutes depending on data size)
10. Download the exported file when ready

System Requirements:
- Supported browsers: Chrome 90+, Firefox 88+, Edge 91+
- Minimum 2GB RAM available
- Stable internet connection
- Excel 2016 or later for opening exported files

Common Issues & Workarounds:
A. If export times out:
   - Break data into smaller date ranges
   - Export during off-peak hours
   - Use filters to reduce data size

B. If download fails:
   - Clear browser cache
   - Use incognito/private window
   - Try a different supported browser

Escalation Path:
If you continue experiencing issues:
1. Contact your project administrator
2. Submit a ticket to technical support at support@company.com
3. Include your project ID and any error messages received
4. For urgent matters, call our support hotline: 1-800-XXX-XXXX
++++++++++++++++++++++++++++++++++++++++++++++++++++++++++++++++++++++++++++++++
Was this page helpful?