Cookbook
Agent Patterns
Evals
View on GitHub

Evaluator optimizer

Workflow pattern using one LLM for generation and another for evaluation feedback loop.

Anthropic
Anthropic
@Anthropic
Published on December 19, 2024
Was this page helpful?

Evaluator-Optimizer Workflow

In this workflow, one LLM call generates a response while another provides evaluation and feedback in a loop.

When to use this workflow

This workflow is particularly effective when we have:

  • Clear evaluation criteria
  • Value from iterative refinement

The two signs of good fit are:

  • LLM responses can be demonstrably improved when feedback is provided
  • The LLM can provide meaningful feedback itself
python
from util import extract_xml, llm_call
 
 
def generate(prompt: str, task: str, context: str = "") -> tuple[str, str]:
    """Generate and improve a solution based on feedback."""
    full_prompt = f"{prompt}\n{context}\nTask: {task}" if context else f"{prompt}\nTask: {task}"
    response = llm_call(full_prompt)
    thoughts = extract_xml(response, "thoughts")
    result = extract_xml(response, "response")
 
    print("\n=== GENERATION START ===")
    print(f"Thoughts:\n{thoughts}\n")
    print(f"Generated:\n{result}")
    print("=== GENERATION END ===\n")
 
    return thoughts, result
 
 
def evaluate(prompt: str, content: str, task: str) -> tuple[str, str]:
    """Evaluate if a solution meets requirements."""
    full_prompt = f"{prompt}\nOriginal task: {task}\nContent to evaluate: {content}"
    response = llm_call(full_prompt)
    evaluation = extract_xml(response, "evaluation")
    feedback = extract_xml(response, "feedback")
 
    print("=== EVALUATION START ===")
    print(f"Status: {evaluation}")
    print(f"Feedback: {feedback}")
    print("=== EVALUATION END ===\n")
 
    return evaluation, feedback
 
 
def loop(task: str, evaluator_prompt: str, generator_prompt: str) -> tuple[str, list[dict]]:
    """Keep generating and evaluating until requirements are met."""
    memory = []
    chain_of_thought = []
 
    thoughts, result = generate(generator_prompt, task)
    memory.append(result)
    chain_of_thought.append({"thoughts": thoughts, "result": result})
 
    while True:
        evaluation, feedback = evaluate(evaluator_prompt, result, task)
        if evaluation == "PASS":
            return result, chain_of_thought
 
        context = "\n".join(
            ["Previous attempts:", *[f"- {m}" for m in memory], f"\nFeedback: {feedback}"]
        )
 
        thoughts, result = generate(generator_prompt, task, context)
        memory.append(result)
        chain_of_thought.append({"thoughts": thoughts, "result": result})

Example Use Case: Iterative coding loop

python
evaluator_prompt = """
Evaluate this following code implementation for:
1. code correctness
2. time complexity
3. style and best practices
 
You should be evaluating only and not attemping to solve the task.
Only output "PASS" if all criteria are met and you have no further suggestions for improvements.
Output your evaluation concisely in the following format.
 
<evaluation>PASS, NEEDS_IMPROVEMENT, or FAIL</evaluation>
<feedback>
What needs improvement and why.
</feedback>
"""
 
generator_prompt = """
Your goal is to complete the task based on <user input>. If there are feedback
from your previous generations, you should reflect on them to improve your solution
 
Output your answer concisely in the following format:
 
<thoughts>
[Your understanding of the task and feedback and how you plan to improve]
</thoughts>
 
<response>
[Your code implementation here]
</response>
"""
 
task = """
<user input>
Implement a Stack with:
1. push(x)
2. pop()
3. getMin()
All operations should be O(1).
</user input>
"""
 
loop(task, evaluator_prompt, generator_prompt)
=== GENERATION START ===
Thoughts:

The task requires implementing a Stack with constant time operations including finding minimum. 
To achieve O(1) for getMin(), we need to maintain a second stack that keeps track of minimums.
Each time we push, if the value is smaller than current min, we add it to minStack.
When we pop, if the popped value equals current min, we also pop from minStack.


Generated:

```python
class MinStack:
    def __init__(self):
        self.stack = []
        self.minStack = []
        
    def push(self, x: int) -> None:
        self.stack.append(x)
        if not self.minStack or x <= self.minStack[-1]:
            self.minStack.append(x)
            
    def pop(self) -> None:
        if not self.stack:
            return
        if self.stack[-1] == self.minStack[-1]:
            self.minStack.pop()
        self.stack.pop()
        
    def getMin(self) -> int:
        if not self.minStack:
            return None
        return self.minStack[-1]
```

=== GENERATION END ===

=== EVALUATION START ===
Status: NEEDS_IMPROVEMENT
Feedback: 
While the implementation is generally correct and achieves O(1) time complexity for all operations, there are several areas for improvement:

1. Error Handling:
- pop() should raise an exception when stack is empty rather than silently returning
- getMin() should raise an exception when stack is empty rather than returning None
- These behaviors should be consistent with standard stack implementations

2. Type Hints:
- Return type hint for pop() should be None or void
- Missing type hints for class variables stack and minStack

3. Documentation:
- Missing docstrings for class and methods
- Missing parameter descriptions

4. Edge Cases:
- No explicit handling of invalid input types for push()

The core algorithm is correct and efficient, but the implementation could be more robust and better documented for production use.

=== EVALUATION END ===


=== GENERATION START ===
Thoughts:

Based on the feedback, I'll improve the implementation by:
1. Adding proper error handling with exceptions
2. Including type hints and docstrings
3. Adding input validation
4. Maintaining O(1) time complexity for all operations


Generated:

```python
from typing import List

class MinStack:
    """A stack that supports push, pop, and getting minimum element in O(1) time."""
    
    def __init__(self):
        """Initialize empty stack with two internal lists."""
        self.stack: List[int] = []
        self.minStack: List[int] = []
        
    def push(self, x: int) -> None:
        """
        Push element onto stack and update minimum stack.
        
        Args:
            x: Integer to push onto stack
            
        Raises:
            TypeError: If x is not an integer
        """
        if not isinstance(x, int):
            raise TypeError("Input must be an integer")
            
        self.stack.append(x)
        if not self.minStack or x <= self.minStack[-1]:
            self.minStack.append(x)
            
    def pop(self) -> None:
        """
        Remove and return top element from stack.
        
        Raises:
            IndexError: If stack is empty
        """
        if not self.stack:
            raise IndexError("Cannot pop from empty stack")
            
        if self.stack[-1] == self.minStack[-1]:
            self.minStack.pop()
        self.stack.pop()
        
    def getMin(self) -> int:
        """
        Get minimum element in stack.
        
        Returns:
            int: Minimum element in stack
            
        Raises:
            IndexError: If stack is empty
        """
        if not self.minStack:
            raise IndexError("Cannot get minimum from empty stack")
        return self.minStack[-1]
```

=== GENERATION END ===
Was this page helpful?