Claude Cookbook

Orchestrator workers

Central LLM dynamically delegates tasks to worker LLMs and synthesizes their combined results.

Anthropic
Anthropic
@Anthropic
Published on December 19, 2024
Was this page helpful?

Orchestrator-Workers Workflow

Introduction

Have you ever needed multiple perspectives on the same task, but couldn't predict in advance which perspectives would be most valuable? The orchestrator-workers pattern solves this by having a central LLM analyze each unique task and dynamically determine the best subtasks to delegate to specialized worker LLMs.

Traditional approaches either require manual prompting multiple times or use hardcoded parallelization that generates the same variations regardless of context.

With this approach, an orchestrator LLM analyzes the task, determines which variations would be most valuable for this specific case, then delegates to worker LLMs that generate each variation.

What You'll Build

A system that takes a product description request and:

  1. Analyzes what types of marketing copy would be valuable
  2. Dynamically generates specialized task descriptions for workers
  3. Produces multiple content variations optimized for different audiences
  4. Returns coordinated results from all workers

Prerequisites

  • Python 3.9 or higher
  • Anthropic API key set as environment variable: export ANTHROPIC_API_KEY='your-key'
  • Basic understanding of prompt engineering
  • Familiarity with Python classes and type hints

When to use this workflow

This workflow is well-suited for complex tasks where you can't predict the subtasks needed in advance. The key difference from simple parallelization is its flexibility—subtasks aren't pre-defined, but determined by the orchestrator based on the specific input.

Use this pattern when:

  • Tasks require multiple distinct approaches or perspectives
  • The optimal subtasks depend on the specific input
  • You need to compare different strategies or styles

Don't use this pattern when:

  • You have simple, single-output tasks (unnecessary complexity)
  • Latency is critical (multiple LLM calls add overhead)
  • Subtasks are predictable and can be pre-defined (use simpler parallelization)

How It Works

The orchestrator-workers pattern operates in two phases:

  1. Analysis & Planning Phase: The orchestrator LLM receives the task and context, analyzes what approaches would be valuable, and generates structured subtask descriptions in XML format.

  2. Execution Phase: Each worker LLM receives:

    • The original task for context
    • Its specific subtask type and description
    • Any additional context provided

The orchestrator decides at runtime what subtasks to create, making this more adaptive than pre-defined parallel workflows.

Setup

Installation

pip install anthropic

Helper Functions

This example uses helper functions from util.py for making LLM calls and parsing XML responses:

  • llm_call(prompt, system_prompt="", model="claude-sonnet-5-5"): Sends a prompt to Claude and returns the text response
  • extract_xml(text, tag): Extracts content from XML tags using regex

These utilities handle API authentication (reading ANTHROPIC_API_KEY from environment) and provide a simple interface for the orchestrator-workers pattern. You can view the complete implementation in util.py.

Implementation

The FlexibleOrchestrator class coordinates the two-phase workflow:

Key design decisions:

  • Prompts are templates that accept runtime variables (task, context) for flexibility
  • XML is used for structured output parsing (reliable and language-model-friendly format)
  • Workers receive both the original task AND their specific instructions for better context
  • Error handling validates that workers return non-empty responses

The implementation includes:

  • parse_tasks(): Parses the orchestrator's XML output into structured task dictionaries
  • FlexibleOrchestrator.process(): Main coordination logic that calls orchestrator, then workers
  • Response validation to catch and handle empty worker outputs
from util import extract_xml, llm_call
# Model configuration
MODEL = "claude-sonnet-5-5" # Fast, capable model for both orchestrator and workers
def parse_tasks(tasks_xml: str) -> list[dict]:
"""Parse XML tasks into a list of task dictionaries."""
tasks = []
current_task = {}
for line in tasks_xml.split("\n"):
line = line.strip()
if not line:
continue
if line.startswith("<task>"):
current_task = {}
elif line.startswith("<type>"):
current_task["type"] = line[6:-7].strip()
elif line.startswith("<description>"):
current_task["description"] = line[12:-13].strip()
elif line.startswith("</task>"):
if "description" in current_task:
if "type" not in current_task:
current_task["type"] = "default"
tasks.append(current_task)
return tasks
class FlexibleOrchestrator:
"""Break down tasks and run them in parallel using worker LLMs."""
def __init__(
self,
orchestrator_prompt: str,
worker_prompt: str,
model: str = MODEL,
):
"""Initialize with prompt templates and model selection."""
self.orchestrator_prompt = orchestrator_prompt
self.worker_prompt = worker_prompt
self.model = model
def _format_prompt(self, template: str, **kwargs) -> str:
"""Format a prompt template with variables."""
try:
return template.format(**kwargs)
except KeyError as e:
raise ValueError(f"Missing required prompt variable: {e}") from e
def process(self, task: str, context: dict | None = None) -> dict:
"""Process task by breaking it down and running subtasks in parallel."""
context = context or {}
# Step 1: Get orchestrator response
orchestrator_input = self._format_prompt(self.orchestrator_prompt, task=task, **context)
orchestrator_response = llm_call(orchestrator_input, model=self.model)
# Parse orchestrator response
analysis = extract_xml(orchestrator_response, "analysis")
tasks_xml = extract_xml(orchestrator_response, "tasks")
tasks = parse_tasks(tasks_xml)
print("\n" + "=" * 80)
print("ORCHESTRATOR ANALYSIS")
print("=" * 80)
print(f"\n{analysis}\n")
print("\n" + "=" * 80)
print(f"IDENTIFIED {len(tasks)} APPROACHES")
print("=" * 80)
for i, task_info in enumerate(tasks, 1):
print(f"\n{i}. {task_info['type'].upper()}")
print(f" {task_info['description']}")
print("\n" + "=" * 80)
print("GENERATING CONTENT")
print("=" * 80 + "\n")
# Step 2: Process each task
worker_results = []
for i, task_info in enumerate(tasks, 1):
print(f"[{i}/{len(tasks)}] Processing: {task_info['type']}...")
worker_input = self._format_prompt(
self.worker_prompt,
original_task=task,
task_type=task_info["type"],
task_description=task_info["description"],
**context,
)
worker_response = llm_call(worker_input, model=self.model)
worker_content = extract_xml(worker_response, "response")
# Validate worker response - handle empty outputs
if not worker_content or not worker_content.strip():
print(f"⚠️ Warning: Worker '{task_info['type']}' returned no content")
worker_content = f"[Error: Worker '{task_info['type']}' failed to generate content]"
worker_results.append(
{
"type": task_info["type"],
"description": task_info["description"],
"result": worker_content,
}
)
# Display results
print("\n" + "=" * 80)
print("RESULTS")
print("=" * 80)
for i, result in enumerate(worker_results, 1):
print(f"\n{'-' * 80}")
print(f"Approach {i}: {result['type'].upper()}")
print(f"{'-' * 80}")
print(f"\n{result['result']}\n")
return {
"analysis": analysis,
"worker_results": worker_results,
}

Example Use Case: Marketing Variation Generation

Now let's see the orchestrator-workers pattern in action with a practical example: generating multiple styles of marketing copy for a product.

Why this example demonstrates the pattern well:

  • Different products benefit from different marketing angles
  • The "best" variations depend on the specific product features and target audience
  • The orchestrator can adapt its strategy based on the input rather than using a fixed template

Prompt design notes:

  • The orchestrator prompt asks for 2-3 approaches and provides XML structure guidance
  • The worker prompt gives workers full context (original task, their style, and guidelines)
  • Both prompts use clear XML formatting to ensure reliable parsing
ORCHESTRATOR_PROMPT = """
Analyze this task and break it down into 2-3 distinct approaches:
Task: {task}
Return your response in this format:
<analysis>
Explain your understanding of the task and which variations would be valuable.
Focus on how each approach serves different aspects of the task.
</analysis>
<tasks>
<task>
<type>formal</type>
<description>Write a precise, technical version that emphasizes specifications</description>
</task>
<task>
<type>conversational</type>
<description>Write an engaging, friendly version that connects with readers</description>
</task>
</tasks>
"""
WORKER_PROMPT = """
Generate content based on:
Task: {original_task}
Style: {task_type}
Guidelines: {task_description}
Return your response in this format:
<response>
Your content here, maintaining the specified style and fully addressing requirements.
</response>
"""
orchestrator = FlexibleOrchestrator(
orchestrator_prompt=ORCHESTRATOR_PROMPT,
worker_prompt=WORKER_PROMPT,
)
results = orchestrator.process(
task="Write a product description for a new eco-friendly water bottle",
context={
"target_audience": "environmentally conscious millennials",
"key_features": ["plastic-free", "insulated", "lifetime warranty"],
},
)
================================================================================
ORCHESTRATOR ANALYSIS
================================================================================


This task requires creating marketing copy for an eco-friendly water bottle. The core challenge is balancing product information with persuasive messaging while highlighting the environmental benefits. Different approaches would serve distinct marketing channels and audience segments:

1. A **feature-focused technical approach** would appeal to detail-oriented consumers who make purchasing decisions based on specifications, materials, and measurable environmental impact. This serves e-commerce listings and comparison shopping.

2. A **lifestyle-oriented emotional approach** would connect with values-driven consumers through storytelling and aspirational messaging, emphasizing how the product fits into an eco-conscious lifestyle. This serves social media and brand-building content.

3. A **benefit-driven practical approach** would focus on solving everyday problems while weaving in sustainability advantages, appealing to mainstream consumers who want both functionality and environmental responsibility. This serves broad retail contexts.

Each approach addresses the "eco-friendly" aspect differently—through data, values, or practical advantages—making them valuable for different marketing contexts.



================================================================================
IDENTIFIED 3 APPROACHES
================================================================================

1. TECHNICAL-SPECIFICATIONS
   >Write a detailed, feature-focused description emphasizing materials, construction, environmental certifications, and measurable sustainability metrics (recyclability percentages, carbon footprint reduction, etc.)<

2. LIFESTYLE-EMOTIONAL
   >Write an inspirational, story-driven description that connects the product to environmental values, personal identity, and the broader movement toward sustainable living<

3. BENEFIT-PRACTICAL
   >Write a problem-solution focused description highlighting everyday usability benefits (temperature retention, durability, convenience) while naturally integrating eco-friendly advantages<

================================================================================
GENERATING CONTENT
================================================================================

[1/3] Processing: technical-specifications...
[2/3] Processing: lifestyle-emotional...
[3/3] Processing: benefit-practical...

================================================================================
RESULTS
================================================================================

--------------------------------------------------------------------------------
Approach 1: TECHNICAL-SPECIFICATIONS
--------------------------------------------------------------------------------


# EcoFlow Pro™ Insulated Water Bottle - Technical Specifications

## Product Overview
Model: EF-750-INS | Capacity: 750ml (25.4 fl oz) | Weight: 285g ±5g

## Material Composition & Construction

### Primary Body
- **Material**: 18/8 (304) food-grade stainless steel
- **Wall Thickness**: 0.6mm inner wall, 0.5mm outer wall
- **Surface Treatment**: Powder-coated finish using water-based, VOC-free coating
- **BPA/BPS/Phthalate Status**: Certified free of all endocrine-disrupting compounds

### Insulation System
- **Technology**: Double-wall vacuum insulation with copper lining
- **Vacuum Pressure**: <0.001 Pa
- **Thermal Performance**: 
  - Cold retention: 24 hours (maintains <10°C)
  - Hot retention: 12 hours (maintains >65°C)
- **Condensation**: Zero external condensation at all temperatures

### Cap & Seal Assembly
- **Cap Material**: 100% post-consumer recycled polypropylene (rPP)
- **Seal Gasket**: Medical-grade silicone (FDA 21 CFR 177.2600 compliant)
- **Thread Design**: 3.5-turn precision threading for leak-proof seal (tested to 50 PSI)

## Environmental Certifications & Standards

- **ISO 14001**: Environmental Management System certified manufacturing facility
- **Cradle to Cradle Certified®**: Silver level
- **Carbon Neutral Certified**: Through verified offset programs (Climate Neutral Certified)
- **NSF/ANSI 61**: Drinking water system components certification
- **REACH Compliant**: European chemical safety regulation adherent

## Sustainability Metrics

### Carbon Footprint
- **Manufacturing Emissions**: 2.8 kg CO₂e per unit (68% reduction vs. industry average of 8.7 kg CO₂e)
- **Transportation Impact**: Optimized packaging reduces shipping emissions by 42%
- **Lifecycle Offset**: Replaces approximately 217 single-use plastic bottles annually (based on average daily consumption)
- **Net Carbon Savings**: 156 kg CO₂e per year of use vs. disposable bottle equivalent

### Recyclability & Circularity
- **End-of-Life Recyclability**: 95% by weight
- **Stainless Steel**: 100% infinitely recyclable without quality degradation
- **Plastic Components**: 89% recyclable (rPP cap and silicone gasket)
- **Disassembly Time**: <45 seconds for complete material separation
- **Take-Back Program**: Available for responsible recycling through manufacturer

### Resource Efficiency
- **Recycled Content**: 73% post-consumer recycled materials by weight
- **Water Usage in Production**: 4.2L per unit (industry average: 12.8L)
- **Energy Consumption**: 18.5 MJ per unit manufactured using 100% renewable energy
- **Packaging**: 100% recycled cardboard, soy-based inks, zero plastic components

## Durability & Longevity Specifications

- **Impact Resistance**: Survives 2-meter drop test onto concrete (maintains vacuum seal)
- **Corrosion Resistance**: 1,000+ hour salt spray test (ASTM B117)
- **Cycle Testing**: 10,000+ open/close cycles without seal degradation
- **Warranty Period**: Lifetime warranty against manufacturing defects
- **Expected Lifespan**: 15+ years under normal use conditions

## Physical Specifications

- **Dimensions**: Height: 265mm | Diameter: 73mm (body), 48mm (cap)
- **Mouth Opening**: 42mm wide-mouth design (ice cube compatible)
- **Base Diameter**: 68mm (fits standard cup holders)
- **Volume Markings**: Laser-etched ml/oz graduations (50ml increments)
- **Color Options**: 8 powder-coated finishes (all VOC-free)

## Compliance & Safety Testing

- **FDA Approved**: All food-contact materials
- **LFGB Certified**: German food safety standards
- **Proposition 65**: Compliant (no listed chemicals)
- **Lead Content**: <0.01 ppm (non-detectable)
- **Microplastic Shedding**: Zero detected in 90-day leaching study

## Performance Advantages

- **Single-Use Bottle Replacement Rate**: 1:217 annually
- **Cost Recovery Period**: 2.3 months (vs. purchasing disposable bottles)
- **Plastic Waste Prevention**: 1.89 kg per year per user
- **Water Quality Preservation**: No taste transfer, maintains pH neutrality (±0.1)

## Manufacturing & Supply Chain

- **Production Facility**: Solar-powered, zero-waste-to-landfill certified plant
- **Supply Chain Transparency**: Full material traceability via blockchain verification
- **Fair Trade Certified**: Ethical labor practices throughout supply chain
- **Local Sourcing**: 67% of materials sourced within 500km of manufacturing facility




--------------------------------------------------------------------------------
Approach 2: LIFESTYLE-EMOTIONAL
--------------------------------------------------------------------------------



**More Than Hydration. A Daily Ritual of Change.**

Every morning, you make a choice. Not just about what you drink, but about who you are and the world you're creating.

This isn't just a water bottle—it's your companion in a quiet revolution. Crafted from 100% recycled ocean-bound plastic, each bottle tells a story of transformation: waste that once threatened our seas, now reimagined as something beautiful, functional, and enduring in your hands.

Feel the smooth, cool surface against your palm. Notice its weight—substantial enough to remind you it's built to last decades, not days. This is the bottle that replaces hundreds of single-use plastics, the one that travels with you through morning commutes, mountain trails, and late-night creative sessions. It becomes part of your story, collecting scratches and memories like badges of honor.

But here's what really matters: You're not alone in this. You're joining millions who understand that sustainability isn't about perfection—it's about progress. Every refill is a small act of defiance against throwaway culture. Every sip connects you to a global community choosing differently, living intentionally, proving that our daily choices ripple outward in ways we can't always see but can always feel.

Your hydration. Your values. Your legacy.

Because the future isn't something that happens to us—it's something we carry with us, one conscious choice at a time.

**Welcome to the movement. Welcome home.**




--------------------------------------------------------------------------------
Approach 3: BENEFIT-PRACTICAL
--------------------------------------------------------------------------------


**Stay Hydrated All Day with the EcoFlow Bottle – Built for Your Active Life**

Tired of lukewarm coffee by mid-morning or water that tastes like plastic after a few months? The EcoFlow Bottle solves the everyday frustrations that come with typical water bottles while helping you make a positive environmental impact.

**Keeps Drinks at the Perfect Temperature**
Double-wall vacuum insulation maintains cold drinks icy for 24 hours and hot beverages steaming for 12 hours. Your morning coffee stays hot through your commute, and your water remains refreshingly cold during afternoon meetings or workouts.

**Built to Last Through Daily Wear and Tear**
Constructed from premium 18/8 stainless steel with a powder-coated finish, this bottle withstands drops, bumps, and the chaos of daily life. The leak-proof lid means you can toss it in your bag without worry—no more soggy papers or ruined electronics.

**Designed for Real Convenience**
The wide mouth opening fits ice cubes easily and makes cleaning simple (no hard-to-reach corners). It fits standard cup holders in your car, and the ergonomic design is comfortable to carry whether you're commuting, hiking, or running errands.

**Better for Your Wallet and the Planet**
By switching to a reusable bottle, you'll save hundreds of dollars annually on disposable bottles while eliminating plastic waste. The durable construction means you're buying one bottle that lasts for years, not replacing cheap alternatives every few months. Plus, you'll avoid the chemicals found in many plastic bottles, ensuring cleaner-tasting water every time.

**Your Reliable Hydration Companion**
The EcoFlow Bottle adapts to your lifestyle—whether you need hot tea for early mornings, cold water for the gym, or room-temperature drinks throughout the workday. It's the practical solution that makes staying hydrated effortless while naturally reducing your environmental footprint.

Summary

You've now implemented an orchestrator-workers pattern that dynamically adapts its task breakdown based on the specific input. This pattern generated multiple marketing copy variations—each tailored to different audiences and contexts—without requiring you to pre-define what those variations should be.

Key Takeaways

Pattern benefits:

  • Adaptability: The orchestrator determines the best approach for each unique input
  • Flexibility: Easy to apply to different domains by changing the prompts
  • Structured coordination: XML-based communication ensures reliable parsing
  • Error resilience: Validation catches and handles worker failures

When this pattern excels:

  • Content generation requiring multiple perspectives (marketing, documentation, creative writing)
  • Analysis tasks benefiting from different analytical lenses
  • Problem-solving where the decomposition strategy depends on the problem

Limitations & Considerations

Cost & Latency:

  • Requires N+1 LLM calls (1 orchestrator + N workers)
  • Sequential processing in this implementation (workers run one at a time)
  • For better performance, consider parallelizing worker calls with asyncio or thread pools

When NOT to use this pattern:

  • Simple tasks with single, clear outputs (the added complexity isn't justified)
  • Latency-critical applications (multiple API calls add overhead)
  • Tasks where subtasks are always the same (use pre-defined parallelization instead)

Failure modes to consider:

  • Orchestrator might not break down tasks optimally (prompt engineering is critical)
  • Workers may return empty or malformed responses (we handle this with validation)
  • XML parsing can fail if models don't follow format exactly (consider using JSON as an alternative)

Next Steps

Enhance this implementation:

  1. Add parallel worker execution using asyncio for better performance
  2. Implement retry logic for failed workers
  3. Add a synthesis phase where an LLM combines worker outputs
  4. Experiment with different orchestrator strategies (e.g., asking for more/fewer subtasks)

Adapt to your use case:

  • Modify the orchestrator prompt to guide task decomposition for your domain
  • Adjust worker prompts to provide domain-specific instructions
  • Add context parameters relevant to your application
  • Consider using Claude Opus for the orchestrator and Claude Haiku for workers to optimize cost vs. quality
Was this page helpful?