Claude Cookbook

Introduction to Claude Skills

Create documents, analyze data, automate workflows with Claude's Excel, PowerPoint, PDF skills.

Alex Notov
Alex Notov
@zealoushacker
Published on October 14, 2025
Was this page helpful?

Introduction to Claude Skills

Learn how to use Claude's Skills feature to create professional documents, analyze data, and automate business workflows with Excel, PowerPoint, and PDF generation.

See it in action: The Skills you'll learn about power Claude's file creation capabilities! Check out Claude Creates Files(opens in new tab) to see how these Skills enable Claude to create and edit documents directly in Claude.ai.

Table of Contents

  1. Setup & Installation
  2. Understanding Skills
  3. Discovering Available Skills
  4. Quick Start: Excel
  5. Quick Start: PowerPoint
  6. Quick Start: PDF
  7. Troubleshooting

1. Setup & Installation

Prerequisites

Before starting, make sure you have:

Environment Setup (First Time Only)

If you haven't set up your environment yet, follow these steps:

Step 1: Create Virtual Environment

# Navigate to the skills directory
cd /path/to/claude-cookbooks/skills
# Create virtual environment
python -m venv venv
# Activate it
source venv/bin/activate # On macOS/Linux
# OR
venv\Scripts\activate # On Windows

Step 2: Install Dependencies

# With venv activated, install requirements
pip install -r requirements.txt

Step 3: Select Kernel in VSCode/Jupyter

In VSCode:

  1. Open this notebook
  2. Click the kernel picker in the top-right (e.g., "Python 3.11.x")
  3. Select "Python Environments..."
  4. Choose the ./venv/bin/python interpreter

In Jupyter:

  1. From the Kernel menu → Change Kernel
  2. Select the kernel matching your venv

Step 4: Configure API Key

# Copy the example file
cp .env.example .env
# Edit .env and add your API key:
# ANTHROPIC_API_KEY=sk-ant-api03-...

Quick Installation Check

Run the cell below to verify your environment is set up correctly:

If you see any ❌ or ⚠️ warnings above, please complete the setup steps before continuing.

If anthropic SDK version is too old (needs 0.71.0 or later):

pip install anthropic>=0.71.0

Then restart the Jupyter kernel to pick up the new version.


API Configuration

Now let's load the API key and configure the client:

API Configuration

⚠️ Important: Create a .env file in the skills directory:

# Copy the example file
cp ../.env.example ../.env

Then edit ../.env to add your Anthropic API key.

import os
import sys
from pathlib import Path
# Add parent directory to path for imports
sys.path.insert(0, str(Path.cwd().parent))
from anthropic import Anthropic
from dotenv import load_dotenv
# Import our file utilities
from file_utils import (
download_all_files,
extract_file_ids,
get_file_info,
print_download_summary,
)
# Load environment variables from parent directory
load_dotenv(Path.cwd().parent / ".env")
API_KEY = os.getenv("ANTHROPIC_API_KEY")
MODEL = os.getenv("ANTHROPIC_MODEL", "claude-sonnet-4-6")
if not API_KEY:
raise ValueError(
"ANTHROPIC_API_KEY not found. Copy ../.env.example to ../.env and add your API key."
)
# Initialize client
# Note: We'll add beta headers per-request when using Skills
client = Anthropic(api_key=API_KEY)
# Create outputs directory if it doesn't exist
OUTPUT_DIR = Path.cwd().parent / "outputs"
OUTPUT_DIR.mkdir(exist_ok=True)
print("✓ API key loaded")
print(f"✓ Using model: {MODEL}")
print(f"✓ Output directory: {OUTPUT_DIR}")
print("\n📝 Note: Beta headers will be added per-request when using Skills")

Test Connection

Let's verify our API connection works:

# Simple test to verify API connection
test_response = client.messages.create(
model=MODEL,
max_tokens=100,
messages=[
{
"role": "user",
"content": "Say 'Connection successful!' if you can read this.",
}
],
)
print("API Test Response:")
print(test_response.content[0].text)
print(
f"\n✓ Token usage: {test_response.usage.input_tokens} in, {test_response.usage.output_tokens} out"
)

2. Understanding Skills

What are Skills?

Skills are organized packages of instructions, executable code, and resources that give Claude specialized capabilities for specific tasks. Think of them as "expertise packages" that Claude can discover and load dynamically.

📖 Read our engineering blog post on Equipping agents for the real world with Skills(opens in new tab)

Why Skills Matter

After learning about MCPs (Model Context Protocol) and tools, you might wonder why Skills are important:

  • Skills are higher-level than individual tools - they combine instructions, code, and resources
  • Skills are composable - multiple skills work together seamlessly
  • Skills are efficient - progressive disclosure means you only pay for what you use
  • Skills include proven code - helper scripts that work reliably, saving time and reducing errors

Key Benefits

  • Expert-level Performance: Deliver professional results without the learning curve
  • Proven Helper Scripts: Skills contain tested, working code that Claude can use immediately
  • Organizational Knowledge: Package company workflows and best practices
  • Cost Efficiency: Progressive disclosure minimizes token usage
  • Reliability: Pre-tested scripts mean fewer errors and consistent results
  • Time Savings: Claude uses existing solutions instead of generating code from scratch
  • Composable: Multiple skills work together for complex workflows

Progressive Disclosure Architecture

Skills use a three-tier loading model:

Progressive Disclosure - How Skills Load

  1. Metadata (name: 64 chars, description: 1024 chars): Claude sees skill name and description
  2. Full Instructions (<5k tokens): Loaded when skill is relevant
  3. Linked Files: Additional resources loaded only if needed

Progressive Disclosure Stages

This keeps operations efficient while providing deep expertise on demand. Initially, Claude sees just the metadata from the YAML frontmatter of SKILL.md. Only when a skill is relevant does Claude load the full contents, including any helper scripts and resources.

Skill Types

TypeDescriptionExample
Anthropic-ManagedPre-built skills maintained by Anthropicxlsx, pptx, pdf, docx
CustomUser-defined skills for specific workflowsBrand guidelines, financial models

Skills Conceptual Overview

Skills Conceptual Diagram

This diagram illustrates:

  • Skill Directory Structure: How Skills are organized with SKILL.md and supporting files
  • YAML Frontmatter: The metadata that Claude sees initially
  • Progressive Loading: How Skills are discovered and loaded on-demand
  • Composability: Multiple Skills working together in a single request

How Skills Work with Code Execution

Skills require the code execution tool to be enabled. Here's the typical workflow:

# Use client.beta.messages.create() for Skills support
response = client.beta.messages.create(
model="claude-sonnet-4-6",
max_tokens=4096,
container={
"skills": [
{"type": "anthropic", "skill_id": "xlsx", "version": "latest"}
]
},
tools=[{"type": "code_execution_20250825", "name": "code_execution"}],
messages=[{"role": "user", "content": "Create an Excel file..."}],
# Use betas parameter instead of extra_headers
betas=["code-execution-2025-08-25", "files-api-2025-04-14", "skills-2025-10-02"]
)

What happens:

  1. Claude receives your request with the xlsx skill loaded
  2. Claude uses code execution to create the file
  3. The response includes a file_id for the created file
  4. You use the Files API to download the file

Important: Beta API

  • Use client.beta.messages.create() (not client.messages.create())
  • The container parameter is only available in the beta API
  • Use the betas parameter to enable beta features:
    • code-execution-2025-08-25 - Enables code execution
    • files-api-2025-04-14 - Required for downloading files
    • skills-2025-10-02 - Enables Skills feature

⚠️ Note: When using Skills, you MUST include the code_execution tool in your request.

Token Usage Optimization

Skills dramatically reduce token usage compared to providing instructions in prompts:

ApproachToken CostPerformance
Manual instructions5,000-10,000 tokens/requestVariable quality
Skills (metadata only)Minimal (just name/description)Expert-level
Skills (full load)~5,000 tokens when skill is usedExpert-level

The Big Win: You can pack multiple skills into your prompt without bloating it. Each skill only costs you the metadata (name + description) until you actually use it.

Example: Creating an Excel file with formatting

  • Without Skills: ~8,000 tokens to explain all Excel features upfront
  • With Skills: Minimal metadata overhead initially, ~5,000 tokens only when Excel skill is invoked
  • Key Insight: The 98% savings applies to the initial context. Once you use a skill, the full instructions are loaded.

Additional Benefits:

  • Skills contain helper scripts that are known to work, improving reliability
  • Claude saves time by using proven code patterns instead of generating from scratch
  • You get more consistent, professional results

⏱️ Expected Generation Times

⚠️ IMPORTANT: Document generation with Skills requires code execution and file creation, which takes time. Be patient and let cells complete.

Observed generation times:

  • Excel files: ~2 minutes (with charts and formatting)
  • PowerPoint presentations: ~1-2 minutes (simple 2-slide presentations with charts)
  • PDF documents: ~40-60 seconds (simple documents)

What to expect:

  • The cell will show [*] while running
  • You may see "Executing..." status for 1-2 minutes
  • Do not interrupt the cell - let it complete fully

💡 Recommendations:

  1. Start simple: Begin with minimal examples to verify your setup
  2. Gradually increase complexity: Add features incrementally
  3. Be patient: Operations typically take 40 seconds to 2 minutes
  4. Note: Very complex documents may take longer - keep examples focused

3. Discovering Available Skills

List All Built-in Skills

Let's discover what Anthropic-managed skills are available:

# List all available Anthropic skills
# Note: Skills API requires the skills beta header
client_with_skills_beta = Anthropic(
api_key=API_KEY, default_headers={"anthropic-beta": "skills-2025-10-02"}
)
skills_response = client_with_skills_beta.beta.skills.list(source="anthropic")
print("Available Anthropic-Managed Skills:")
print("=" * 80)
for skill in skills_response.data:
print(f"\n📦 Skill ID: {skill.id}")
print(f" Title: {skill.display_title}")
print(f" Latest Version: {skill.latest_version}")
print(f" Created: {skill.created_at}")
# Get version details
try:
version_info = client_with_skills_beta.beta.skills.versions.retrieve(
skill_id=skill.id, version=skill.latest_version
)
print(f" Name: {version_info.name}")
print(f" Description: {version_info.description}")
except Exception as e:
print(f" (Unable to fetch version details: {e})")
print(f"\n\n✓ Found {len(skills_response.data)} Anthropic-managed skills")

Understanding Skill Metadata

Each skill has:

  • skill_id: Unique identifier (e.g., "xlsx", "pptx")
  • version: Version number or "latest"
  • name: Human-readable name
  • description: What the skill does
  • directory: Skill's folder structure

Versioning Strategy

  • Use "latest" for Anthropic skills (recommended)
  • Anthropic updates skills automatically
  • Pin specific versions for production stability
  • Custom skills use epoch timestamps for versions

Example: Monthly Budget Spreadsheet

We'll start with two examples - a simple one-liner and a detailed request.

Simple Example (1-2 lines)

First, let's see how Skills work with a minimal prompt:

# Simple prompt - Skills handle the complexity
prompt = "Create a quarterly sales report Excel file with revenue data and a chart"

Detailed Example

For more control, you can provide specific requirements:

  • Income and expense categories
  • Formulas for totals
  • Basic formatting

Example: Monthly Budget Spreadsheet

We'll create a simple budget spreadsheet with:

  • Income and expense categories
  • Formulas for totals
  • Basic formatting

⏱️ Note: Excel generation typically takes 1-2 minutes (with charts and formatting). The cell will show [*] while running - be patient!

# Create an Excel budget spreadsheet
excel_response = client.beta.messages.create( # Note: Using beta.messages for Skills support
model=MODEL,
max_tokens=4096,
container={"skills": [{"type": "anthropic", "skill_id": "xlsx", "version": "latest"}]},
tools=[{"type": "code_execution_20250825", "name": "code_execution"}],
messages=[
{
"role": "user",
"content": """Create a monthly budget Excel spreadsheet with the following:
Income:
- Salary: $5,000
- Freelance: $1,200
- Investments: $300
Expenses:
- Rent: $1,500
- Utilities: $200
- Groceries: $600
- Transportation: $300
- Entertainment: $400
- Savings: $1,000
Include:
1. Formulas to calculate total income and total expenses
2. A formula for net savings (income - expenses)
3. Format currency values properly
4. Add a simple column chart showing income vs expenses
5. Use professional formatting with headers
""",
}
],
# Use betas parameter for beta features
betas=["code-execution-2025-08-25", "files-api-2025-04-14", "skills-2025-10-02"],
)
print("Excel Response:")
print("=" * 80)
for content in excel_response.content:
if content.type == "text":
print(content.text)
elif content.type == "tool_use":
print(f"\n🔧 Tool: {content.name}")
if hasattr(content, "input"):
print(f" Input preview: {str(content.input)[:200]}...")
print("\n\n📊 Token Usage:")
print(f" Input: {excel_response.usage.input_tokens}")
print(f" Output: {excel_response.usage.output_tokens}")

Download the Excel File

Now let's extract the file_id and download the generated Excel file:

# Extract file IDs from the response
file_ids = extract_file_ids(excel_response)
if file_ids:
print(f"✓ Found {len(file_ids)} file(s)\n")
# Download all files
results = download_all_files(
client, excel_response, output_dir=str(OUTPUT_DIR), prefix="budget_"
)
# Print summary
print_download_summary(results)
# Show file details
for file_id in file_ids:
info = get_file_info(client, file_id)
if info:
print("\n📄 File Details:")
print(f" Filename: {info['filename']}")
print(f" Size: {info['size'] / 1024:.1f} KB")
print(f" Created: {info['created_at']}")
else:
print("❌ No files found in response")
print("\nDebug: Response content types:")
for i, content in enumerate(excel_response.content):
print(f" {i}. {content.type}")

✨ What just happened?

  1. Claude used the xlsx skill to create a professional Excel file
  2. The skill handled all Excel-specific formatting and formulas
  3. The file was created in Claude's code execution environment
  4. We extracted the file_id from the response
  5. We downloaded the file using the Files API
  6. The file is now saved in outputs/budget_*.xlsx

Open the file in Excel to see the results!

5. Quick Start: PowerPoint

Now let's create a PowerPoint presentation using the pptx skill.

Example: Revenue Presentation

Simple Example (1 line)

# Minimal prompt - let Skills handle the details
prompt = "Create an executive summary presentation with 3 slides about Q3 results"

Detailed Example

Note: This is intentionally kept simple (2 slides, 1 chart) to minimize generation time and demonstrate the core functionality.

Example: Simple Revenue Presentation

Note: This is intentionally kept simple (2 slides, 1 chart) to minimize generation time and demonstrate the core functionality.

# Create a PowerPoint presentation
pptx_response = client.beta.messages.create(
model=MODEL,
max_tokens=4096,
container={"skills": [{"type": "anthropic", "skill_id": "pptx", "version": "latest"}]},
tools=[{"type": "code_execution_20250825", "name": "code_execution"}],
messages=[
{
"role": "user",
"content": """Create a simple 2-slide PowerPoint presentation:
Slide 1: Title slide
- Title: "Q3 2025 Results"
- Subtitle: "Acme Corporation"
Slide 2: Revenue Overview
- Title: "Quarterly Revenue"
- Add a simple column chart showing:
- Q1: $12M
- Q2: $13M
- Q3: $14M
Use clean, professional formatting.
""",
}
],
betas=["code-execution-2025-08-25", "files-api-2025-04-14", "skills-2025-10-02"],
)
print("PowerPoint Response:")
print("=" * 80)
for content in pptx_response.content:
if content.type == "text":
print(content.text)
print("\n\n📊 Token Usage:")
print(f" Input: {pptx_response.usage.input_tokens}")
print(f" Output: {pptx_response.usage.output_tokens}")

Download the PowerPoint File

# Download the PowerPoint file
file_ids = extract_file_ids(pptx_response)
if file_ids:
results = download_all_files(
client, pptx_response, output_dir=str(OUTPUT_DIR), prefix="q3_review_"
)
print_download_summary(results)
print("\n✅ Open the presentation in PowerPoint or Google Slides to view!")
else:
print("❌ No files found in response")

⏱️ Note: PDF generation typically takes 1-2 minutes for simple documents. The cell will show [*] while running - be patient!

Example: PDF Documents

Simple Example (1 line)

# Quick PDF generation
prompt = "Create a professional invoice PDF for $500 consulting services"

Detailed Example: Receipt

Note: This is intentionally kept simple to ensure clean formatting.

Example: Simple Receipt

Note: This is intentionally kept simple to ensure clean formatting.

# Create a PDF receipt
pdf_response = client.beta.messages.create(
model=MODEL,
max_tokens=4096,
container={"skills": [{"type": "anthropic", "skill_id": "pdf", "version": "latest"}]},
tools=[{"type": "code_execution_20250825", "name": "code_execution"}],
messages=[
{
"role": "user",
"content": """Create a simple receipt PDF:
RECEIPT
Acme Corporation
Date: January 15, 2025
Receipt #: RCT-2025-001
Customer: Jane Smith
Items:
- Product A: $50.00
- Product B: $75.00
- Product C: $25.00
Subtotal: $150.00
Tax (8%): $12.00
Total: $162.00
Thank you for your business!
Use simple, clean formatting with clear sections.
""",
}
],
betas=["code-execution-2025-08-25", "files-api-2025-04-14", "skills-2025-10-02"],
)
print("PDF Response:")
print("=" * 80)
for content in pdf_response.content:
if content.type == "text":
print(content.text)
print("\n\n📊 Token Usage:")
print(f" Input: {pdf_response.usage.input_tokens}")
print(f" Output: {pdf_response.usage.output_tokens}")

Download and Verify the PDF

# Download the PDF file
file_ids = extract_file_ids(pdf_response)
if file_ids:
results = download_all_files(
client, pdf_response, output_dir=str(OUTPUT_DIR), prefix="receipt_"
)
print_download_summary(results)
# Verify PDF integrity
for result in results:
if result["success"]:
file_path = result["output_path"]
file_size = result["size"]
# Basic PDF validation
with open(file_path, "rb") as f:
header = f.read(5)
if header == b"%PDF-":
print(f"\n✅ PDF file is valid: {file_path}")
print(f" File size: {file_size / 1024:.1f} KB")
else:
print(f"\n⚠️ File may not be a valid PDF: {file_path}")
else:
print("❌ No files found in response")

7. Troubleshooting

Common Issues and Solutions

Issue 1: API Key Not Found

Error:

ValueError: ANTHROPIC_API_KEY not found

Solution:

  1. Ensure .env file exists in the parent directory
  2. Check that ANTHROPIC_API_KEY=sk-ant-api03-... is set
  3. Restart the Jupyter kernel after creating/editing .env

Issue 2: Container Parameter Not Recognized

Error:

TypeError: Messages.create() got an unexpected keyword argument 'container'

Solution: Use client.beta.messages.create() instead of client.messages.create():

# ✅ Correct - use beta.messages
response = client.beta.messages.create(
model=MODEL,
container={"skills": [...]},
tools=[{"type": "code_execution_20250825", "name": "code_execution"}],
messages=[...],
betas=["code-execution-2025-08-25", "files-api-2025-04-14", "skills-2025-10-02"]
)
# ❌ Incorrect - regular messages doesn't support container
response = client.messages.create(
model=MODEL,
container={"skills": [...]}, # Error!
messages=[...]
)

Issue 3: Skills Beta Requires Code Execution Tool

Error:

BadRequestError: Skills beta requires the code_execution tool to be included in the request.

Solution: When using Skills, you MUST include the code_execution tool:

# ✅ Correct
response = client.beta.messages.create(
model=MODEL,
tools=[{"type": "code_execution_20250825", "name": "code_execution"}],
messages=[...],
betas=["...", "skills-2025-10-02"]
)
# ❌ Incorrect - missing code_execution tool
response = client.beta.messages.create(
model=MODEL,
messages=[...],
betas=["...", "skills-2025-10-02"]
)

Issue 4: No Files Found in Response

Error:

❌ No files found in response

Solution:

  1. Check that code execution tool is included in the request
  2. Verify the skill was loaded (check response content)
  3. Ensure the task actually requires file creation
  4. Look for error messages in the response text

Issue 5: File Download Failed

Error:

Error retrieving file: File not found

Solution:

  1. Files may have a limited lifetime on Anthropic's servers
  2. Download files immediately after creation
  3. Check file_id is correctly extracted from response
  4. Verify Files API beta is included in betas list

Token Optimization Tips

  1. Use "latest" version for Anthropic skills - automatically optimized
  2. Batch operations - Create multiple files in one conversation when possible
  3. Reuse containers - Use container.id from previous responses to avoid reloading skills
  4. Be specific - Clear instructions mean fewer iterations

API Rate Limiting

If you encounter rate limits:

  • Implement exponential backoff for retries
  • Use batch processing for multiple files
  • Consider upgrading your API tier for higher limits

Next Steps

🎉 Congratulations! You've learned the basics of Claude Skills.

See Skills in Action

Check out the official announcement to see how these Skills power Claude's file creation capabilities:

Continue Learning:

Support Articles:

Resources:

Try These Experiments:

  1. Start with simple one-line prompts to see Skills in action
  2. Modify the budget example to include more categories
  3. Create a presentation with your own data
  4. Generate a PDF report combining text and tables
  5. Use multiple skills together in a single request
Was this page helpful?