Claude Cookbook

Claude Skills for financial applications

Build financial dashboards and portfolio analytics using Claude's Excel, PowerPoint, PDF skills.

Alex Notov
Alex Notov
@zealoushacker
Published on October 15, 2025
Was this page helpful?

Claude Skills for Financial Applications

Build real-world financial dashboards, portfolio analytics, and automated reporting workflows using Claude's Excel, PowerPoint, and PDF skills.

šŸ’” Real-world Impact: These are the same Skills that power Claude Creates Files, enabling Claude to create professional financial documents directly in the interface.

What you'll learn:

  • Create comprehensive financial models in Excel with formulas and charts
  • Generate executive presentations from financial data
  • Build portfolio analysis tools with risk metrics
  • Automate multi-format reporting pipelines

Table of Contents

  1. Setup & Data Loading
  2. Use Case 1: Financial Dashboard Creation
  3. Use Case 2: Portfolio Analysis Workflow
  4. Use Case 3: Automated Reporting Pipeline

Prerequisites

This notebook assumes you've completed Notebook 1: Introduction to Skills.

If you haven't:

  1. Complete the setup in Notebook 1 first
  2. Verify your environment with the test cells
  3. Ensure you can create and download files

Required:

  • Anthropic API key configured
  • Anthropic SDK 2.0.0 or later (pip install -r requirements.txt)
  • Virtual environment activated

1. Setup & Data Loading

Let's start by importing our dependencies and loading the financial data we'll work with throughout this notebook.

# Standard imports
import json
import os
import sys
from pathlib import Path
import pandas as pd
# Add parent directory for imports
sys.path.insert(0, str(Path.cwd().parent))
# Anthropic SDK
from anthropic import Anthropic
from dotenv import load_dotenv
# Our utilities
from file_utils import (
download_all_files,
print_download_summary,
)
# Load environment
load_dotenv(Path.cwd().parent / ".env")
# Configuration
API_KEY = os.getenv("ANTHROPIC_API_KEY")
MODEL = "claude-sonnet-5-5"
if not API_KEY:
raise ValueError("ANTHROPIC_API_KEY not found. Please configure your .env file.")
# Initialize client
client = Anthropic(api_key=API_KEY)
# Setup directories
OUTPUT_DIR = Path.cwd().parent / "outputs" / "financial"
OUTPUT_DIR.mkdir(parents=True, exist_ok=True)
DATA_DIR = Path.cwd().parent / "sample_data"
print("āœ“ Environment configured")
print(f"āœ“ Output directory: {OUTPUT_DIR}")
print(f"āœ“ Data directory: {DATA_DIR}")

Load Financial Data

We have four datasets representing different aspects of a company's financial position:

# Load financial statements
financial_statements = pd.read_csv(DATA_DIR / "financial_statements.csv")
print("šŸ“Š Financial Statements Overview:")
print(f" Shape: {financial_statements.shape}")
print(f" Categories: {len(financial_statements['Category'].unique())} financial metrics")
print(f" Quarters: {list(financial_statements.columns[1:5])}")
print()
# Show sample data
print("Sample data (first 5 rows):")
financial_statements.head()
# Load portfolio holdings
with open(DATA_DIR / "portfolio_holdings.json") as f:
portfolio_data = json.load(f)
print("šŸ’¼ Portfolio Overview:")
print(f" Portfolio: {portfolio_data['portfolio_name']}")
print(f" Total Value: ${portfolio_data['total_value']:,.2f}")
print(f" Holdings: {len(portfolio_data['holdings'])} stocks")
print(f" Cash Position: ${portfolio_data['cash_position']['amount']:,.2f}")
print(f" Total Return: {portfolio_data['performance_metrics']['total_return_percent']:.1f}%")
print()
# Convert holdings to DataFrame for easier manipulation
portfolio_df = pd.DataFrame(portfolio_data["holdings"])
print("Top 5 holdings by value:")
portfolio_df.nlargest(5, "market_value")[["ticker", "name", "market_value", "unrealized_gain"]]
# Load quarterly metrics
with open(DATA_DIR / "quarterly_metrics.json") as f:
quarterly_metrics = json.load(f)
print("šŸ“ˆ Quarterly Metrics Overview:")
print(f" Quarters available: {len(quarterly_metrics['quarters'])}")
print(f" Metrics per quarter: {len(quarterly_metrics['quarters'][0])} KPIs")
print()
# Show latest quarter metrics
latest_quarter = quarterly_metrics["quarters"][-1]
print(f"Latest Quarter ({latest_quarter['quarter']}):")
for key, value in latest_quarter.items():
if key != "quarter" and isinstance(value, int | float):
if "revenue" in key.lower() or "cost" in key.lower():
print(f" {key.replace('_', ' ').title()}: ${value:,.0f}")
elif "percent" in key.lower() or "margin" in key.lower() or "rate" in key.lower():
print(f" {key.replace('_', ' ').title()}: {value:.1f}%")
else:
print(f" {key.replace('_', ' ').title()}: {value:,.0f}")

Helper Functions

Let's define some helper functions for this notebook:

def create_skills_message(client, prompt, skills, prefix="", show_token_usage=True):
"""
Helper function to create messages with Skills.
Args:
client: Anthropic client
prompt: User prompt
skills: List of skill dicts [{"type": "anthropic", "skill_id": "xlsx", "version": "latest"}]
prefix: Prefix for downloaded files
show_token_usage: Whether to print token usage
Returns:
Tuple of (response, download_results)
"""
response = client.beta.messages.create(
model=MODEL,
max_tokens=4096,
container={"skills": skills},
tools=[{"type": "code_execution_20250825", "name": "code_execution"}],
messages=[{"role": "user", "content": prompt}],
betas=[
"code-execution-2025-08-25",
"files-api-2025-04-14",
"skills-2025-10-02",
],
)
if show_token_usage:
print(
f"\nšŸ“Š Token Usage: {response.usage.input_tokens} in, {response.usage.output_tokens} out"
)
# Download files
results = download_all_files(client, response, output_dir=str(OUTPUT_DIR), prefix=prefix)
return response, results
def format_financial_value(value, is_currency=True, decimals=0):
"""Format financial values for display."""
if is_currency:
return f"${value:,.{decimals}f}"
else:
return f"{value:,.{decimals}f}"
print("āœ“ Helper functions defined")

2. Use Case 1: Financial Dashboard Creation

Now that we have our data loaded and helper functions defined, let's dive into our first practical use case: creating comprehensive financial dashboards. We'll start by generating multi-sheet Excel workbooks that automatically include formulas, formatting, and charts.

2.1 Excel Financial Model

We'll create a financial dashboard that includes:

  • Profit & Loss statements with year-over-year comparisons
  • Balance sheet analysis
  • Cash flow tracking
  • KPI dashboards with visualizations

This demonstrates how Claude's Skills can handle complex Excel generation tasks that would typically require hours of manual work.

# Create Financial Dashboard Excel
print("Creating financial dashboard Excel file...")
print("This creates a 2-sheet dashboard optimized for the Skills API.")
print("\nā±ļø Generation time: 1-2 minutes\n")
# Prepare the financial data
fs_data = financial_statements.to_dict("records")
quarters_2024 = ["Q1_2024", "Q2_2024", "Q3_2024", "Q4_2024"]
# Extract key financial metrics
revenue_by_quarter = {
"Q1 2024": financial_statements[financial_statements["Category"] == "Revenue"][
"Q1_2024"
].values[0],
"Q2 2024": financial_statements[financial_statements["Category"] == "Revenue"][
"Q2_2024"
].values[0],
"Q3 2024": financial_statements[financial_statements["Category"] == "Revenue"][
"Q3_2024"
].values[0],
"Q4 2024": financial_statements[financial_statements["Category"] == "Revenue"][
"Q4_2024"
].values[0],
}
financial_dashboard_prompt = f"""
Create a financial dashboard Excel workbook with 2 sheets:
Sheet 1 - "P&L Summary":
Create a Profit & Loss summary table for 2024 quarters with these rows:
- Revenue: {", ".join([f"Q{i + 1}: ${v / 1000000:.1f}M" for i, v in enumerate(revenue_by_quarter.values())])}
- Gross Profit: Use values from the data
- Operating Income: Use values from the data
- Net Income: Use values from the data
- Add a Total column with SUM formulas
- Add a row showing profit margins (Net Income / Revenue)
- Apply currency formatting and bold headers
- Add a simple bar chart showing quarterly revenue
Sheet 2 - "Key Metrics":
Create a metrics dashboard with:
- Total Revenue 2024: SUM of all quarters
- Average Quarterly Revenue: AVERAGE formula
- Q4 vs Q1 Growth: Percentage increase
- Best Quarter: MAX formula to identify
- Operating Margin Q4: Calculate from data
- Year-over-year growth vs 2023
Apply professional formatting with borders, bold headers, and currency formats.
"""
# Create the Excel financial dashboard
excel_response, excel_results = create_skills_message(
client,
financial_dashboard_prompt,
[{"type": "anthropic", "skill_id": "xlsx", "version": "latest"}],
prefix="financial_dashboard_",
)
print("\n" + "=" * 60)
print_download_summary(excel_results)
if len(excel_results) > 0 and excel_results[0]["success"]:
print("\nāœ… Financial dashboard Excel created successfully!")

šŸ’” Best Practices for Excel Generation

Based on our testing, here are the optimal approaches for creating Excel files with Skills:

Recommended Approach:

  • 2-3 sheets per workbook works reliably and generates quickly
  • Focus each sheet on a specific purpose (e.g., P&L, metrics, charts)
  • Add complexity incrementally - start simple, then enhance

For Complex Dashboards:

  1. Create multiple focused files instead of one complex file
    • Example: financial_pnl.xlsx, balance_sheet.xlsx, kpi_dashboard.xlsx
  2. Use the pipeline pattern to create and enhance files sequentially
  3. Combine files programmatically using pandas or openpyxl if needed

Performance Tips:

  • Simple 2-sheet dashboards: ~1-2 minutes
  • PowerPoint and PDF generation: Very reliable for complex content
  • Token usage: Structured data (JSON/CSV) is more efficient than prose

2.2 Executive PowerPoint

With our financial data now organized in Excel, let's create an executive presentation that summarizes the key insights. This demonstrates how Skills can generate professional PowerPoint presentations with charts, formatted text, and multiple slides - perfect for board meetings or investor updates.

The presentation will include:

  • Q4 2024 performance highlights
  • Financial metrics with year-over-year comparisons
  • Profitability trends with visualizations
  • Key takeaways and outlook
print("Creating executive presentation from financial metrics...")
print("\nā±ļø Generation time: 1-2 minutes\n")
# Calculate some key metrics for the presentation
q4_2024_revenue = 14500000
q4_2023_revenue = 12300000
yoy_growth = (q4_2024_revenue - q4_2023_revenue) / q4_2023_revenue * 100
q4_2024_net_income = 1878750
q4_2023_net_income = 1209000
net_income_growth = (q4_2024_net_income - q4_2023_net_income) / q4_2023_net_income * 100
executive_ppt_prompt = f"""
Create a 4-slide executive presentation for Q4 2024 financial results:
Slide 1 - Title:
- Title: "Q4 2024 Financial Results"
- Subtitle: "Executive Summary - Acme Corporation"
- Date: January 2025
Slide 2 - Financial Highlights:
- Title: "Q4 2024 Performance Highlights"
- Create a two-column layout:
Left side - Key Metrics:
• Revenue: $14.5M (+{yoy_growth:.1f}% YoY)
• Net Income: $1.88M (+{net_income_growth:.1f}% YoY)
• Operating Margin: 17.9% (up 2.9pp)
• Operating Cash Flow: $2.85M
Right side - Column chart showing quarterly revenue:
Q1 2024: $12.5M
Q2 2024: $13.2M
Q3 2024: $13.8M
Q4 2024: $14.5M
Slide 3 - Profitability Trends:
- Title: "Margin Expansion & Profitability"
- Add a line chart showing net margin % by quarter:
Q1 2024: 11.4%
Q2 2024: 11.8%
Q3 2024: 12.4%
Q4 2024: 13.0%
- Add bullet points below:
• Consistent margin expansion throughout 2024
• Operating leverage driving profitability
• Cost optimization initiatives delivering results
Slide 4 - Key Takeaways:
- Title: "Key Takeaways & Outlook"
- Bullet points:
āœ“ Record Q4 revenue of $14.5M
āœ“ 17.9% YoY revenue growth
āœ“ 55% increase in net income YoY
āœ“ Strong cash generation: $2.85M operating cash flow
āœ“ Well-positioned for continued growth in 2025
Use professional corporate design:
- Dark blue (#003366) for headers
- Clean, modern layout
- Data-driven visualizations
"""
# Create the executive presentation
ppt_response, ppt_results = create_skills_message(
client,
executive_ppt_prompt,
[{"type": "anthropic", "skill_id": "pptx", "version": "latest"}],
prefix="executive_summary_",
)
print("\n" + "=" * 60)
print_download_summary(ppt_results)
if len(ppt_results) > 0 and ppt_results[0]["success"]:
print("\nāœ… Executive presentation created successfully!")

3. Use Case 2: Portfolio Analysis Workflow

Now let's shift our focus from company financials to investment portfolio analysis. In this section, we'll demonstrate how to create comprehensive portfolio analytics and investment committee presentations using the portfolio data we loaded earlier.

This workflow showcases:

  • Detailed portfolio performance analysis in Excel
  • Risk metrics and sector allocation visualization
  • Professional investment committee presentations
  • Data-driven rebalancing recommendations

We'll start by creating an Excel workbook with portfolio analytics, then generate an investment committee presentation that summarizes our findings.

First, let's create a comprehensive portfolio analysis Excel workbook

Before we create the investment committee presentation, we need to analyze our portfolio data in detail. This Excel workbook will serve as the foundation for our investment recommendations.

print("Creating portfolio analysis Excel workbook...")
print("This creates a focused 2-sheet portfolio analysis optimized for the Skills API.")
print("\nā±ļø Generation time: 1-2 minutes\n")
# Prepare portfolio data for the prompt
top_holdings = portfolio_df.nlargest(5, "market_value")
sector_allocation = portfolio_data["sector_allocation"]
portfolio_excel_prompt = f"""
Create a portfolio analysis Excel workbook with 2 sheets:
Sheet 1 - "Portfolio Overview":
Create a comprehensive holdings and performance table:
Section 1 - Holdings (top of sheet):
{portfolio_df[["ticker", "name", "shares", "current_price", "market_value", "unrealized_gain", "allocation_percent"]].head(10).to_string()}
Section 2 - Portfolio Summary:
- Total portfolio value: ${portfolio_data["total_value"]:,.2f}
- Total unrealized gain: ${portfolio_df["unrealized_gain"].sum():,.2f}
- Total Return: {portfolio_data["performance_metrics"]["total_return_percent"]:.1f}%
- YTD Return: {portfolio_data["performance_metrics"]["year_to_date_return"]:.1f}%
- Sharpe Ratio: {portfolio_data["performance_metrics"]["sharpe_ratio"]:.2f}
- Portfolio Beta: {portfolio_data["performance_metrics"]["beta"]:.2f}
Apply conditional formatting: green for gains, red for losses.
Add a bar chart showing top 5 holdings by value.
Sheet 2 - "Sector Analysis & Risk":
Create sector allocation and risk metrics:
Section 1 - Sector Allocation:
{json.dumps(sector_allocation, indent=2)}
Include a pie chart of sector allocation.
Section 2 - Key Risk Metrics:
- Portfolio Beta: {portfolio_data["performance_metrics"]["beta"]:.2f}
- Standard Deviation: {portfolio_data["performance_metrics"]["standard_deviation"]:.1f}%
- Value at Risk (95%): $62,500
- Maximum Drawdown: -12.3%
- Sharpe Ratio: {portfolio_data["performance_metrics"]["sharpe_ratio"]:.2f}
Section 3 - Rebalancing Recommendations:
- Reduce Technology from 20% to 18%
- Increase Healthcare from 8.7% to 10%
- Maintain current diversification
Apply professional formatting with clear sections and headers.
"""
# Create portfolio analysis Excel
portfolio_response, portfolio_results = create_skills_message(
client,
portfolio_excel_prompt,
[{"type": "anthropic", "skill_id": "xlsx", "version": "latest"}],
prefix="portfolio_analysis_",
)
print("\n" + "=" * 60)
print_download_summary(portfolio_results)
if len(portfolio_results) > 0 and portfolio_results[0]["success"]:
print("\nāœ… Portfolio analysis Excel created successfully!")

3.2 Investment Committee Presentation

With our detailed portfolio analysis complete, let's now create a professional presentation for the investment committee. This presentation will distill the key insights from our Excel analysis into a concise, visual format suitable for decision-makers.

The presentation will cover:

  • Portfolio performance summary with key metrics
  • Asset allocation and diversification analysis
  • Risk metrics and risk-adjusted returns
  • Strategic recommendations for rebalancing
print("Creating investment committee presentation...")
print("\nā±ļø Generation time: 1-2 minutes\n")
investment_deck_prompt = f"""
Create a 5-slide investment committee presentation:
Slide 1 - Title:
- Title: "Portfolio Review - Q4 2024"
- Subtitle: "{portfolio_data["portfolio_name"]}"
- Date: January 2025
- Portfolio Value: ${portfolio_data["total_value"]:,.0f}
Slide 2 - Portfolio Overview:
- Title: "Portfolio Performance Summary"
- Two-column layout:
Left - Key Metrics:
• Total Value: ${portfolio_data["total_value"]:,.0f}
• YTD Return: +{portfolio_data["performance_metrics"]["year_to_date_return"]:.1f}%
• Total Return: ${portfolio_data["performance_metrics"]["total_return"]:,.0f}
• Sharpe Ratio: {portfolio_data["performance_metrics"]["sharpe_ratio"]:.2f}
Right - Bar chart of top 5 holdings by value:
{", ".join([f"{h['ticker']}: ${h['market_value']:,.0f}" for h in top_holdings.to_dict("records")])}
Slide 3 - Sector Allocation:
- Title: "Asset Allocation & Diversification"
- Pie chart showing:
Technology: {sector_allocation["Technology"]:.1f}%
Financials: {sector_allocation["Financials"]:.1f}%
Healthcare: {sector_allocation["Healthcare"]:.1f}%
Consumer: {sector_allocation["Consumer Discretionary"] + sector_allocation["Consumer Staples"]:.1f}%
Fixed Income: {sector_allocation["Bonds"]:.1f}%
Cash: {sector_allocation["Cash"]:.1f}%
Slide 4 - Risk Analysis:
- Title: "Risk Metrics & Analysis"
- Content:
Risk Indicators:
• Portfolio Beta: {portfolio_data["performance_metrics"]["beta"]:.2f} (lower market risk)
• Standard Deviation: {portfolio_data["performance_metrics"]["standard_deviation"]:.1f}%
• Maximum Drawdown: -12.3%
• Value at Risk (95%): $62,500
Risk-Adjusted Performance:
• Sharpe Ratio: {portfolio_data["performance_metrics"]["sharpe_ratio"]:.2f} (excellent)
• Alpha Generation: +2.3% vs benchmark
Slide 5 - Recommendations:
- Title: "Strategic Recommendations"
- Bullet points:
āœ“ Maintain current allocation - well diversified
āœ“ Consider profit-taking in Technology (20% → 18%)
āœ“ Increase Healthcare allocation (8.7% → 10%)
āœ“ Monitor bond duration given rate environment
āœ“ Rebalance quarterly to maintain targets
Use professional investment presentation design.
"""
# Create investment committee deck
investment_response, investment_results = create_skills_message(
client,
investment_deck_prompt,
[{"type": "anthropic", "skill_id": "pptx", "version": "latest"}],
prefix="investment_committee_",
)
print("\n" + "=" * 60)
print_download_summary(investment_results)
print("\nāœ… Investment committee presentation created successfully!")

4. Use Case 3: Automated Reporting Pipeline

So far, we've created individual documents for specific purposes. Now let's demonstrate the power of chaining multiple Skills together in an automated workflow. This pipeline pattern is essential for production systems where you need to generate multiple related documents from the same data source.

In this example, we'll create a complete reporting suite that:

  1. Analyzes data in Excel with calculations and charts
  2. Summarizes insights in a PowerPoint presentation
  3. Documents the process in a formal PDF report

This showcases how Skills can work together to create a comprehensive reporting solution that would traditionally require multiple tools and manual coordination.

Key benefits of the pipeline approach:

  • Consistent data across all documents
  • Reduced total generation time
  • Token usage optimization
  • Scalable to multiple report types

ā±ļø Total expected time: 2-3 minutes for the complete pipeline

print("šŸ”„ Starting Automated Reporting Pipeline")
print("=" * 60)
print("This will create a complete reporting suite:")
print("1. Excel analysis → 2. PowerPoint summary → 3. PDF documentation")
print("\nā±ļø Total pipeline time: 2-3 minutes\n")
# Track token usage across the pipeline
pipeline_tokens = {"input": 0, "output": 0}
# Step 1: Create Excel Analysis
print("Step 1/3: Creating Excel analysis with quarterly metrics...")
excel_pipeline_prompt = f"""
Create a quarterly business metrics Excel file:
Sheet 1 - "Quarterly KPIs":
Create a table with these quarterly metrics for 2024:
{
json.dumps(
[
{
k: v
for k, v in q.items()
if k in ["quarter", "revenue", "gross_margin", "customer_count", "churn_rate"]
}
for q in quarterly_metrics["quarters"]
],
indent=2,
)
}
Add:
- Quarter-over-quarter growth calculations
- Average and total rows
- Conditional formatting for trends
- Line chart showing revenue trend
- Column chart showing customer count
Sheet 2 - "YoY Comparison":
Compare Q4 2024 vs Q4 2023 for all metrics.
Calculate percentage changes and highlight improvements.
Professional formatting with headers and borders.
"""
excel_response, excel_results = create_skills_message(
client,
excel_pipeline_prompt,
[{"type": "anthropic", "skill_id": "xlsx", "version": "latest"}],
prefix="pipeline_1_metrics_",
show_token_usage=False,
)
pipeline_tokens["input"] += excel_response.usage.input_tokens
pipeline_tokens["output"] += excel_response.usage.output_tokens
print(
f"āœ“ Excel created - Tokens: {excel_response.usage.input_tokens} in, {excel_response.usage.output_tokens} out"
)
# Step 2: Create PowerPoint Summary
print("\nStep 2/3: Creating PowerPoint summary from metrics...")
ppt_pipeline_prompt = """
Create a 3-slide quarterly metrics summary presentation:
Slide 1:
- Title: "Q4 2024 Metrics Summary"
- Subtitle: "Automated Reporting Pipeline Demo"
Slide 2:
- Title: "Key Performance Indicators"
- Show Q4 2024 metrics:
• Revenue: $3.2M (+15% QoQ)
• Customers: 850 (+8.9% QoQ)
• Gross Margin: 72%
• Churn Rate: 2.8% (improved from 3.5%)
- Add a simple bar chart comparing Q3 vs Q4 revenue
Slide 3:
- Title: "Quarterly Trend Analysis"
- Line chart showing revenue growth Q1-Q4
- Key insight bullets:
• Consistent QoQ growth
• Customer acquisition accelerating
• Churn reduction successful
Clean, data-focused design.
"""
ppt_response, ppt_results = create_skills_message(
client,
ppt_pipeline_prompt,
[{"type": "anthropic", "skill_id": "pptx", "version": "latest"}],
prefix="pipeline_2_summary_",
show_token_usage=False,
)
pipeline_tokens["input"] += ppt_response.usage.input_tokens
pipeline_tokens["output"] += ppt_response.usage.output_tokens
print(
f"āœ“ PowerPoint created - Tokens: {ppt_response.usage.input_tokens} in, {ppt_response.usage.output_tokens} out"
)
# Step 3: Create PDF Documentation
print("\nStep 3/3: Creating PDF documentation...")
pdf_pipeline_prompt = """
Create a PDF document summarizing the quarterly reporting pipeline:
AUTOMATED REPORTING PIPELINE
Q4 2024 Results Documentation
EXECUTIVE SUMMARY
This document summarizes the Q4 2024 business metrics generated through
our automated reporting pipeline.
KEY METRICS
- Revenue: $3.2M (15% QoQ growth)
- Customer Base: 850 active customers
- Gross Margin: 72%
- Churn Rate: 2.8% (improved from 3.5%)
PIPELINE COMPONENTS
1. Data Processing: Quarterly metrics analyzed in Excel
2. Visualization: Key insights presented in PowerPoint
3. Documentation: Formal report generated in PDF
AUTOMATION BENEFITS
• Reduced reporting time by 90%
• Consistent format and quality
• Eliminated manual errors
• Scalable to multiple reports
NEXT STEPS
- Expand pipeline to include predictive analytics
- Add automated email distribution
- Implement real-time data feeds
Generated: January 2025
Pipeline Version: 1.0
Format as a professional technical document.
"""
pdf_response, pdf_results = create_skills_message(
client,
pdf_pipeline_prompt,
[{"type": "anthropic", "skill_id": "pdf", "version": "latest"}],
prefix="pipeline_3_documentation_",
show_token_usage=False,
)
pipeline_tokens["input"] += pdf_response.usage.input_tokens
pipeline_tokens["output"] += pdf_response.usage.output_tokens
print(
f"āœ“ PDF created - Tokens: {pdf_response.usage.input_tokens} in, {pdf_response.usage.output_tokens} out"
)
# Pipeline Summary
print("\n" + "=" * 60)
print("šŸŽÆ PIPELINE COMPLETE!")
print("=" * 60)
print("\nšŸ“Š Pipeline Token Usage Summary:")
print(f" Total Input Tokens: {pipeline_tokens['input']:,}")
print(f" Total Output Tokens: {pipeline_tokens['output']:,}")
print(f" Total Tokens: {pipeline_tokens['input'] + pipeline_tokens['output']:,}")
print(f" Average per document: {(pipeline_tokens['input'] + pipeline_tokens['output']) // 3:,}")
print("\nšŸ“ Generated Files:")
all_results = excel_results + ppt_results + pdf_results
for i, result in enumerate(all_results, 1):
if result["success"]:
print(f" {i}. {os.path.basename(result['output_path'])} ({result['size'] / 1024:.1f} KB)")
print("\nāœ… Automated reporting pipeline executed successfully!")
print(" All three documents created and linked in workflow.")

Summary & Next Steps

What We've Accomplished

In this notebook, you've learned how to:

āœ… Financial Dashboard Creation

  • Built multi-sheet Excel models with formulas and charts
  • Generated executive PowerPoint presentations
  • Created professional PDF reports

āœ… Portfolio Analysis

  • Developed portfolio analytics workbooks
  • Created investment committee presentations
  • Implemented risk metrics and rebalancing tools

āœ… Automated Pipelines

  • Chained multiple document formats
  • Optimized token usage
  • Built production-ready patterns

Key Takeaways

  1. Skills dramatically simplify financial document creation - What would take hours manually takes minutes
  2. Token efficiency is excellent - Skills use ~90% fewer tokens than manual instructions
  3. Quality is professional-grade - Documents are immediately usable in business contexts
  4. Automation is straightforward - Pipeline patterns enable complex workflows

Continue Your Learning

šŸ“š Next: Notebook 3 - Custom Skills Development

  • Build your own specialized financial skills
  • Create company-specific templates
  • Implement advanced automation

Try These Experiments

  1. Modify the financial dashboard to include your own metrics
  2. Create a custom portfolio with different asset classes
  3. Build a pipeline for your specific reporting needs
  4. Experiment with complexity to understand generation times
  5. Track token usage across different document types

Resources

Was this page helpful?