Claude Cookbook

Building custom Skills for Claude

Create, deploy, and manage custom skills extending Claude with specialized organizational workflows.

Alex Notov
Alex Notov
@zealoushacker
Published on October 15, 2025
Was this page helpful?

Building Custom Skills for Claude

Learn how to create, deploy, and manage custom skills to extend Claude's capabilities with your organization's specialized knowledge and workflows.

Table of Contents

  1. Introduction & Setup
  2. Understanding Custom Skills Architecture
  3. Example 1: Financial Ratio Calculator
  4. Example 2: Company Brand Guidelines
  5. Example 3: Financial Modeling Suite
  6. Skill Management & Versioning
  7. Best Practices & Production Tips
  8. Troubleshooting

1. Introduction & Setup

What are Custom Skills?

Custom skills are specialized expertise packages you create to teach Claude your organization's unique workflows, domain knowledge, and best practices. Unlike Anthropic's pre-built skills (Excel, PowerPoint, PDF), custom skills allow you to:

  • Codify organizational knowledge - Capture your team's specific methodologies
  • Ensure consistency - Apply the same standards across all interactions
  • Automate complex workflows - Chain together multi-step processes
  • Maintain intellectual property - Keep proprietary methods secure

Key Benefits

BenefitDescription
Expertise at ScaleDeploy specialized knowledge to every Claude interaction
Version ControlTrack changes and roll back if needed
ComposabilityCombine multiple skills for complex tasks
PrivacyYour skills remain private to your organization

Prerequisites

Before starting, ensure you have:

Environment Setup

Let's set up our environment and import necessary libraries:

import os
import sys
from pathlib import Path
from typing import Any
# Add parent directory for imports
sys.path.insert(0, str(Path.cwd().parent))
from anthropic import Anthropic
from anthropic.lib import files_from_dir
from dotenv import load_dotenv
# Import our utilities
from file_utils import (
download_all_files,
extract_file_ids,
print_download_summary,
)
# We'll create skill_utils later in this notebook
# from skill_utils import (
# create_skill,
# list_skills,
# delete_skill,
# test_skill
# )
# Load environment variables
load_dotenv(Path.cwd().parent / ".env")
API_KEY = os.getenv("ANTHROPIC_API_KEY")
MODEL = os.getenv("ANTHROPIC_MODEL", "claude-sonnet-5-5")
if not API_KEY:
raise ValueError(
"ANTHROPIC_API_KEY not found. Copy ../.env.example to ../.env and add your API key."
)
# Initialize client (the Skills API is GA in SDK 2.x: client.skills needs no beta header)
client = Anthropic(api_key=API_KEY)
# Setup directories
SKILLS_DIR = Path.cwd().parent / "custom_skills"
OUTPUT_DIR = Path.cwd().parent / "outputs"
OUTPUT_DIR.mkdir(exist_ok=True)
print("✓ API key loaded")
print(f"✓ Using model: {MODEL}")
print(f"✓ Custom skills directory: {SKILLS_DIR}")
print(f"✓ Output directory: {OUTPUT_DIR}")
print("\n📝 Skills API ready for skill management")

2. Understanding Custom Skills Architecture

Skill Structure

Every custom skill follows this directory structure:

skill_name/
├── SKILL.md # REQUIRED: Instructions with YAML frontmatter
├── *.md # Optional: Any additional .md files (documentation, guides)
├── scripts/ # Optional: Executable code
│ ├── process.py
│ └── utils.js
└── resources/ # Optional: Templates, data files
└── template.xlsx

Important:

  • SKILL.md is the ONLY required file - everything else is optional
  • Multiple .md files allowed - You can have any number of markdown files in the top-level folder
  • All .md files are loaded - Not just SKILL.md and REFERENCE.md, but any .md file you include
  • Organize as needed - Use multiple .md files to structure complex documentation

📖 Read our engineering blog post on Equipping agents for the real world with Skills

Skills Are Not Just Markdown

Skills Can Include Scripts and Files

Skills can bundle various file types:

  • Markdown files: Instructions and documentation (SKILL.md, REFERENCE.md, etc.)
  • Scripts: Python, JavaScript, or other executable code for complex operations
  • Templates: Pre-built files that can be customized (Excel templates, document templates)
  • Resources: Supporting data files, configuration, or assets

SKILL.md Requirements

The SKILL.md file must include:

  1. YAML Frontmatter (name: 64 chars, description: 1024 chars)

    • name: Lowercase alphanumeric with hyphens (required)
    • description: Brief description of what the skill does (required)
  2. Instructions (markdown format)

    • Clear guidance for Claude
    • Examples of usage
    • Any constraints or rules
    • Recommended: Keep under 5,000 tokens

Additional Documentation Files

You can include multiple markdown files for better organization:

skill_name/
├── SKILL.md # Main instructions (required)
├── REFERENCE.md # API reference (optional)
├── EXAMPLES.md # Usage examples (optional)
├── TROUBLESHOOTING.md # Common issues (optional)
└── CHANGELOG.md # Version history (optional)

All .md files in the root directory will be available to Claude when the skill is loaded.

Bundled Files Example

Bundled Files in Skills

This example shows how Skills can bundle multiple files:

  • SKILL.md: Contains the main instructions with colors, typography, and sections
  • slide-decks.md: Additional documentation for specific use cases
  • Scripts and resources: Can be referenced and used during skill execution

Progressive Disclosure

Skills load in three stages to optimize token usage:

StageContentToken CostWhen Loaded
1. MetadataName & descriptionname: 64 chars, description: 1024 charsAlways visible
2. InstructionsAll .md files<5,000 tokens recommendedWhen relevant
3. ResourcesScripts & filesAs neededDuring execution

API Workflow

# 1. Create skill
skill = client.skills.create(
display_name="My Skill",
files=files_from_dir("path/to/skill")
)
# 2. Use in messages
response = client.beta.messages.create(
container={
"skills": [{
"type": "custom",
"skill_id": skill.id,
"version": "latest"
}]
},
# ... rest of message parameters
)

Best Practices

For detailed guidance on skill creation and best practices, see:

Create Skill Utility Functions

Let's create helper functions for skill management:

def create_skill(client: Anthropic, skill_path: str, display_name: str) -> dict[str, Any]:
"""
Create a new custom skill from a directory.
Args:
client: Anthropic client instance
skill_path: Path to skill directory
display_name: Human-readable skill name
Returns:
Dictionary with skill_id, version, and metadata
"""
try:
# Create skill using files_from_dir
skill = client.skills.create(display_name=display_name, files=files_from_dir(skill_path))
return {
"success": True,
"skill_id": skill.id,
"display_name": skill.display_name,
"latest_version_id": skill.latest_version_id,
"created_at": skill.created_at,
"source": skill.source,
}
except Exception as e:
return {"success": False, "error": str(e)}
def list_custom_skills(client: Anthropic) -> list[dict[str, Any]]:
"""
List all custom skills in the workspace.
Returns:
List of skill dictionaries
"""
try:
skills_response = client.skills.list(source="custom")
skills = []
for skill in skills_response.data:
skills.append(
{
"skill_id": skill.id,
"display_name": skill.display_name,
"latest_version_id": skill.latest_version_id,
"created_at": skill.created_at,
"updated_at": skill.updated_at,
}
)
return skills
except Exception as e:
print(f"Error listing skills: {e}")
return []
def delete_skill(client: Anthropic, skill_id: str) -> bool:
"""
Delete a custom skill and all its versions.
Args:
client: Anthropic client
skill_id: ID of skill to delete
Returns:
True if successful, False otherwise
"""
try:
# Deleting a skill also deletes all of its versions
client.skills.delete(skill_id)
return True
except Exception as e:
print(f"Error deleting skill: {e}")
return False
def test_skill(
client: Anthropic,
skill_id: str,
test_prompt: str,
model: str = "claude-sonnet-5-5",
) -> Any:
"""
Test a custom skill with a prompt.
Args:
client: Anthropic client
skill_id: ID of skill to test
test_prompt: Prompt to test the skill
model: Model to use for testing
Returns:
Response from Claude
"""
response = client.beta.messages.create(
model=model,
max_tokens=4096,
container={"skills": [{"type": "custom", "skill_id": skill_id, "version": "latest"}]},
tools=[{"type": "code_execution_20250825", "name": "code_execution"}],
messages=[{"role": "user", "content": test_prompt}],
betas=[
"code-execution-2025-08-25",
"files-api-2025-04-14",
"skills-2025-10-02",
],
)
return response
print("✓ Skill utility functions defined")
print(" - create_skill()")
print(" - list_custom_skills()")
print(" - delete_skill()")
print(" - test_skill()")

Check Existing Custom Skills

Let's see if any custom skills already exist in your workspace:

⚠️ Important: Clean Up Existing Skills Before Starting

If you're re-running this notebook, you may have skills from a previous session. Skills cannot have duplicate display titles, so you have three options:

  1. Delete existing skills (recommended for testing) - Clean slate approach
  2. Use different display titles - Add timestamps or version numbers to names
  3. Update existing skills with new versions - See Skill Management & Versioning section

Let's check for and optionally clean up existing skills:

# Check for existing skills that might conflict
existing_skills = list_custom_skills(client)
skill_titles_to_create = [
"Financial Ratio Analyzer",
"Corporate Brand Guidelines",
"Financial Modeling Suite",
]
conflicting_skills = []
if existing_skills:
print(f"Found {len(existing_skills)} existing custom skill(s):")
for skill in existing_skills:
print(f" - {skill['display_name']} (ID: {skill['skill_id']})")
if skill["display_name"] in skill_titles_to_create:
conflicting_skills.append(skill)
if conflicting_skills:
print(
f"\n⚠️ Found {len(conflicting_skills)} skill(s) that will conflict with this notebook:"
)
for skill in conflicting_skills:
print(f" - {skill['display_name']} (ID: {skill['skill_id']})")
print("\n" + "=" * 70)
print("To clean up these skills and start fresh, uncomment and run:")
print("=" * 70)
print("\n# UNCOMMENT THE LINES BELOW TO DELETE CONFLICTING SKILLS:")
print("# for skill in conflicting_skills:")
print("# if delete_skill(client, skill['skill_id']):")
print("# print(f\"✅ Deleted: {skill['display_name']}\")")
print("# else:")
print("# print(f\"❌ Failed to delete: {skill['display_name']}\")")
# for skill in conflicting_skills:
# if delete_skill(client, skill['skill_id']):
# print(f"✅ Deleted: {skill['display_name']}")
# else:
# print(f"❌ Failed to delete: {skill['display_name']}")
else:
print("\n✅ No conflicting skills found. Ready to proceed!")
else:
print("✅ No existing custom skills found. Ready to create new ones!")

3. Example 1: Financial Ratio Calculator

Let's create our first custom skill - a financial ratio calculator that can analyze company financial health.

Skill Overview

The Financial Ratio Calculator skill will:

  • Calculate key financial ratios (ROE, P/E, Current Ratio, etc.)
  • Interpret ratios with industry context
  • Generate formatted reports
  • Work with various data formats (CSV, JSON, text)

Upload the Financial Analyzer Skill

Now let's upload our financial analyzer skill to Claude:

# Upload the Financial Analyzer skill
financial_skill_path = SKILLS_DIR / "analyzing-financial-statements"
if financial_skill_path.exists():
print("Uploading Financial Analyzer skill...")
result = create_skill(client, str(financial_skill_path), "Financial Ratio Analyzer")
if result["success"]:
financial_skill_id = result["skill_id"]
print("✅ Skill uploaded successfully!")
print(f" Skill ID: {financial_skill_id}")
print(f" Version: {result['latest_version_id']}")
print(f" Created: {result['created_at']}")
else:
print(f"❌ Upload failed: {result['error']}")
if "already exists" in str(result["error"]) or "cannot reuse" in str(result["error"]):
print("\n💡 Solution: A skill with this name already exists.")
print(" Run the 'Clean Up Existing Skills' cell above to delete it first,")
print(" or change the display_name to something unique.")
else:
print(f"⚠️ Skill directory not found: {financial_skill_path}")
print(
"Please ensure the custom_skills directory contains the analyzing-financial-statements folder."
)

Test the Financial Analyzer Skill

Let's test the skill with sample financial data:

# Test the Financial Analyzer skill
if "financial_skill_id" in locals():
test_prompt = """
Calculate financial ratios for this company:
Income Statement:
- Revenue: $1,000M
- EBITDA: $200M
- Net Income: $120M
Balance Sheet:
- Total Assets: $2,000M
- Current Assets: $500M
- Current Liabilities: $300M
- Total Debt: $400M
- Shareholders Equity: $1,200M
Market Data:
- Share Price: $50
- Shares Outstanding: 100M
Please calculate key ratios and provide analysis.
"""
print("Testing Financial Analyzer skill...")
response = test_skill(client, financial_skill_id, test_prompt)
# Print response
for content in response.content:
if content.type == "text":
print(content.text)
else:
print("⚠️ Please upload the Financial Analyzer skill first (run the previous cell)")

4. Example 2: Company Brand Guidelines

Now let's create a skill that ensures all documents follow corporate brand standards.

Skill Overview

The Brand Guidelines skill will:

  • Apply consistent colors, fonts, and layouts
  • Ensure logo placement and usage
  • Maintain professional tone and messaging
  • Work across all document types (Excel, PowerPoint, PDF)
# Upload the Brand Guidelines skill
brand_skill_path = SKILLS_DIR / "applying-brand-guidelines"
if brand_skill_path.exists():
print("Uploading Brand Guidelines skill...")
result = create_skill(client, str(brand_skill_path), "Corporate Brand Guidelines")
if result["success"]:
brand_skill_id = result["skill_id"]
print("✅ Skill uploaded successfully!")
print(f" Skill ID: {brand_skill_id}")
print(f" Version: {result['latest_version_id']}")
else:
print(f"❌ Upload failed: {result['error']}")
if "already exists" in str(result["error"]) or "cannot reuse" in str(result["error"]):
print("\n💡 Solution: A skill with this name already exists.")
print(" Run the 'Clean Up Existing Skills' cell above to delete it first,")
print(" or change the display_name to something unique.")
else:
print(f"⚠️ Skill directory not found: {brand_skill_path}")

Test Brand Guidelines with Document Creation

Let's test the brand skill by creating a branded PowerPoint presentation:

# Test Brand Guidelines skill with PowerPoint creation
if "brand_skill_id" in locals():
# Combine brand skill with Anthropic's pptx skill
response = client.beta.messages.create(
model=MODEL,
max_tokens=4096,
container={
"skills": [
{"type": "custom", "skill_id": brand_skill_id, "version": "latest"},
{"type": "anthropic", "skill_id": "pptx", "version": "latest"},
]
},
tools=[{"type": "code_execution_20250825", "name": "code_execution"}],
messages=[
{
"role": "user",
"content": """Create a 3-slide PowerPoint presentation following Acme Corporation brand guidelines:
Slide 1: Title slide for "Q4 2025 Results"
Slide 2: Revenue Overview with a chart showing Q1-Q4 growth
Slide 3: Key Achievements (3 bullet points)
Apply all brand colors, fonts, and formatting standards.
""",
}
],
betas=[
"code-execution-2025-08-25",
"files-api-2025-04-14",
"skills-2025-10-02",
],
)
print("Response from Claude:")
for content in response.content:
if content.type == "text":
print(content.text[:500] + "..." if len(content.text) > 500 else content.text)
# Download generated file
file_ids = extract_file_ids(response)
if file_ids:
results = download_all_files(
client, response, output_dir=str(OUTPUT_DIR), prefix="branded_"
)
print_download_summary(results)
else:
print("⚠️ Please upload the Brand Guidelines skill first")

5. Example 3: Financial Modeling Suite

Let's create our most advanced skill - a comprehensive financial modeling suite for valuation and risk analysis.

Skill Overview

The Financial Modeling Suite skill provides:

  • DCF Valuation: Complete discounted cash flow models
  • Sensitivity Analysis: Test impact of variables on valuation
  • Monte Carlo Simulation: Risk modeling with probability distributions
  • Scenario Planning: Best/base/worst case analysis

This demonstrates a multi-file skill with complex calculations and professional-grade financial modeling.

Upload the Financial Modeling Suite

First, upload the financial modeling skill:

# Upload the Financial Modeling Suite skill
modeling_skill_path = SKILLS_DIR / "creating-financial-models"
if modeling_skill_path.exists():
print("Uploading Financial Modeling Suite skill...")
result = create_skill(client, str(modeling_skill_path), "Financial Modeling Suite")
if result["success"]:
modeling_skill_id = result["skill_id"]
print("✅ Skill uploaded successfully!")
print(f" Skill ID: {modeling_skill_id}")
print(f" Version: {result['latest_version_id']}")
print("\nThis skill includes:")
print(" - DCF valuation model (dcf_model.py)")
print(" - Sensitivity analysis framework (sensitivity_analysis.py)")
print(" - Monte Carlo simulation capabilities")
print(" - Scenario planning tools")
else:
print(f"❌ Upload failed: {result['error']}")
else:
print(f"⚠️ Skill directory not found: {modeling_skill_path}")
print(
"Please ensure the custom_skills directory contains the creating-financial-models folder."
)

Test the Financial Modeling Suite

Let's test the advanced modeling capabilities with a DCF valuation request:

# Test the Financial Modeling Suite with a DCF valuation
if "modeling_skill_id" in locals():
dcf_test_prompt = """
Perform a DCF valuation for TechCorp with the following data:
Historical Financials (Last 3 Years):
- Revenue: $500M, $600M, $750M
- EBITDA Margin: 25%, 27%, 30%
- CapEx: $50M, $55M, $60M
- Working Capital: 15% of revenue
Projections:
- Revenue growth: 20% for years 1-3, then declining to 5% by year 5
- EBITDA margin expanding to 35% by year 5
- Terminal growth rate: 3%
Market Assumptions:
- WACC: 10%
- Tax rate: 25%
- Current net debt: $200M
- Shares outstanding: 100M
Please create a complete DCF model with sensitivity analysis on WACC and terminal growth.
Generate an Excel file with the full model including:
1. Revenue projections
2. Free cash flow calculations
3. Terminal value
4. Enterprise value to equity value bridge
5. Sensitivity table
"""
print("Testing Financial Modeling Suite with DCF valuation...")
print("=" * 70)
print("\n⏱️ Note: Complex financial model generation may take 1-2 minutes.\n")
response = client.beta.messages.create(
model=MODEL,
max_tokens=4096,
container={
"skills": [
{"type": "custom", "skill_id": modeling_skill_id, "version": "latest"},
{"type": "anthropic", "skill_id": "xlsx", "version": "latest"},
]
},
tools=[{"type": "code_execution_20250825", "name": "code_execution"}],
messages=[{"role": "user", "content": dcf_test_prompt}],
betas=[
"code-execution-2025-08-25",
"files-api-2025-04-14",
"skills-2025-10-02",
],
)
# Print Claude's response
for content in response.content:
if content.type == "text":
# Print first 800 characters to keep output manageable
text = content.text
if len(text) > 800:
print(text[:800] + "\n\n[... Output truncated for brevity ...]")
else:
print(text)
# Download the DCF model if generated
file_ids = extract_file_ids(response)
if file_ids:
print("\n" + "=" * 70)
print("Downloading generated DCF model...")
results = download_all_files(
client, response, output_dir=str(OUTPUT_DIR), prefix="dcf_model_"
)
print_download_summary(results)
print("\n💡 Open the Excel file to explore the complete DCF valuation model!")
else:
print("⚠️ Please upload the Financial Modeling Suite skill first (run the previous cell)")

6. Skill Management & Versioning

Managing skills over time requires understanding versioning, updates, and lifecycle management.

Listing Your Skills

Get an overview of all custom skills in your workspace:

# List all your custom skills
my_skills = list_custom_skills(client)
if my_skills:
print(f"You have {len(my_skills)} custom skill(s):\n")
print("=" * 70)
for i, skill in enumerate(my_skills, 1):
print(f"\n{i}. {skill['display_name']}")
print(f" Skill ID: {skill['skill_id']}")
print(f" Current Version: {skill['latest_version_id']}")
print(f" Created: {skill['created_at']}")
if skill.get("updated_at"):
print(f" Last Updated: {skill['updated_at']}")
print("\n" + "=" * 70)
else:
print("No custom skills found in your workspace.")

Creating New Versions

Skills support versioning to maintain history and enable rollback. Let's make an enhancement to our Financial Analyzer skill and create a new version.

Step 1: Enhance the Financial Analyzer

We'll add healthcare industry benchmarks to make our skill more versatile. This is a real-world scenario where you'd expand a skill's capabilities based on user needs.

# Add healthcare industry benchmarks to the Financial Analyzer
# This demonstrates a realistic skill enhancement scenario
if "financial_skill_id" in locals():
# Read the current interpret_ratios.py file
interpret_file_path = SKILLS_DIR / "analyzing-financial-statements" / "interpret_ratios.py"
with open(interpret_file_path) as f:
content = f.read()
# Add healthcare benchmarks after the 'manufacturing' section
healthcare_benchmarks = """ },
'healthcare': {
'current_ratio': {'excellent': 2.3, 'good': 1.8, 'acceptable': 1.4, 'poor': 1.0},
'debt_to_equity': {'excellent': 0.3, 'good': 0.6, 'acceptable': 1.0, 'poor': 1.8},
'roe': {'excellent': 0.22, 'good': 0.16, 'acceptable': 0.11, 'poor': 0.07},
'gross_margin': {'excellent': 0.65, 'good': 0.45, 'acceptable': 0.30, 'poor': 0.20},
'pe_ratio': {'undervalued': 18, 'fair': 28, 'growth': 40, 'expensive': 55}
"""
# Find the position after manufacturing section and before the closing brace
insert_pos = content.find(" }\n }") # Find the end of the BENCHMARKS dict
if insert_pos != -1:
# Insert the healthcare benchmarks
new_content = content[:insert_pos] + healthcare_benchmarks + content[insert_pos:]
# Save the enhanced file
with open(interpret_file_path, "w") as f:
f.write(new_content)
print("✅ Enhanced Financial Analyzer with healthcare industry benchmarks")
print("\nChanges made:")
print(" - Added healthcare industry to BENCHMARKS")
print(" - Includes specific thresholds for:")
print(" • Current ratio (liquidity)")
print(" • Debt-to-equity (leverage)")
print(" • ROE (profitability)")
print(" • Gross margin")
print(" • P/E ratio (valuation)")
print("\n📝 Now we can create a new version of the skill with this enhancement!")
else:
print("⚠️ Could not find the correct position to insert healthcare benchmarks")
print("The file structure may have changed.")
else:
print("⚠️ Please upload the Financial Analyzer skill first (run cells in Section 3)")

Step 2: Create a New Version

Now that we've enhanced our skill, let's create a new version to track this change:

# Create a new version of the enhanced Financial Analyzer skill
def create_skill_version(client: Anthropic, skill_id: str, skill_path: str):
"""Create a new version of an existing skill."""
try:
version = client.skills.versions.create(skill_id=skill_id, files=files_from_dir(skill_path))
return {
"success": True,
"version_id": version.id,
"created_at": version.created_at,
}
except Exception as e:
return {"success": False, "error": str(e)}
# Create the new version with our healthcare enhancement
if "financial_skill_id" in locals():
print("Creating new version of Financial Analyzer with healthcare benchmarks...")
result = create_skill_version(
client, financial_skill_id, str(SKILLS_DIR / "analyzing-financial-statements")
)
if result["success"]:
print("✅ New version created successfully!")
print(f" Version ID: {result['version_id']}")
print(f" Created: {result['created_at']}")
print("\n📊 Version History:")
print(" Initial version: Original skill with tech, retail, financial, manufacturing")
print(f" {result['version_id']}: Enhanced with healthcare industry benchmarks")
else:
print(f"❌ Version creation failed: {result['error']}")
else:
print("⚠️ Please run the previous cells to upload the skill and make enhancements first")

Step 3: Test the New Version

Let's verify our enhancement works by analyzing a healthcare company:

# Test the enhanced skill with healthcare industry data
if "financial_skill_id" in locals():
healthcare_test_prompt = """
Analyze this healthcare company using the healthcare industry benchmarks:
Company: MedTech Solutions (Healthcare Industry)
Income Statement:
- Revenue: $800M
- EBITDA: $320M
- Net Income: $160M
Balance Sheet:
- Total Assets: $1,200M
- Current Assets: $400M
- Current Liabilities: $200M
- Total Debt: $300M
- Shareholders Equity: $700M
Market Data:
- Share Price: $75
- Shares Outstanding: 50M
Please calculate key ratios and provide healthcare-specific analysis.
"""
print("Testing enhanced Financial Analyzer with healthcare company...")
print("=" * 70)
response = test_skill(client, financial_skill_id, healthcare_test_prompt, MODEL)
# Print Claude's analysis
for content in response.content:
if content.type == "text":
# Print first 1000 characters to keep output manageable
text = content.text
if len(text) > 1000:
print(text[:1000] + "\n\n[... Output truncated for brevity ...]")
else:
print(text)
print(
"\n✅ The skill now recognizes 'healthcare' as an industry and applies specific benchmarks!"
)
else:
print("⚠️ Please run the previous cells to create the enhanced version first")

Cleanup: Managing Your Skills

When you're done testing or need to clean up your workspace, you can selectively remove skills. Let's review what we've created and provide options for cleanup:

# Comprehensive skill cleanup with detailed reporting
def review_and_cleanup_skills(client, dry_run=True):
"""
Review all skills and optionally clean up the ones created in this notebook.
Args:
client: Anthropic client
dry_run: If True, only show what would be deleted without actually deleting
"""
# Get all current skills
all_skills = list_custom_skills(client)
# Skills we created in this notebook
notebook_skill_names = [
"Financial Ratio Analyzer",
"Corporate Brand Guidelines",
"Financial Modeling Suite",
]
# Track skills created by this notebook
notebook_skills = []
other_skills = []
for skill in all_skills:
if skill["display_name"] in notebook_skill_names:
notebook_skills.append(skill)
else:
other_skills.append(skill)
print("=" * 70)
print("SKILL INVENTORY REPORT")
print("=" * 70)
print(f"\nTotal custom skills in workspace: {len(all_skills)}")
if notebook_skills:
print(f"\n📚 Skills created by this notebook ({len(notebook_skills)}):")
for skill in notebook_skills:
print(f" • {skill['display_name']}")
print(f" ID: {skill['skill_id']}")
print(f" Version: {skill['latest_version_id']}")
print(f" Created: {skill['created_at']}")
else:
print("\n✅ No skills from this notebook found")
if other_skills:
print(f"\n🔧 Other skills in workspace ({len(other_skills)}):")
for skill in other_skills:
print(f" • {skill['display_name']} ({skill['latest_version_id']})")
# Cleanup options
if notebook_skills:
print("\n" + "=" * 70)
print("CLEANUP OPTIONS")
print("=" * 70)
if dry_run:
print("\n🔍 DRY RUN MODE - No skills will be deleted")
print("\nTo delete the notebook skills, uncomment and run:")
print("-" * 40)
print("# review_and_cleanup_skills(client, dry_run=False)")
print("-" * 40)
print("\nThis would delete:")
for skill in notebook_skills:
print(f" • {skill['display_name']}")
else:
print("\n⚠️ DELETION MODE - Skills will be permanently removed")
print("\nDeleting notebook skills...")
success_count = 0
for skill in notebook_skills:
if delete_skill(client, skill["skill_id"]):
print(f" ✅ Deleted: {skill['display_name']}")
success_count += 1
else:
print(f" ❌ Failed to delete: {skill['display_name']}")
print(f"\n📊 Cleanup complete: {success_count}/{len(notebook_skills)} skills deleted")
return {
"total_skills": len(all_skills),
"notebook_skills": len(notebook_skills),
"other_skills": len(other_skills),
"notebook_skill_ids": [s["skill_id"] for s in notebook_skills],
}
# Run the review (in dry-run mode by default)
print("Reviewing your custom skills workspace...")
cleanup_summary = review_and_cleanup_skills(client, dry_run=True)
# Store skill IDs for potential cleanup
if cleanup_summary["notebook_skill_ids"]:
skills_to_cleanup = cleanup_summary["notebook_skill_ids"]
print(f"\n💡 Tip: {len(skills_to_cleanup)} skill(s) can be cleaned up when you're done testing")
# UNCOMMENT THE LINE BELOW TO ACTUALLY DELETE THE NOTEBOOK SKILLS:
# review_and_cleanup_skills(client, dry_run=False)

7. Best Practices & Production Tips

Skill Design Principles

  1. Single Responsibility: Each skill should focus on one area of expertise
  2. Clear Documentation: SKILL.md should be comprehensive yet concise
  3. Error Handling: Scripts should handle edge cases gracefully
  4. Version Control: Use Git to track skill changes
  5. Testing: Always test skills before production deployment

Directory Structure Best Practices

custom_skills/
├── financial_analyzer/ # Single purpose, clear naming
│ ├── SKILL.md # Under 5,000 tokens
│ ├── scripts/ # Modular Python/JS files
│ └── tests/ # Unit tests for scripts
├── brand_guidelines/ # Organizational standards
│ ├── SKILL.md
│ ├── REFERENCE.md # Additional documentation
│ └── assets/ # Logos, templates

Performance Optimization

StrategyImpactImplementation
Minimal FrontmatterFaster skill discoveryname: 64 chars, description: 1024 chars
Lazy LoadingReduced token usageReference files only when needed
Skill CompositionAvoid duplicationCombine skills vs. mega-skill
CachingFaster responsesReuse skill containers

Security Considerations

  • API Keys: Never hardcode credentials in skills
  • Data Privacy: Don't include sensitive data in skill files
  • Access Control: Skills are workspace-specific
  • Validation: Sanitize inputs in scripts
  • Audit Trail: Log skill usage for compliance

Next Steps

🎉 Congratulations! You've learned how to create, deploy, and manage custom skills for Claude.

What You've Learned

  • ✅ Custom skill architecture and requirements
  • ✅ Creating skills with SKILL.md and Python scripts
  • ✅ Uploading skills via the API
  • ✅ Combining custom and Anthropic skills
  • ✅ Best practices for production deployment
  • ✅ Troubleshooting common issues

Continue Your Journey

  1. Experiment: Modify the example skills for your use cases
  2. Build: Create skills for your organization's workflows
  3. Optimize: Monitor token usage and performance
  4. Share: Document your skills for team collaboration

Resources

Skill Ideas to Try

  • 📊 Data Pipeline: ETL workflows with validation
  • 📝 Document Templates: Contracts, proposals, reports
  • 🔍 Code Review: Style guides and best practices
  • 📈 Analytics Dashboard: KPI tracking and visualization
  • 🤖 Automation Suite: Repetitive task workflows

Happy skill building! 🚀

Was this page helpful?