Claude Cookbook

Transcribe an audio file with Deepgram & use Anthropic to prepare interview questions!

Transcribe audio with Deepgram and generate interview questions using Claude for preparation.

john-vajda
john-vajda
@jpvajda
Published on April 10, 2024
Was this page helpful?

Transcribe an audio file with Deepgram & use Anthropic to prepare interview questions!

Make a copy of this notebook into your own drive, and follow the instructions below! 🥳🥳🥳


Get started:

Running the following three cells will allow you to transcribe any audio you wish. The comments below point out the variables you can manipulate to modify your output as you wish.

Before running this notebook, you'll need to have a couple audio URLs to transcribe. You can use any audio files you wish.

And by the way, if you haven't yet signed up for Deepgram, check out this link here: https://dpgr.am/prerecorded-notebook-signup

Step 1: Dependencies

Run this cell to download all necessary dependencies.

Note: You can run a cell by clicking the play button on the left or by clicking on the cell and pressing shift+ENTER at the same time. (Or shift + return on Mac).

%pip install requests ffmpeg-python
%pip install deepgram-sdk --upgrade
%pip install requests
%pip install anthropic

Step 2: Audio URL files

Find some audio files hosted on a server so you can use this notebook. OR An example file is provided by Deepgram is code below.

# Have you completed Step 2 above? 👀
# Do you see your audio file in the folder on the left? 📂

Step 3: Transcription

Fill in the following variables:

  • DG_KEY = Your personal Deepgram API key
  • AUDIO_FILE_URL = a URL for an audio file you wish to transcribe.

Now run the cell! (Shift + Enter)


And by the way, if you're already a Deepgram user, and you're getting an error in this cell the most common fixes are:

  1. You may need to update your installation of the deepgram-sdk.
  2. You may need to check how many credits you have left in your Deepgram account.
import requests
from deepgram import DeepgramClient, FileSource, PrerecordedOptions
# Deepgram API key
DG_KEY = "🔑🔑🔑 Your API Key here! 🔑🔑🔑"
# URL of the audio file
AUDIO_FILE_URL = "https://static.deepgram.com/examples/nasa-spacewalk-interview.wav"
# Path to save the transcript JSON file
TRANSCRIPT_FILE = "transcript.json"
def main():
try:
# STEP 1: Create a Deepgram client using the API key
deepgram = DeepgramClient(DG_KEY)
# Download the audio file from the URL
response = requests.get(AUDIO_FILE_URL, timeout=60)
if response.status_code == 200:
buffer_data = response.content
else:
print("Failed to download audio file")
return
payload: FileSource = {
"buffer": buffer_data,
}
# STEP 2: Configure Deepgram options for audio analysis
options = PrerecordedOptions(
model="nova-2",
smart_format=True,
)
# STEP 3: Call the transcribe_file method with the text payload and options
response = deepgram.listen.prerecorded.v("1").transcribe_file(payload, options)
# STEP 4: Write the response JSON to a file
with open(TRANSCRIPT_FILE, "w") as transcript_file:
transcript_file.write(response.to_json(indent=4))
print("Transcript JSON file generated successfully.")
except Exception as e:
print(f"Exception: {e}")
if __name__ == "__main__":
main()

If the cell above succeeds, you should see JSON output file(s) in the content directory. Note: There may be a small delay between when the cell finishes running and when the JSON file actually appears. This is normal. Just wait a few moments for the file(s) to appear.

Step 4: Check out your transcription

The function below parses the output JSON and prints out the transcription of one of the files you just transcribed! (Make sure the file you're trying to examine is indeed already loaded into the content directory.)

Set the OUTPUT variable to the name of the file you wish to see the transcription of.

Then run this cell (Shift+Enter) to see a sentence-by-sentence transcription of your audio!

import json
# Set this variable to the path of the output file you wish to read
OUTPUT = "transcript.json"
# The JSON is loaded with information, but if you just want to read the
# transcript, run the code below!
def print_transcript(transcription_file):
with open(transcription_file) as file:
data = json.load(file)
result = data["results"]["channels"][0]["alternatives"][0]["transcript"]
result = result.split(".")
for sentence in result:
print(sentence + ".")
print_transcript(OUTPUT)

If the cell above succeeds you should see a plain text version of your audio transcription.

Step 5: Prepare Interview Questions using Anthropic

Now we can send off our transcript to Anthropic for analysis to help us prepare some interview questions. Run the cell below (Shift+Enter) to get a suggested set of interview questions provided by Anthropic based on your audio transcript above.

import json
import anthropic
transcription_file = "transcript.json"
# Function to get the transcript from the JSON file
def get_transcript(transcription_file):
with open(transcription_file) as file:
data = json.load(file)
result = data["results"]["channels"][0]["alternatives"][0]["transcript"]
return result
# Load the transcript from the JSON file
message_text = get_transcript(transcription_file)
# Initialize the Claude API client
client = anthropic.Anthropic(
# Defaults to os.environ.get("ANTHROPIC_API_KEY")
# Claude API key
api_key="🔑🔑🔑 Your API Key here! 🔑🔑🔑"
)
# Prepare the text for the API request
formatted_messages = [{"role": "user", "content": message_text}]
# Generate thoughtful, open-ended interview questions
response = client.messages.create(
model="claude-opus-5-5",
max_tokens=1000,
system="Your task is to generate a series of thoughtful, open-ended questions for an interview based on the given context. The questions should be designed to elicit insightful and detailed responses from the interviewee, allowing them to showcase their knowledge, experience, and critical thinking skills. Avoid yes/no questions or those with obvious answers. Instead, focus on questions that encourage reflection, self-assessment, and the sharing of specific examples or anecdotes.",
messages=formatted_messages,
)
# Print the generated questions
# Join the text of each TextBlock into a single string
content = "".join(block.text for block in response.content if block.type == "text")
# Split the content by '\n\n'
parts = content.split("\n\n")
# Print each part with an additional line break
for part in parts:
print(part)
print("\n")

If this cell succeeded you should see a list of interview questions based on your original audio file. Now you can transcribe audio with Deepgram and use Anthropic to get a set of interview questions.

Was this page helpful?