Claude Cookbook

Low latency voice assistant with ElevenLabs

Build a low-latency voice assistant using ElevenLabs for speech-to-text and text-to-speech combined with Claude.

Adriaan Engelbrecht
Adriaan Engelbrecht
@Adriaan-ANT
Published on November 24, 2025
Was this page helpful?

Low Latency Voice Assistant with ElevenLabs and Claude

This notebook demonstrates how to build a low-latency voice assistant using ElevenLabs for speech-to-text and text-to-speech, combined with Claude for intelligent responses. We'll measure the performance gains from streaming responses to minimize latency.

In this notebook, we will demonstrate how to:

  1. Convert text to speech using ElevenLabs TTS
  2. Transcribe audio using ElevenLabs speech-to-text
  3. Generate responses with Claude
  4. Optimize latency using Claude's streaming API

Installation

First, install the required dependencies:

%pip install --upgrade pip
%pip install -r requirements.txt

Imports

Import the necessary libraries for ElevenLabs integration, Claude API access, and audio playback:

import io
import os
import time
import anthropic
import elevenlabs
from dotenv import load_dotenv
from IPython.display import Audio

API Keys

Set up your API keys for both ElevenLabs and Anthropic.

Setup Instructions:

  1. Copy .env.example to .env in this directory
  2. Edit .env and add your actual API keys:

The keys will be automatically loaded from the .env file.

# Load environment variables from .env file
load_dotenv()
ELEVENLABS_API_KEY = os.getenv("ELEVENLABS_API_KEY")
ANTHROPIC_API_KEY = os.getenv("ANTHROPIC_API_KEY")

Initialize Clients

Create client instances for both ElevenLabs and Anthropic services:

assert ELEVENLABS_API_KEY is not None, (
"ERROR: ELEVENLABS_API_KEY not found. Please copy .env.example to .env and add your API keys."
)
assert ANTHROPIC_API_KEY is not None, (
"ERROR: ANTHROPIC_API_KEY not found. Please copy .env.example to .env and add your API keys."
)
elevenlabs_client = elevenlabs.ElevenLabs(
api_key=ELEVENLABS_API_KEY, base_url="https://api.elevenlabs.io"
)
anthropic_client = anthropic.Anthropic(api_key=ANTHROPIC_API_KEY)

List Available Models and Voices

Explore the available ElevenLabs models and voices. We'll automatically select the first available voice for the assistant's responses:

print("Available Models and Voices:\n")
for model in elevenlabs_client.models.list():
print(f"{model.name}: {model.model_id}")
print()
voices = elevenlabs_client.voices.search().voices
for voice in voices:
print(f"{voice.name}: {voice.voice_id}")
# Select the first voice for assistant responses
selected_voice = voices[0]
VOICE_ID = selected_voice.voice_id
print(f"\nSelected voice: {selected_voice.name} with ID: {VOICE_ID}")
Available Models and Voices:

Eleven v3 (alpha): eleven_v3
Eleven Multilingual v2: eleven_multilingual_v2
Eleven Flash v2.5: eleven_flash_v2_5
Eleven Turbo v2.5: eleven_turbo_v2_5
Eleven Turbo v2: eleven_turbo_v2
Eleven Flash v2: eleven_flash_v2
Eleven Multilingual v1: eleven_multilingual_v1
Eleven English v1: eleven_monolingual_v1
Eleven English v2: eleven_english_sts_v2
Eleven Multilingual v2: eleven_multilingual_sts_v2

Rachel: 21m00Tcm4TlvDq8ikWAM
Drew: 29vD33N1CtxCmqQRPOHJ
Clyde: 2EiwWnXFnvU5JabPnv8n
Paul: 5Q0t7uMcjvnagumLfvZi
Aria: 9BWtsMINqrJLrRacOk9x
Domi: AZnzlk1XvdvUeBnXmlld
Dave: CYw3kZ02Hs0563khs1Fj
Roger: CwhRBWXzGAHq8TQ4Fs17
Fin: D38z5RcWu1voky8WS1ja
Sarah: EXAVITQu4vr4xnSDxMaL

Selected voice: Rachel with ID: 21m00Tcm4TlvDq8ikWAM

Generate Input Audio

Create a sample audio file using ElevenLabs text-to-speech. This will simulate user input for our voice assistant:

audio = elevenlabs_client.text_to_speech.convert(
voice_id=VOICE_ID, # Use the dynamically selected voice
output_format="mp3_44100_128",
model_id="eleven_v3",
text="Hello, Claude. ",
)
audio_data = io.BytesIO()
for chunk in audio:
audio_data.write(chunk)
Audio(audio_data.getvalue())
<IPython.lib.display.Audio object>

Speech Transcription

Transcribe the audio input using ElevenLabs' speech-to-text model. We'll measure the transcription latency:

audio_data.seek(0)
start_time = time.time()
transcription = elevenlabs_client.speech_to_text.convert(file=audio_data, model_id="scribe_v1")
end_time = time.time()
transcription_time = end_time - start_time
print(f"Transcribed text: {transcription.text}")
print(f"Transcription time: {transcription_time:.2f} seconds")
Transcribed text: Hello, Claude.
Transcription time: 0.54 seconds

Get a Response from Claude

Send the transcribed text to Claude and measure the response time. We're using claude-haiku-5-5 with effort: "low" for fast, high-quality responses:

start_time = time.time()
message = anthropic_client.messages.create(
model="claude-haiku-5-5",
max_tokens=1000,
output_config={"effort": "low"},
messages=[{"role": "user", "content": transcription.text}],
)
end_time = time.time()
non_streaming_response_time = end_time - start_time
print("".join(b.text for b in message.content if b.type == "text"))
print(f"\nResponse time: {non_streaming_response_time:.2f} seconds")
Hello! It's nice to meet you. How can I help you today?

Response time: 1.03 seconds

Optimize with Streaming

Improve response latency by using Claude's streaming API. This allows us to receive the first tokens much faster, significantly reducing perceived latency:

start_time = time.time()
first_token_time = None
claude_full_response = ""
with anthropic_client.messages.stream(
model="claude-haiku-5-5",
max_tokens=1000,
output_config={"effort": "low"},
messages=[{"role": "user", "content": transcription.text}],
) as stream:
for text in stream.text_stream:
claude_full_response += text
print(text, end="", flush=True)
if first_token_time is None:
first_token_time = time.time()
streaming_time_to_first_token = first_token_time - start_time
print(
f"\n\nStreaming time to first token: {streaming_time_to_first_token:.2f} seconds - reducing perceived latency by {(non_streaming_response_time - streaming_time_to_first_token) * 100 / non_streaming_response_time:.2f}%"
)
Hello! It's nice to meet you. How can I help you today?

Streaming time to first token: 0.71 seconds - reducing perceived latency by 30.71%

Text to speech. Similar to above, we can stream the response to reduce the silence.

start_time = time.time()
first_audio_chunk_time = None
audio_buffer = io.BytesIO()
audio_generator = elevenlabs_client.text_to_speech.stream(
voice_id=VOICE_ID,
output_format="mp3_44100_128",
text=claude_full_response,
model_id="eleven_turbo_v2_5",
)
for chunk in audio_generator:
if first_audio_chunk_time is None:
first_audio_chunk_time = time.time()
audio_buffer.write(chunk)
streaming_tts_time_to_first_chunk = first_audio_chunk_time - start_time
print(f"Streaming TTS time to first audio chunk: {streaming_tts_time_to_first_chunk:.2f} seconds")
Audio(audio_buffer.getvalue())
Streaming TTS time to first audio chunk: 0.39 seconds

<IPython.lib.display.Audio object>

Streaming Claude Directly to TTS (Sentence-by-Sentence)

We've optimized Claude's streaming and TTS separately, but can we combine them? Let's stream Claude's response and synthesize audio as soon as we have complete sentences.

This approach detects sentence boundaries (using punctuation like ., !, ?) and immediately sends each sentence to TTS, further reducing latency.

import re
sentence_pattern = re.compile(r"[.!?]+")
sentence_buffer = ""
audio_chunks = []
start_time = time.time()
first_audio_time = None
with anthropic_client.messages.stream(
model="claude-haiku-5-5",
max_tokens=1000,
output_config={"effort": "low"},
messages=[{"role": "user", "content": transcription.text}],
) as stream:
for text in stream.text_stream:
print(text, end="", flush=True)
sentence_buffer += text
if sentence_pattern.search(sentence_buffer):
sentences = sentence_pattern.split(sentence_buffer)
# Process all complete sentences (all but the last element)
for i in range(len(sentences) - 1):
complete_sentence = sentences[i].strip()
if complete_sentence:
audio_gen = elevenlabs_client.text_to_speech.stream(
voice_id=VOICE_ID,
output_format="mp3_44100_128", # Free tier format
text=complete_sentence,
model_id="eleven_turbo_v2_5",
)
sentence_audio = io.BytesIO()
for chunk in audio_gen:
if first_audio_time is None:
first_audio_time = time.time()
sentence_audio.write(chunk)
audio_chunks.append(sentence_audio.getvalue())
sentence_buffer = sentences[-1]
if sentence_buffer.strip():
audio_gen = elevenlabs_client.text_to_speech.stream(
voice_id=VOICE_ID,
output_format="mp3_44100_128",
text=sentence_buffer.strip(),
model_id="eleven_turbo_v2_5",
)
sentence_audio = io.BytesIO()
for chunk in audio_gen:
sentence_audio.write(chunk)
audio_chunks.append(sentence_audio.getvalue())
sentence_streaming_time_to_first_audio = first_audio_time - start_time
print(f"\n\nTime to first audio: {sentence_streaming_time_to_first_audio:.2f} seconds")
combined_pcm = b"".join(audio_chunks)
Audio(combined_pcm)
Hello! It's nice to meet you. How can I help you today?

Time to first audio: 1.48 seconds

<IPython.lib.display.Audio object>

The Problem: Disconnected Audio

While this approach achieves excellent latency, there's a quality issue. Each sentence is synthesized independently, which causes the audio to sound disconnected and unnatural. The prosody (rhythm, stress, intonation) doesn't flow smoothly between sentences.

This happens because the TTS model doesn't have context about what comes next, so each sentence is treated as a standalone utterance.

WebSocket Streaming: The Best of Both Worlds

ElevenLabs offers a WebSocket API that solves this problem perfectly. Instead of waiting for complete sentences, we can stream text chunks directly to the TTS engine as they arrive from Claude.

The WebSocket API:

  • Accepts streaming text input (no sentence buffering needed)
  • Maintains context across chunks for natural prosody
  • Returns audio chunks as soon as they're ready
  • Achieves the lowest possible latency with the best audio quality

Let's implement this ultimate optimization:

Building a Production Voice Assistant

The techniques demonstrated in this notebook provide the foundation for building a real-time voice assistant. The WebSocket streaming approach minimizes latency while maintaining natural audio quality.

Key Implementation Challenges

When building a production system, you'll need to solve several additional challenges beyond the basic streaming:

  1. Continuous Audio Playback: Audio chunks must play seamlessly without gaps or crackling. This requires careful buffer management and pre-buffering strategies.

  2. Microphone Input: Real-time recording from the microphone with proper handling of audio formats and sample rates.

  3. Conversation State: Maintaining conversation history across turns so Claude can reference previous context.

  4. Audio Quality: Converting between different audio formats (PCM, WAV) and avoiding artifacts from encoding.

Complete Implementation

We've built a complete voice assistant script that demonstrates all these techniques:

stream_voice_assistant_websocket.py - A production-ready conversational voice assistant featuring:

  • Microphone recording with Enter-to-stop control
  • ElevenLabs speech-to-text transcription
  • Claude streaming with conversation history
  • WebSocket-based TTS with minimal latency
  • Custom audio queue for gapless playback
  • Continuous conversation loop

Run the script to experience a fully functional voice assistant:

python stream_voice_assistant_websocket.py

This demonstrates how the streaming optimizations from this notebook translate into a real-world application with production-quality audio handling.

Was this page helpful?