Claude Cookbook

RAG pipeline with LlamaIndex

Build basic RAG pipeline with LlamaIndex for document retrieval and question answering.

Ravi Theja
Ravi Theja
@ravi03071991
Published on March 1, 2024
Was this page helpful?

RAG Pipeline with LlamaIndex

In this notebook we will look into building Basic RAG Pipeline with LlamaIndex. The pipeline has following steps.

  1. Setup LLM and Embedding Model.
  2. Download Data.
  3. Load Data.
  4. Index Data.
  5. Create Query Engine.
  6. Querying.

Installation

%pip install llama-index
%pip install llama-index-llms-anthropic
%pip install llama-index-embeddings-huggingface

Setup API Keys

import os
os.environ["ANTHROPIC_API_KEY"] = "YOUR Claude API KEY"

Setup LLM and Embedding model

We will use Anthropic's Claude Opus 5.5 model.

from llama_index.embeddings.huggingface import HuggingFaceEmbedding
from llama_index.llms.anthropic import Anthropic
llm = Anthropic(model="claude-opus-5-5")
embed_model = HuggingFaceEmbedding(model_name="BAAI/bge-base-en-v1.5")
config.json:   0%|          | 0.00/777 [00:00<?, ?B/s]
model.safetensors:   0%|          | 0.00/438M [00:00<?, ?B/s]
tokenizer_config.json:   0%|          | 0.00/366 [00:00<?, ?B/s]
vocab.txt:   0%|          | 0.00/232k [00:00<?, ?B/s]
tokenizer.json:   0%|          | 0.00/711k [00:00<?, ?B/s]
special_tokens_map.json:   0%|          | 0.00/125 [00:00<?, ?B/s]
from llama_index.core import Settings
Settings.llm = llm
Settings.embed_model = embed_model
Settings.chunk_size = 512

Download Data

!mkdir -p 'data/paul_graham/'
!wget 'https://raw.githubusercontent.com/run-llama/llama_index/main/docs/examples/data/paul_graham/paul_graham_essay.txt' -O 'data/paul_graham/paul_graham_essay.txt'
--2024-03-08 06:51:30--  https://raw.githubusercontent.com/run-llama/llama_index/main/docs/examples/data/paul_graham/paul_graham_essay.txt
Resolving raw.githubusercontent.com (raw.githubusercontent.com)... 185.199.109.133, 185.199.108.133, 185.199.110.133, ...
Connecting to raw.githubusercontent.com (raw.githubusercontent.com)|185.199.109.133|:443... connected.
HTTP request sent, awaiting response... 200 OK
Length: 75042 (73K) [text/plain]
Saving to: ‘data/paul_graham/paul_graham_essay.txt’

data/paul_graham/pa 100%[===================>]  73.28K  --.-KB/s    in 0.002s  

2024-03-08 06:51:30 (34.6 MB/s) - ‘data/paul_graham/paul_graham_essay.txt’ saved [75042/75042]
from llama_index.core import (
SimpleDirectoryReader,
VectorStoreIndex,
)

Load Data

documents = SimpleDirectoryReader("./data/paul_graham").load_data()

Index Data

index = VectorStoreIndex.from_documents(
documents,
)

Create Query Engine

query_engine = index.as_query_engine(similarity_top_k=3)

Test Query

response = query_engine.query("What did author do growing up?")
print(response)
Based on the information provided, the author worked on two main things outside of school before college: writing and programming.

For writing, he wrote short stories as a beginning writer, though he felt they were awful, with hardly any plot and just characters with strong feelings.

In terms of programming, in 9th grade he tried writing his first programs on an IBM 1401 computer that his school district used. He and his friend got permission to use it, programming in an early version of Fortran using punch cards. However, he had difficulty figuring out what to actually do with the computer at that stage given the limited inputs available.
Was this page helpful?