Claude Cookbook

Multi-document agents

Build RAG for large document collections using DocumentAgents with ReAct Agent pattern.

Ravi Theja
Ravi Theja
@ravi03071991
Published on March 2, 2024
Was this page helpful?

Multi-Document Agents

In this notebook we will look into Building RAG when you have a large number of documents using DocumentAgents concept with ReAct Agent.

Installation

%pip install llama-index
%pip install llama-index-llms-anthropic
%pip install llama-index-embeddings-huggingface

Set Logging

# NOTE: This is ONLY necessary in jupyter notebook.
# Details: Jupyter runs an event-loop behind the scenes.
# This results in nested event-loops when we start an event-loop to make async queries.
# This is normally not allowed, we use nest_asyncio to allow it for convenience.
import nest_asyncio
nest_asyncio.apply()
import logging
import sys
# Set up the root logger
logger = logging.getLogger()
logger.setLevel(logging.INFO) # Set logger level to INFO
# Clear out any existing handlers
logger.handlers = []
# Set up the StreamHandler to output to sys.stdout (Colab's output)
handler = logging.StreamHandler(sys.stdout)
handler.setLevel(logging.INFO) # Set handler level to INFO
# Add the handler to the logger
logger.addHandler(handler)
from IPython.display import HTML, display

Set Claude API Key

import os
os.environ["ANTHROPIC_API_KEY"] = "YOUR Claude API KEY"

Set LLM and Embedding model

We will use Anthropic's Claude Opus 5.5 LLM.

from llama_index.embeddings.huggingface import HuggingFaceEmbedding
from llama_index.llms.anthropic import Anthropic
llm = Anthropic(model="claude-opus-5-5")
embed_model = HuggingFaceEmbedding(model_name="BAAI/bge-base-en-v1.5")
from llama_index.core import Settings
Settings.llm = llm
Settings.embed_model = embed_model
Settings.chunk_size = 512

Download Documents

We will use Wikipedia pages of Toronto, Seattle, Chicago, Boston, Houston cities and build RAG pipeline.

wiki_titles = ["Toronto", "Seattle", "Chicago", "Boston", "Houston"]
from pathlib import Path
import requests
for title in wiki_titles:
response = requests.get(
"https://en.wikipedia.org/w/api.php",
params={
"action": "query",
"format": "json",
"titles": title,
"prop": "extracts",
# 'exintro': True,
"explaintext": True,
},
timeout=30,
).json()
page = next(iter(response["query"]["pages"].values()))
wiki_text = page["extract"]
data_path = Path("data")
if not data_path.exists():
Path.mkdir(data_path)
with open(data_path / f"{title}.txt", "w") as fp:
fp.write(wiki_text)

Load Document

# Load all wiki documents
from llama_index.core import SimpleDirectoryReader
city_docs = {}
for wiki_title in wiki_titles:
city_docs[wiki_title] = SimpleDirectoryReader(
input_files=[f"data/{wiki_title}.txt"]
).load_data()

Build ReAct Agent for each city

from llama_index.core import SummaryIndex, VectorStoreIndex
from llama_index.core.agent import ReActAgent
from llama_index.core.tools import QueryEngineTool, ToolMetadata
# Build agents dictionary
agents = {}
for wiki_title in wiki_titles:
# build vector index
vector_index = VectorStoreIndex.from_documents(
city_docs[wiki_title],
)
# build summary index
summary_index = SummaryIndex.from_documents(
city_docs[wiki_title],
)
# define query engines
vector_query_engine = vector_index.as_query_engine()
summary_query_engine = summary_index.as_query_engine()
# define tools
query_engine_tools = [
QueryEngineTool(
query_engine=vector_query_engine,
metadata=ToolMetadata(
name="vector_tool",
description=(f"Useful for retrieving specific context from {wiki_title}"),
),
),
QueryEngineTool(
query_engine=summary_query_engine,
metadata=ToolMetadata(
name="summary_tool",
description=(f"Useful for summarization questions related to {wiki_title}"),
),
),
]
# build agent
agent = ReActAgent.from_tools(
query_engine_tools,
llm=llm,
verbose=True,
)
agents[wiki_title] = agent

Define IndexNode for each of these Agents

from llama_index.core.schema import IndexNode
# define top-level nodes
objects = []
for wiki_title in wiki_titles:
# define index node that links to these agents
wiki_summary = (
f"This content contains Wikipedia articles about {wiki_title}. Use"
" this index if you need to lookup specific facts about"
f" {wiki_title}.\nDo not use this index if you want to analyze"
" multiple cities."
)
node = IndexNode(text=wiki_summary, index_id=wiki_title, obj=agents[wiki_title])
objects.append(node)

Define Top-Level Retriever to choose an Agent

vector_index = VectorStoreIndex(
objects=objects,
)
query_engine = vector_index.as_query_engine(similarity_top_k=1, verbose=True)

Test Queries

Should choose a vector tool/ summary tool for a specific agent based on the query.

# should use Toronto agent -> vector tool
response = query_engine.query("What is the population of Toronto?")
Retrieval entering Toronto: ReActAgent
Retrieving from object ReActAgent with query What is the population of Toronto?
HTTP Request: POST https://api.anthropic.com/v1/messages "HTTP/1.1 200 OK"
Thought: I need to use a tool to help me answer the question.
Action: vector_tool
Action Input: {'input': 'What is the population of Toronto?'}
HTTP Request: POST https://api.anthropic.com/v1/messages "HTTP/1.1 200 OK"
Observation: According to the context information, the population of Toronto in 2021 was 2,794,356, making it the fourth-most populous city in North America.
HTTP Request: POST https://api.anthropic.com/v1/messages "HTTP/1.1 200 OK"
Thought: I can answer without using any more tools.
Answer: According to the information provided, the population of Toronto in 2021 was 2,794,356, making it the fourth-most populous city in North America.
HTTP Request: POST https://api.anthropic.com/v1/messages "HTTP/1.1 200 OK"
display(HTML(f'<p style="font-size:20px">{response.response}</p>'))
<IPython.core.display.HTML object>
# should use Houston agent -> vector tool
response = query_engine.query("Who and when was Houston founded?")
Retrieval entering Houston: ReActAgent
Retrieving from object ReActAgent with query Who and when was Houston founded?
HTTP Request: POST https://api.anthropic.com/v1/messages "HTTP/1.1 200 OK"
Thought: I need to use a tool to help me answer the question about who founded Houston and when it was founded.
Action: vector_tool
Action Input: {'input': 'Who founded Houston and when was it founded?'}
HTTP Request: POST https://api.anthropic.com/v1/messages "HTTP/1.1 200 OK"
Observation: Houston was founded by land investors on August 30, 1836, at the confluence of Buffalo Bayou and White Oak Bayou, a point now known as Allen's Landing. The city was incorporated on June 5, 1837 and named after former General Sam Houston, who was president of the Republic of Texas at the time.
HTTP Request: POST https://api.anthropic.com/v1/messages "HTTP/1.1 200 OK"
Thought: The vector_tool provided the key information needed to answer the question of who founded Houston and when it was founded. I can now provide a complete answer without using any more tools.
Answer: Houston was founded by land investors on August 30, 1836. The city was incorporated on June 5, 1837 and named after Sam Houston, who was the president of the Republic of Texas at the time. The location where Houston was founded is at the confluence of Buffalo Bayou and White Oak Bayou, which is now known as Allen's Landing.
HTTP Request: POST https://api.anthropic.com/v1/messages "HTTP/1.1 200 OK"
display(HTML(f'<p style="font-size:20px">{response.response}</p>'))
<IPython.core.display.HTML object>
# should use Boston agent -> summary tool
response = query_engine.query("Summarize about the sports teams in Boston")
Retrieval entering Boston: ReActAgent
Retrieving from object ReActAgent with query Summarize about the sports teams in Boston
HTTP Request: POST https://api.anthropic.com/v1/messages "HTTP/1.1 200 OK"
Thought: I need to use a tool to help me answer the question.
Action: summary_tool
Action Input: {'input': 'Summarize the sports teams in Boston'}
HTTP Request: POST https://api.anthropic.com/v1/messages "HTTP/1.1 200 OK"
Observation: Boston has teams in the four major North American men's professional sports leagues plus Major League Soccer, and has won 39 championships in these leagues:

- The Boston Red Sox (MLB) play at Fenway Park. They are one of the most storied franchises in baseball.

- The Boston Celtics (NBA) play at TD Garden. Along with the Los Angeles Lakers, they have won the most NBA championships with 17. 

- The Boston Bruins (NHL) also play at TD Garden. They were the first American NHL team and are an Original Six franchise.

- The New England Patriots (NFL) play in nearby Foxborough. They have won 6 Super Bowls in the 2000s and 2010s.

- The New England Revolution (MLS) also play in Foxborough.

Boston also has several other professional sports teams like the Boston Breakers (women's soccer) and Boston Cannons (lacrosse). The area's many colleges field competitive NCAA Division I teams, especially in ice hockey. The annual Boston Marathon is one of the world's most famous running events.
HTTP Request: POST https://api.anthropic.com/v1/messages "HTTP/1.1 200 OK"
Thought: The summary tool provided a good overview of the major sports teams in Boston. I think I can provide a concise summary answer to the original question based on this information.
Answer: Boston is home to successful professional sports teams in baseball (Red Sox), basketball (Celtics), hockey (Bruins), football (Patriots), and soccer (Revolution). The Red Sox, Celtics, and Bruins are some of the most historic franchises in their respective leagues. In total, Boston teams have won 39 championships in the four major North American sports leagues and MLS. The area also hosts the famous Boston Marathon each year and has many competitive college sports programs, especially in ice hockey.
HTTP Request: POST https://api.anthropic.com/v1/messages "HTTP/1.1 200 OK"
display(HTML(f'<p style="font-size:20px">{response.response}</p>'))
<IPython.core.display.HTML object>
# should use Seattle agent -> summary tool
response = query_engine.query("Give me a summary on all the positive aspects of Chicago")
Retrieval entering Chicago: ReActAgent
Retrieving from object ReActAgent with query Give me a summary on all the positive aspects of Chicago
HTTP Request: POST https://api.anthropic.com/v1/messages "HTTP/1.1 200 OK"
Thought: I need to use a tool to help me summarize the positive aspects of Chicago.
Action: summary_tool
Action Input: {'input': 'Provide a summary of the positive aspects and attributes of the city of Chicago'}
HTTP Request: POST https://api.anthropic.com/v1/messages "HTTP/1.1 200 OK"
Observation: Based on the provided information, some of the positive aspects and attributes of Chicago include:

- Chicago is the third most populous city in the U.S. and a major transportation hub. It is an important component in global distribution.

- The city has a diverse economy, with major industries including finance, commerce, industry, technology, telecommunications, and transportation. Chicago has the second largest central business district in the U.S. 

- Chicago is an international hub for finance, culture, commerce, and industry. It has the largest derivatives market in the world and is a major financial center.

- The city is a popular tourist destination known for its architecture, skyscrapers, parks, museums, and unique cuisine. Major attractions include Millennium Park, Navy Pier, the Magnificent Mile, and numerous cultural institutions.

- Chicago has a rich history in the visual and performing arts, literature, film, theater, and music. It has influential art museums, a strong tradition of jazz and blues music, and acclaimed theater, dance, and comedy scenes.

- The city has an extensive public transportation system including rail lines and buses. It also has a large network of parks and open spaces.

- Chicago is home to several top universities, numerous major company headquarters, and a variety of unique neighborhoods and communities reflecting its diverse population and history.

In summary, Chicago stands out for its economic strength, cultural vibrancy, tourist appeal, transportation infrastructure, higher education, and cosmopolitan character. The context portrays Chicago in an overall positive light as a thriving, world-class American city.
HTTP Request: POST https://api.anthropic.com/v1/messages "HTTP/1.1 200 OK"
Thought: The summary tool provided a good overview of the positive aspects of Chicago. I think I can provide a satisfactory answer to the original question based on the information given.
Answer: Chicago has many positive attributes that make it a vibrant and appealing city:

Economy and Business: Chicago has a diverse and thriving economy, serving as a major hub for industries like finance, commerce, telecommunications, and transportation. It is home to the second largest central business district in the U.S. and the world's largest derivatives market.

Tourism and Culture: Chicago is a popular tourist destination known for its iconic architecture, world-class museums, unique cuisine, and beautiful parks like Millennium Park. The city has a rich artistic heritage in visual arts, music (especially jazz and blues), theater, dance and comedy.

Transportation: Chicago is a critical transportation center for the U.S. with an extensive public transit network of trains and buses. Its airports and rail lines make it an important link in the nation's distribution network.

Education: Numerous prestigious universities call Chicago home, adding to its intellectual capital. 

Diversity: Chicago's many neighborhoods reflect the diverse backgrounds and cultures of its residents, resulting in a cosmopolitan, international character.

Overall, Chicago stands out as a world-class city known for its robust economy, vibrant cultural scene, strong transportation infrastructure, acclaimed educational institutions, and global status. The city has many strengths and positive qualities that make it an attractive place to live, work, and visit.
HTTP Request: POST https://api.anthropic.com/v1/messages "HTTP/1.1 200 OK"
display(HTML(f'<p style="font-size:20px">{response.response}</p>'))
<IPython.core.display.HTML object>
Was this page helpful?