Claude Cookbook

Multi-modal

Use LlamaIndex's Anthropic MultiModal LLM abstraction for image understanding and reasoning.

Ravi Theja
Ravi Theja
@ravi03071991
Published on March 8, 2024
Was this page helpful?

Multi-Modal

In this notebook, we show how to use Anthropic MultiModal LLM class/abstraction for image understanding/reasoning.

Installation

%pip install llama-index
%pip install llama-index-multi-modal-llms-anthropic
%pip install llama-index-embeddings-huggingface
%pip install llama-index-vector-stores-qdrant
%pip install matplotlib

Setup API key

import os
os.environ["ANTHROPIC_API_KEY"] = "YOUR Claude API KEY"

Download Sample Images

!wget 'https://raw.githubusercontent.com/run-llama/llama_index/main/docs/examples/data/images/prometheus_paper_card.png' -O 'prometheus_paper_card.png'
!wget 'https://raw.githubusercontent.com/run-llama/llama_index/main/docs/examples/data/images/ark_email_sample.PNG' -O 'ark_email_sample.png'
--2024-03-08 11:53:40--  https://raw.githubusercontent.com/run-llama/llama_index/main/docs/examples/data/images/prometheus_paper_card.png
Resolving raw.githubusercontent.com (raw.githubusercontent.com)... 185.199.110.133, 185.199.111.133, 185.199.109.133, ...
Connecting to raw.githubusercontent.com (raw.githubusercontent.com)|185.199.110.133|:443... connected.
HTTP request sent, awaiting response... 200 OK
Length: 1002436 (979K) [image/png]
Saving to: ‘prometheus_paper_card.png’

prometheus_paper_ca 100%[===================>] 978.94K  --.-KB/s    in 0.005s  

2024-03-08 11:53:40 (175 MB/s) - ‘prometheus_paper_card.png’ saved [1002436/1002436]

--2024-03-08 11:53:40--  https://raw.githubusercontent.com/run-llama/llama_index/main/docs/examples/data/images/ark_email_sample.PNG
Resolving raw.githubusercontent.com (raw.githubusercontent.com)... 185.199.110.133, 185.199.111.133, 185.199.109.133, ...
Connecting to raw.githubusercontent.com (raw.githubusercontent.com)|185.199.110.133|:443... connected.
HTTP request sent, awaiting response... 200 OK
Length: 56608 (55K) [image/png]
Saving to: ‘ark_email_sample.png’

ark_email_sample.pn 100%[===================>]  55.28K  --.-KB/s    in 0.001s  

2024-03-08 11:53:40 (72.9 MB/s) - ‘ark_email_sample.png’ saved [56608/56608]

Use Anthropic to understand Images from Local directory

import matplotlib.pyplot as plt
from PIL import Image
img = Image.open("./prometheus_paper_card.png")
plt.imshow(img)
<matplotlib.image.AxesImage at 0x7f69551b93c0>

Output image

from llama_index.core import SimpleDirectoryReader
from llama_index.multi_modal_llms.anthropic import AnthropicMultiModal
image_documents = SimpleDirectoryReader(input_files=["prometheus_paper_card.png"]).load_data()
# Initiated Anthropic MultiModal class
anthropic_mm_llm = AnthropicMultiModal(max_tokens=300)
response = anthropic_mm_llm.complete(
prompt="Describe the images as an alternative text",
image_documents=image_documents,
)
print(response)
The image is a diagram titled "Prometheus: Inducing Fine-Grained Evaluation Capability In Language Models". It outlines the key components and workflow of the Prometheus system.

The main sections are:
1. Contributions: Describes Prometheus as an open-source LLM evaluator that uses custom rubrics for fine-grained evaluations.
2. Feedback Collection: A dataset for fine-tuning evaluator LLMs with custom, fine-grained score rubrics. This section visually shows the process of seeding score rubrics, generating scores, generating instructions, and outputting training instances to create the Feedback Collection.
3. Results: Lists 3 key results - Prometheus matches or outperforms GPT-4 on 3 evaluation datasets, can function as a reward model to help LLMs achieve high agreement with human evaluators on ranking, and enables reference answers for LM evaluations via an ablation study and feedback distillation.
4. Insights: Notes that strong LLMs like GPT-4 show high agreement with human evaluations, but their closed-source nature and uncontrolled variations render them a less than ideal choice for many LLM application developers compared to an equally-good open-source option.
5. Technical Bits: Provides a citation to the full paper with more technical details.

The diagram uses

Use AnthropicMultiModal to reason images from URLs

from io import BytesIO
import matplotlib.pyplot as plt
import requests
from PIL import Image
image_urls = [
"https://venturebeat.com/wp-content/uploads/2024/03/Screenshot-2024-03-04-at-12.49.41%E2%80%AFAM.png",
]
img_response = requests.get(image_urls[0], timeout=30)
img = Image.open(BytesIO(img_response.content))
plt.imshow(img)

Load images with url

from llama_index.core.multi_modal_llms.generic_utils import load_image_urls
image_url_documents = load_image_urls(image_urls)
response = anthropic_mm_llm.complete(
prompt="Describe the images as an alternative text",
image_documents=image_url_documents,
)
print(response)
The image shows a table comparing the benchmark scores of various Claude 3 AI models (Opus, Sonnet, Haiku) against GPT-4, GPT-3.5, and two versions of Gemini (1.0 Ultra and 1.0 Pro) across different academic subjects and tests.

The subjects covered include undergraduate and graduate level knowledge, grade school math, math problem-solving, multilingual math, code, reasoning over text, mixed evaluations, knowledge Q&A, and common knowledge.

The scores are presented as percentages, except for the "Reasoning over text" row which shows raw scores out of a certain number of shots.

Overall, the Claude 3 models show competitive performance compared to the GPT and Gemini models across most of the benchmarks. The Gemini models have a slight edge in some categories like undergraduate knowledge and math problem-solving.

Structured Output Parsing from an Image

Here, we use our multi-modal Pydantic program to generate structured output from an image.

from llama_index.core import SimpleDirectoryReader
image_documents = SimpleDirectoryReader(input_files=["ark_email_sample.png"]).load_data()
import matplotlib.pyplot as plt
from PIL import Image
img = Image.open("ark_email_sample.png")
plt.imshow(img)
<matplotlib.image.AxesImage at 0x7f68972716c0>

Output image

from pydantic import BaseModel
class TickerInfo(BaseModel):
"""List of ticker info."""
direction: str
ticker: str
company: str
shares_traded: int
percent_of_total_etf: float
class TickerList(BaseModel):
"""List of stock tickers."""
fund: str
tickers: list[TickerInfo]
from llama_index.core.program import MultiModalLLMCompletionProgram
from llama_index.multi_modal_llms.anthropic import AnthropicMultiModal
prompt_template_str = """\
Can you get the stock information in the image \
and return the answer? Pick just one fund.
Make sure the answer is a JSON format corresponding to a Pydantic schema. The Pydantic schema is given below.
"""
# Initiated Anthropic MultiModal class
anthropic_mm_llm = AnthropicMultiModal(max_tokens=300)
llm_program = MultiModalLLMCompletionProgram.from_defaults(
output_cls=TickerList,
image_documents=image_documents,
prompt_template_str=prompt_template_str,
multi_modal_llm=anthropic_mm_llm,
verbose=True,
)
response = llm_program()
> Raw output: {
  "fund": "ARKK",
  "tickers": [
    {
      "direction": "Buy",
      "ticker": "TSLA",
      "company": "TESLA INC",
      "shares_traded": 93664,
      "percent_of_total_etf": 0.2453
    }
  ]
}
print(response)
fund='ARKK' tickers=[TickerInfo(direction='Buy', ticker='TSLA', company='TESLA INC', shares_traded=93664, percent_of_total_etf=0.2453)]
Was this page helpful?