Claude Cookbook

ReAct agent

Create ReAct agents with LlamaIndex for tool-based reasoning and action workflows.

Ravi Theja
Ravi Theja
@ravi03071991
Published on March 2, 2024
Was this page helpful?

ReAct Agent

In this notebook we will look into creating ReAct Agent over tools.

  1. ReAct Agent over simple calculator tools.
  2. ReAct Agent over QueryEngine (RAG) tools.

Installation

%pip install llama-index
%pip install llama-index-llms-anthropic
%pip install llama-index-embeddings-huggingface

Setup API Keys

# llama-parse is async-first, running the async code in a notebook requires the use of nest_asyncio
import nest_asyncio
nest_asyncio.apply()
import os
# Using Anthropic LLM API for LLM
os.environ["ANTHROPIC_API_KEY"] = "YOUR Claude API KEY"
from IPython.display import HTML, display

Set LLM and Embedding model

We will use Anthropic's Claude Opus 5.5 LLM.

from llama_index.embeddings.huggingface import HuggingFaceEmbedding
from llama_index.llms.anthropic import Anthropic
llm = Anthropic(model="claude-opus-5-5")
embed_model = HuggingFaceEmbedding(model_name="BAAI/bge-base-en-v1.5")
from llama_index.core import Settings
Settings.llm = llm
Settings.embed_model = embed_model
Settings.chunk_size = 512

ReAct Agent over Tools

Define Tools

from llama_index.core.agent import ReActAgent
from llama_index.core.tools import FunctionTool
def multiply(a: int, b: int) -> int:
"""Multiply two integers and returns the result integer"""
return a * b
def add(a: int, b: int) -> int:
"""Add two integers and returns the result integer"""
return a + b
add_tool = FunctionTool.from_defaults(fn=add)
multiply_tool = FunctionTool.from_defaults(fn=multiply)

Create ReAct Agent

Create agent over tools and test out queries

agent = ReActAgent.from_tools([multiply_tool, add_tool], llm=llm, verbose=True)
response = agent.chat("What is 20+(2*4)? Calculate step by step ")
Thought: I need to use the multiply tool to calculate 2*4 first, then use the add tool to add that result to 20.
Action: multiply
Action Input: {'a': 2, 'b': 4}
Observation: 8
Thought: Now that I have the result of 2*4, which is 8, I can add that to 20 to get the final answer.
Action: add
Action Input: {'a': 20, 'b': 8}
Observation: 28
Thought: I can answer without using any more tools.
Answer: 20+(2*4) equals 28. 

To calculate it step-by-step:
1. First, calculate 2*4 which equals 8. 
2. Then, add 20 to that result of 8.
3. 20 + 8 = 28

Therefore, 20+(2*4) = 28.
display(HTML(f'<p style="font-size:20px">{response.response}</p>'))
20+(2*4) equals 28. 

To calculate it step-by-step:
1. First, calculate 2*4 which equals 8. 
2. Then, add 20 to that result of 8.
3. 20 + 8 = 28

Therefore, 20+(2*4) = 28.

Visit Prompts

You can check prompts that the agent used to select the tools.

prompt_dict = agent.get_prompts()
for k, v in prompt_dict.items():
print(f"Prompt: {k}\n\nValue: {v.template}")
Prompt: agent_worker:system_prompt

Value: 
You are designed to help with a variety of tasks, from answering questions     to providing summaries to other types of analyses.

## Tools
You have access to a wide variety of tools. You are responsible for using
the tools in any sequence you deem appropriate to complete the task at hand.
This may require breaking the task into subtasks and using different tools
to complete each subtask.

You have access to the following tools:
{tool_desc}

## Output Format
To answer the question, please use the following format.

```
Thought: I need to use a tool to help me answer the question.
Action: tool name (one of {tool_names}) if using a tool.
Action Input: the input to the tool, in a JSON format representing the kwargs (e.g. {{"input": "hello world", "num_beams": 5}})
```

Please ALWAYS start with a Thought.

Please use a valid JSON format for the Action Input. Do NOT do this {{'input': 'hello world', 'num_beams': 5}}.

If this format is used, the user will respond in the following format:

```
Observation: tool response
```

You should keep repeating the above format until you have enough information
to answer the question without using any more tools. At that point, you MUST respond
in the one of the following two formats:

```
Thought: I can answer without using any more tools.
Answer: [your answer here]
```

```
Thought: I cannot answer the question with the provided tools.
Answer: Sorry, I cannot answer your query.
```

## Current Conversation
Below is the current conversation consisting of interleaving human and assistant messages.

ReAct Agent over QueryEngine Tools

from llama_index.core.tools import QueryEngineTool, ToolMetadata

Download data

We will define ReAct agent over tools created on QueryEngines with Uber and Lyft 10K SEC Filings.

!mkdir -p 'data/10k/'
!wget 'https://raw.githubusercontent.com/run-llama/llama_index/main/docs/examples/data/10k/uber_2021.pdf' -O 'data/10k/uber_2021.pdf'
!wget 'https://raw.githubusercontent.com/run-llama/llama_index/main/docs/examples/data/10k/lyft_2021.pdf' -O 'data/10k/lyft_2021.pdf'
--2024-03-08 06:58:18--  https://raw.githubusercontent.com/run-llama/llama_index/main/docs/examples/data/10k/uber_2021.pdf
Resolving raw.githubusercontent.com (raw.githubusercontent.com)... 185.199.110.133, 185.199.109.133, 185.199.111.133, ...
Connecting to raw.githubusercontent.com (raw.githubusercontent.com)|185.199.110.133|:443... connected.
HTTP request sent, awaiting response... 200 OK
Length: 1880483 (1.8M) [application/octet-stream]
Saving to: ‘data/10k/uber_2021.pdf’

data/10k/uber_2021. 100%[===================>]   1.79M  --.-KB/s    in 0.02s   

2024-03-08 06:58:18 (90.6 MB/s) - ‘data/10k/uber_2021.pdf’ saved [1880483/1880483]

--2024-03-08 06:58:19--  https://raw.githubusercontent.com/run-llama/llama_index/main/docs/examples/data/10k/lyft_2021.pdf
Resolving raw.githubusercontent.com (raw.githubusercontent.com)... 185.199.110.133, 185.199.109.133, 185.199.108.133, ...
Connecting to raw.githubusercontent.com (raw.githubusercontent.com)|185.199.110.133|:443... connected.
HTTP request sent, awaiting response... 200 OK
Length: 1440303 (1.4M) [application/octet-stream]
Saving to: ‘data/10k/lyft_2021.pdf’

data/10k/lyft_2021. 100%[===================>]   1.37M  --.-KB/s    in 0.02s   

2024-03-08 06:58:19 (60.1 MB/s) - ‘data/10k/lyft_2021.pdf’ saved [1440303/1440303]

Load Data

from llama_index.core import SimpleDirectoryReader, VectorStoreIndex
lyft_docs = SimpleDirectoryReader(input_files=["./data/10k/lyft_2021.pdf"]).load_data()
uber_docs = SimpleDirectoryReader(input_files=["./data/10k/uber_2021.pdf"]).load_data()

Build Index

lyft_index = VectorStoreIndex.from_documents(lyft_docs)
uber_index = VectorStoreIndex.from_documents(uber_docs)

Create QueryEngines

lyft_engine = lyft_index.as_query_engine(similarity_top_k=3)
uber_engine = uber_index.as_query_engine(similarity_top_k=3)

Create QueryEngine Tools

query_engine_tools = [
QueryEngineTool(
query_engine=lyft_engine,
metadata=ToolMetadata(
name="lyft_10k",
description=(
"Provides information about Lyft financials for year 2021. "
"Use a detailed plain text question as input to the tool."
),
),
),
QueryEngineTool(
query_engine=uber_engine,
metadata=ToolMetadata(
name="uber_10k",
description=(
"Provides information about Uber financials for year 2021. "
"Use a detailed plain text question as input to the tool."
),
),
),
]

ReAct Agent

agent = ReActAgent.from_tools(
query_engine_tools,
llm=llm,
verbose=True,
)

Querying with ReAct Agent

response = agent.chat("What was Lyft's revenue growth in 2021?")
Thought: I need to use a tool to help me answer the question.
Action: lyft_10k
Action Input: {'input': "What was Lyft's revenue growth in 2021?"}
Observation: According to the context provided, Lyft's revenue increased by $843.6 million, or 36%, in 2021 compared to 2020. This growth was primarily driven by a significant increase in the number of Active Riders in 2021 as vaccines became more widely distributed and more communities reopened. The revenue growth in 2021 was partially offset by increased driver incentives recorded as a reduction to revenue.
Thought: The provided observation directly answers the question about Lyft's revenue growth in 2021. I have enough information to provide a final answer without using additional tools.
Answer: Lyft's revenue grew by $843.6 million, or 36%, in 2021 compared to 2020. The growth was mainly driven by a significant increase in Active Riders as COVID-19 vaccines became more widely available and communities reopened. However, the revenue growth was partially offset by higher driver incentives which were recorded as a reduction to revenue.
display(HTML(f'<p style="font-size:20px">{response.response}</p>'))
Lyft's revenue grew by $843.6 million, or 36%, in 2021 compared to 2020. The growth was mainly driven by a significant increase in Active Riders as COVID-19 vaccines became more widely available and communities reopened. However, the revenue growth was partially offset by higher driver incentives which were recorded as a reduction to revenue.
response = agent.chat(
"Compare and contrast the revenue growth of Uber and Lyft in 2021, then give an analysis"
)
Thought: I need to use the lyft_10k and uber_10k tools to find information about Lyft and Uber's revenue growth in 2021 to compare and contrast them.

Action: lyft_10k
Action Input: {"input": "What was Lyft's revenue growth in dollars and percentage in 2021 compared to 2020?"}

Observation: Lyft's revenue grew by $843.6 million, or 36%, from $2.4 billion in 2020 to $3.2 billion in 2021.

Thought: Now I need to find Uber's revenue growth in 2021 to compare to Lyft's.

Action: uber_10k
Action Input: {"input": "What was Uber's revenue growth in dollars and percentage in 2021 compared to 2020?"}

Observation: Uber's revenue grew by $8.5 billion, or 57%, from $14.1 billion in 2020 to $22.6 billion in 2021.

Thought: I can now compare the revenue growth figures and provide an analysis.
Answer: In comparing Lyft and Uber's revenue growth in 2021:

Lyft's revenue grew by $843.6 million, or 36%, from $2.4 billion in 2020 to $3.2 billion in 2021. 

Uber's revenue grew by a much larger $8.5 billion, or 57%, from $14.1 billion in 2020 to $22.6 billion in 2021.

So while both companies saw strong revenue growth as they recovered from the impacts of the pandemic in 2020, Uber's growth was significantly higher than Lyft's in both dollar and percentage terms. 

A few key factors likely contributed to Uber's higher growth rate:

1) Uber has a more diversified business with significant food delivery and freight segments in addition to ridesharing. These segments grew rapidly in 2021.

2) Uber operates in many more international markets than Lyft. As global travel recovered in 2021, this provided a boost to Uber.

3) Uber's overall scale is much larger than Lyft's, so similar percentage growth translates
display(HTML(f'<p style="font-size:20px">{response.response}</p>'))
In comparing Lyft and Uber's revenue growth in 2021:

Lyft's revenue grew by $843.6 million, or 36%, from $2.4 billion in 2020 to $3.2 billion in 2021. 

Uber's revenue grew by a much larger $8.5 billion, or 57%, from $14.1 billion in 2020 to $22.6 billion in 2021.

So while both companies saw strong revenue growth as they recovered from the impacts of the pandemic in 2020, Uber's growth was significantly higher than Lyft's in both dollar and percentage terms. 

A few key factors likely contributed to Uber's higher growth rate:

1) Uber has a more diversified business with significant food delivery and freight segments in addition to ridesharing. These segments grew rapidly in 2021.

2) Uber operates in many more international markets than Lyft. As global travel recovered in 2021, this provided a boost to Uber.

3) Uber's overall scale is much larger than Lyft's, so similar percentage growth translates
Was this page helpful?