Claude Cookbook

RouterQuery engine

Route queries to different indices using LlamaIndex RouterQueryEngine for multi-document search.

Ravi Theja
Ravi Theja
@ravi03071991
Published on March 1, 2024
Was this page helpful?

RouterQuery Engine

In this notebook we will look into RouterQueryEngine to route the user queries to one of the available query engine tools. These tools can be different indices/ query engine on same documents/ different documents.

Installation

%pip install llama-index
%pip install llama-index-llms-anthropic
%pip install llama-index-embeddings-huggingface

Set Logging

# NOTE: This is ONLY necessary in jupyter notebook.
# Details: Jupyter runs an event-loop behind the scenes.
# This results in nested event-loops when we start an event-loop to make async queries.
# This is normally not allowed, we use nest_asyncio to allow it for convenience.
import nest_asyncio
nest_asyncio.apply()
import logging
import sys
# Set up the root logger
logger = logging.getLogger()
logger.setLevel(logging.INFO) # Set logger level to INFO
# Clear out any existing handlers
logger.handlers = []
# Set up the StreamHandler to output to sys.stdout (Colab's output)
handler = logging.StreamHandler(sys.stdout)
handler.setLevel(logging.INFO) # Set handler level to INFO
# Add the handler to the logger
logger.addHandler(handler)
from IPython.display import HTML, display

Set Claude API Key

import os
os.environ["ANTHROPIC_API_KEY"] = "YOUR Claude API KEY"

Set LLM and Embedding model

We will use Anthropic's Claude Opus 5.5 LLM.

from llama_index.embeddings.huggingface import HuggingFaceEmbedding
from llama_index.llms.anthropic import Anthropic
llm = Anthropic(model="claude-opus-5-5")
embed_model = HuggingFaceEmbedding(model_name="BAAI/bge-base-en-v1.5")
from llama_index.core import Settings
Settings.llm = llm
Settings.embed_model = embed_model
Settings.chunk_size = 512

Download Document

!mkdir -p 'data/paul_graham/'
!wget 'https://raw.githubusercontent.com/jerryjliu/llama_index/main/docs/examples/data/paul_graham/paul_graham_essay.txt' -O 'data/paul_graham/paul_graham_essay.txt'
--2024-03-08 07:04:27--  https://raw.githubusercontent.com/jerryjliu/llama_index/main/docs/examples/data/paul_graham/paul_graham_essay.txt
Resolving raw.githubusercontent.com (raw.githubusercontent.com)... 185.199.109.133, 185.199.110.133, 185.199.108.133, ...
Connecting to raw.githubusercontent.com (raw.githubusercontent.com)|185.199.109.133|:443... connected.
HTTP request sent, awaiting response... 200 OK
Length: 75042 (73K) [text/plain]
Saving to: ‘data/paul_graham/paul_graham_essay.txt’

data/paul_graham/pa 100%[===================>]  73.28K  --.-KB/s    in 0.002s  

2024-03-08 07:04:27 (28.6 MB/s) - ‘data/paul_graham/paul_graham_essay.txt’ saved [75042/75042]

Load Document

# load documents
from llama_index.core import SimpleDirectoryReader
documents = SimpleDirectoryReader("data/paul_graham").load_data()

Create Indices and Query Engines.

from llama_index.core import SummaryIndex, VectorStoreIndex
# Summary Index for summarization questions
summary_index = SummaryIndex.from_documents(documents)
# Vector Index for answering specific context questions
vector_index = VectorStoreIndex.from_documents(documents)
# Summary Index Query Engine
summary_query_engine = summary_index.as_query_engine(
response_mode="tree_summarize",
use_async=True,
)
# Vector Index Query Engine
vector_query_engine = vector_index.as_query_engine()

Create tools for summary and vector query engines.

from llama_index.core.tools.query_engine import QueryEngineTool
# Summary Index tool
summary_tool = QueryEngineTool.from_defaults(
query_engine=summary_query_engine,
description="Useful for summarization questions related to Paul Graham eassy on What I Worked On.",
)
# Vector Index tool
vector_tool = QueryEngineTool.from_defaults(
query_engine=vector_query_engine,
description="Useful for retrieving specific context from Paul Graham essay on What I Worked On.",
)

Create Router Query Engine

from llama_index.core.query_engine.router_query_engine import RouterQueryEngine
from llama_index.core.selectors.llm_selectors import LLMSingleSelector
# Create Router Query Engine
query_engine = RouterQueryEngine(
selector=LLMSingleSelector.from_defaults(),
query_engine_tools=[
summary_tool,
vector_tool,
],
)

Test Queries

response = query_engine.query("What is the summary of the document?")
HTTP Request: POST https://api.anthropic.com/v1/messages "HTTP/1.1 200 OK"
Selecting query engine 0: The question is asking for a summary of the document. Choice 1 specifically mentions that it is useful for summarization questions related to Paul Graham's essay on What I Worked On, making it the most relevant choice for answering the given question..
HTTP Request: POST https://api.anthropic.com/v1/messages "HTTP/1.1 200 OK"
display(HTML(f'<p style="font-size:20px">{response.response}</p>'))
<IPython.core.display.HTML object>
response = query_engine.query("What did Paul Graham do growing up?")
HTTP Request: POST https://api.anthropic.com/v1/messages "HTTP/1.1 200 OK"
Selecting query engine 1: The question asks about specific details from Paul Graham's life, which would likely be found in the original essay. A summary of the essay may not include all the relevant details about what he did growing up..
HTTP Request: POST https://api.anthropic.com/v1/messages "HTTP/1.1 200 OK"
display(HTML(f'<p style="font-size:20px">{response.response}</p>'))
<IPython.core.display.HTML object>
Was this page helpful?