Claude Cookbook

SubQuestionQueryEngine

Decompose complex queries into sub-questions across multiple documents using LlamaIndex engine.

Ravi Theja
Ravi Theja
@ravi03071991
Published on March 1, 2024
Was this page helpful?

SubQuestionQueryEngine

Often, we encounter scenarios where our queries span across multiple documents.

In this notebook, we delve into addressing complex queries that extend over various documents by breaking them down into simpler sub-queries and generate answers using the SubQuestionQueryEngine.

Installation

%pip install llama-index
%pip install llama-index-llms-anthropic
%pip install llama-index-embeddings-huggingface

Setup API Key

import os
os.environ["ANTHROPIC_API_KEY"] = "YOUR Claude API KEY"

Setup LLM and Embedding model

We will use Anthropic's Claude Opus 5.5 LLM.

from llama_index.embeddings.huggingface import HuggingFaceEmbedding
from llama_index.llms.anthropic import Anthropic
llm = Anthropic(model="claude-opus-5-5")
embed_model = HuggingFaceEmbedding(model_name="BAAI/bge-base-en-v1.5")
from llama_index.core import Settings
Settings.llm = llm
Settings.embed_model = embed_model
Settings.chunk_size = 512

Setup logging

# NOTE: This is ONLY necessary in jupyter notebook.
# Details: Jupyter runs an event-loop behind the scenes.
# This results in nested event-loops when we start an event-loop to make async queries.
# This is normally not allowed, we use nest_asyncio to allow it for convenience.
import nest_asyncio
nest_asyncio.apply()
import logging
import sys
# Set up the root logger
logger = logging.getLogger()
logger.setLevel(logging.INFO) # Set logger level to INFO
# Clear out any existing handlers
logger.handlers = []
# Set up the StreamHandler to output to sys.stdout (Colab's output)
handler = logging.StreamHandler(sys.stdout)
handler.setLevel(logging.INFO) # Set handler level to INFO
# Add the handler to the logger
logger.addHandler(handler)
from IPython.display import HTML, display

Download Data

We will use Uber and Lyft 2021 10K SEC Filings

!wget 'https://raw.githubusercontent.com/run-llama/llama_index/main/docs/examples/data/10k/uber_2021.pdf' -O './uber_2021.pdf'
!wget 'https://raw.githubusercontent.com/run-llama/llama_index/main/docs/examples/data/10k/lyft_2021.pdf' -O './lyft_2021.pdf'
--2024-03-08 07:07:32--  https://raw.githubusercontent.com/run-llama/llama_index/main/docs/examples/data/10k/uber_2021.pdf
Resolving raw.githubusercontent.com (raw.githubusercontent.com)... 185.199.109.133, 185.199.108.133, 185.199.110.133, ...
Connecting to raw.githubusercontent.com (raw.githubusercontent.com)|185.199.109.133|:443... connected.
HTTP request sent, awaiting response... 200 OK
Length: 1880483 (1.8M) [application/octet-stream]
Saving to: ‘./uber_2021.pdf’

./uber_2021.pdf     100%[===================>]   1.79M  --.-KB/s    in 0.02s   

2024-03-08 07:07:32 (87.4 MB/s) - ‘./uber_2021.pdf’ saved [1880483/1880483]

--2024-03-08 07:07:33--  https://raw.githubusercontent.com/run-llama/llama_index/main/docs/examples/data/10k/lyft_2021.pdf
Resolving raw.githubusercontent.com (raw.githubusercontent.com)... 185.199.110.133, 185.199.111.133, 185.199.109.133, ...
Connecting to raw.githubusercontent.com (raw.githubusercontent.com)|185.199.110.133|:443... connected.
HTTP request sent, awaiting response... 200 OK
Length: 1440303 (1.4M) [application/octet-stream]
Saving to: ‘./lyft_2021.pdf’

./lyft_2021.pdf     100%[===================>]   1.37M  --.-KB/s    in 0.02s   

2024-03-08 07:07:33 (74.9 MB/s) - ‘./lyft_2021.pdf’ saved [1440303/1440303]

Load Data

from llama_index.core import SimpleDirectoryReader
lyft_docs = SimpleDirectoryReader(input_files=["lyft_2021.pdf"]).load_data()
uber_docs = SimpleDirectoryReader(input_files=["uber_2021.pdf"]).load_data()
print(f"Loaded lyft 10-K with {len(lyft_docs)} pages")
print(f"Loaded Uber 10-K with {len(uber_docs)} pages")
Loaded lyft 10-K with 238 pages
Loaded Uber 10-K with 307 pages

Index Data

from llama_index.core import VectorStoreIndex
lyft_index = VectorStoreIndex.from_documents(lyft_docs[:100])
uber_index = VectorStoreIndex.from_documents(uber_docs[:100])

Create Query Engines

lyft_engine = lyft_index.as_query_engine(similarity_top_k=5)
uber_engine = uber_index.as_query_engine(similarity_top_k=5)

Querying

response = await lyft_engine.aquery(
"What is the revenue of Lyft in 2021? Answer in millions with page reference"
)
display(HTML(f'<p style="font-size:20px">{response.response}</p>'))
HTTP Request: POST https://api.anthropic.com/v1/messages "HTTP/1.1 200 OK"

<IPython.core.display.HTML object>
response = await uber_engine.aquery(
"What is the revenue of Uber in 2021? Answer in millions, with page reference"
)
display(HTML(f'<p style="font-size:20px">{response.response}</p>'))
HTTP Request: POST https://api.anthropic.com/v1/messages "HTTP/1.1 200 OK"

<IPython.core.display.HTML object>

Create Tools

from llama_index.core.query_engine import SubQuestionQueryEngine
from llama_index.core.tools import QueryEngineTool, ToolMetadata
query_engine_tools = [
QueryEngineTool(
query_engine=lyft_engine,
metadata=ToolMetadata(
name="lyft_10k", description="Provides information about Lyft financials for year 2021"
),
),
QueryEngineTool(
query_engine=uber_engine,
metadata=ToolMetadata(
name="uber_10k", description="Provides information about Uber financials for year 2021"
),
),
]

Create SubQuestionQueryEngine

sub_question_query_engine = SubQuestionQueryEngine.from_defaults(
query_engine_tools=query_engine_tools
)

Querying

response = await sub_question_query_engine.aquery(
"Compare revenue growth of Uber and Lyft from 2020 to 2021"
)
HTTP Request: POST https://api.anthropic.com/v1/messages "HTTP/1.1 200 OK"
Generated 4 sub questions.
[uber_10k] Q: What was Uber's revenue in 2020?
[uber_10k] Q: What was Uber's revenue in 2021?
[lyft_10k] Q: What was Lyft's revenue in 2020?
[lyft_10k] Q: What was Lyft's revenue in 2021?
HTTP Request: POST https://api.anthropic.com/v1/messages "HTTP/1.1 200 OK"
[lyft_10k] A: According to Lyft's consolidated statements of operations data, Lyft's total revenue in 2020 was $2,364,681,000.
HTTP Request: POST https://api.anthropic.com/v1/messages "HTTP/1.1 200 OK"
[uber_10k] A: According to Uber's consolidated statements of operations, Uber's revenue in 2021 was $17,455 million.
HTTP Request: POST https://api.anthropic.com/v1/messages "HTTP/1.1 200 OK"
[uber_10k] A: According to Uber's consolidated statements of operations, Uber's revenue in 2020 was $11,139 million.
HTTP Request: POST https://api.anthropic.com/v1/messages "HTTP/1.1 200 OK"
[lyft_10k] A: According to Lyft's consolidated statements of operations, Lyft's total revenue in 2021 was $3,208,323,000. This consisted of:

- Revenue from contracts with customers (under ASC 606) of $2,957,979,000
- Rental revenue (under ASC 842) of $250,344,000

So in total, Lyft generated revenue of $3,208,323,000 in the year ended December 31, 2021.
HTTP Request: POST https://api.anthropic.com/v1/messages "HTTP/1.1 200 OK"
display(HTML(f'<p style="font-size:20px">{response.response}</p>'))
<IPython.core.display.HTML object>
response = await sub_question_query_engine.aquery("Compare the investments made by Uber and Lyft")
HTTP Request: POST https://api.anthropic.com/v1/messages "HTTP/1.1 200 OK"
Generated 4 sub questions.
[uber_10k] Q: What investments did Uber make in 2021
[uber_10k] Q: What was the total amount invested by Uber in 2021
[lyft_10k] Q: What investments did Lyft make in 2021
[lyft_10k] Q: What was the total amount invested by Lyft in 2021
HTTP Request: POST https://api.anthropic.com/v1/messages "HTTP/1.1 200 OK"
[uber_10k] A: Based on the context provided, in 2021 Uber invested:

- $2.3 billion in acquisition of businesses, net of cash acquired
- $1.1 billion in purchases of marketable securities  
- $982 million in purchases of non-marketable equity securities
- $297 million in purchases of notes receivable
- $298 million in purchases of property and equipment

So in total, Uber invested approximately $5.0 billion in 2021 across business acquisitions, marketable and non-marketable securities, notes receivable, and property and equipment purchases.
HTTP Request: POST https://api.anthropic.com/v1/messages "HTTP/1.1 200 OK"
[lyft_10k] A: Based on the context provided, in 2021 Lyft invested in marketable securities and term deposits:

- Lyft purchased marketable securities of $3.8 billion in 2021. The marketable securities consisted of investment grade available-for-sale debt securities. 

- Lyft also invested in term deposits of $0.5 billion in 2021. The term deposits were at cost, which approximated fair value.

As of December 31, 2021, Lyft's investment portfolio had a weighted-average remaining maturity of less than one year. Lyft's investment policy is designed to minimize exposure to credit losses.
HTTP Request: POST https://api.anthropic.com/v1/messages "HTTP/1.1 200 OK"
[uber_10k] A: Based on the provided context, in 2021 Uber made investments to:

- Increase the number of Drivers, consumers, merchants, shippers, and carriers using their platform through incentives, discounts, and promotions
- Expand within existing markets and into new markets  
- Increase research and development expenses
- Expand marketing channels and operations
- Hire additional employees
- Add new products and offerings to their platform

The context indicates Uber expected to incur losses in the near term as a result of substantial increases in operating expenses from continuing to make these types of investments.
HTTP Request: POST https://api.anthropic.com/v1/messages "HTTP/1.1 200 OK"
[lyft_10k] A: Based on the financial information provided in the context, the cash flow statement shows that Lyft had net cash provided by investing activities of $267.0 million for the year ended December 31, 2021. This primarily consisted of:

- Proceeds from sales and maturities of marketable securities of $3.8 billion  
- Maturities of term deposits of $675.5 million
- Partially offset by purchases of marketable securities of $3.8 billion and term deposits of $0.5 billion

So while the total proceeds from sales/maturities was around $4.5 billion, Lyft reinvested most of that, with net new investments of approximately $267 million in 2021.
HTTP Request: POST https://api.anthropic.com/v1/messages "HTTP/1.1 200 OK"
display(HTML(f'<p style="font-size:20px">{response.response}</p>'))
<IPython.core.display.HTML object>
Was this page helpful?