Claude Cookbook

How to build a RAG system using Claude and MongoDB

Build chatbot RAG system with Claude and MongoDB using tech news as knowledge base.

Richmond Alake
Richmond Alake
@RichmondAlake
Published on March 6, 2024
Was this page helpful?

How to Build A RAG System Using Claude And MongoDB

This tutorial implements a chatbot prompted to take on the role of a Venture capital tech Analyst. The chatbot is a naive RAG system with a collection of tech news articles acting as its knowledge source. This notebook covers the following:

  1. Follow a comprehensive tutorial on setting up your development environment, from installing necessary libraries to configuring a MongoDB database.
  2. Learn efficient data handling methods, including creating vector search indexes and preparing data for ingestion and query processing.
  3. Understand how to employ Claude models within the RAG system for generating precise responses based on contextual information retrieved from the database.

You will need the following:

  • Claude API Key
  • VoyageAI API Key
  • Hugging Face Access Token

Step 1: Library installation, data loading and preparation

Below are brief explanations of the tools and libraries utilised within the implementation code:

  • anthropic: The official Python library for Anthropic that enables access to state-of-the-art language models. This library provides access to the Claude family of models, which can understand text and images.
  • datasets: This library is part of the Hugging Face ecosystem. By installing 'datasets', we gain access to a number of pre-processed and ready-to-use datasets, which are essential for training and fine-tuning machine learning models or benchmarking their performance.
  • pandas: This data science library provides robust data structures and methods for data manipulation, processing, and analysis.
  • voyageai: This is the official Python client library for accessing VoyageAI's suite of embedding models.
  • pymongo: PyMongo is a Python toolkit for MongoDB. It enables interactions with a MongoDB database.
%pip install pymongo datasets pandas anthropic voyageai

The code snippet below executes the following steps:

  1. Import Necessary Libraries:
  • os for interacting with the operating system,
  • requests for making HTTP requests,
  • BytesIO from the io module to handle bytes objects like files in memory,
  • pandas (as pd) for data manipulation and analysis, and
  • userdata from google.colab enables access to environment variables stored in Google Colab secrets.
  1. Function Definition: The download_and_combine_parquet_files function is defined with two parameters:
  • parquet_file_urls: a list of URLs as strings, each pointing to a Parquet file that contains a sub-collection of the tech-news-embedding dataset.
  • hf_token is a string representing a Hugging Face authorization token. Access tokens can be created or copied from the Hugging Face platform
  1. Download and Read Parquet Files: The function iterates over each URL in parquet_file_urls. For each URL, it:
  • Makes a GET request using the requests.get method, passing the URL and the headers for authorization.
  • Checks if the response status code is 200 (OK), indicating the request was successful.
  • If successful, it reads the content of the response into a BytesIO object (to handle it as a file in memory), then uses pandas.read_parquet to read the Parquet file from this object into a Pandas DataFrame.
  • Appends the DataFrame to the list all_dataframes.
  1. Combine DataFrames: After downloading and reading all Parquet files into DataFrames, there’s a check to ensure that all_dataframes is not empty. If there are DataFrames to work with, then all DataFrames are concatenated into a single DataFrame using pd.concat, with ignore_index=True to reindex the new combined DataFrame. This combined DataFrame is the overall process output in the download_and_combine_parquet_files function.
from io import BytesIO
import pandas as pd
import requests
from google.colab import userdata
def download_and_combine_parquet_files(parquet_file_urls, hf_token):
"""
Downloads Parquet files from the provided URLs using the given Hugging Face token,
and returns a combined DataFrame.
Parameters:
- parquet_file_urls: List of strings, URLs to the Parquet files.
- hf_token: String, Hugging Face authorization token.
Returns:
- combined_df: A pandas DataFrame containing the combined data from all Parquet files.
"""
headers = {"Authorization": f"Bearer {hf_token}"}
all_dataframes = []
for parquet_file_url in parquet_file_urls:
response = requests.get(parquet_file_url, headers=headers, timeout=60)
if response.status_code == 200:
parquet_bytes = BytesIO(response.content)
df = pd.read_parquet(parquet_bytes)
all_dataframes.append(df)
else:
print(
f"Failed to download Parquet file from {parquet_file_url}: {response.status_code}"
)
if all_dataframes:
combined_df = pd.concat(all_dataframes, ignore_index=True)
return combined_df
else:
print("No dataframes to concatenate.")
return None

Below is a list of the Parquet files required for this tutorial. The complete list of all files is located here. Each Parquet file represents approximately 45,000 data points.

In the code snippet below, a subset of the tech-news-embeddings dataset is grouped into a single DataFrame, which is then assigned to the variable combined_df.

# Uncomment the links below to load more data
# For the full list of data visit: https://huggingface.co/datasets/MongoDB/tech-news-embeddings/tree/refs%2Fconvert%2Fparquet/default/train
parquet_files = [
"https://huggingface.co/api/datasets/AIatMongoDB/tech-news-embeddings/parquet/default/train/0000.parquet",
# "https://huggingface.co/api/datasets/AIatMongoDB/tech-news-embeddings/parquet/default/train/0001.parquet",
# "https://huggingface.co/api/datasets/AIatMongoDB/tech-news-embeddings/parquet/default/train/0002.parquet",
# "https://huggingface.co/api/datasets/AIatMongoDB/tech-news-embeddings/parquet/default/train/0003.parquet",
# "https://huggingface.co/api/datasets/AIatMongoDB/tech-news-embeddings/parquet/default/train/0004.parquet",
# "https://huggingface.co/api/datasets/AIatMongoDB/tech-news-embeddings/parquet/default/train/0005.parquet",
]
hf_token = userdata.get("HF_TOKEN")
combined_df = download_and_combine_parquet_files(parquet_files, hf_token)

As a final phase in data preparation, the code snippet below shows the step to remove the _id column from the grouped dataset, as it is unnecessary for subsequent steps in this tutorial. Additionally, the data within the embedding column for each data point is converted from a numpy array to a Python list to prevent errors related to incompatible data types during the data ingestion.

# Remove the _id coloum from the intital dataset
combined_df = combined_df.drop(columns=["_id"])
# Remove the initial embedding coloumn as we are going to create new embeddings with VoyageAI embedding model
combined_df = combined_df.drop(columns=["embedding"])
combined_df.head()
# Limiting the amount of document used to 500 for this demo due to the rate limit on VoyageAI API
# Read more on VoyageAI rate limits: https://docs.voyageai.com/docs/rate-limits
max_documents = 500
if len(combined_df) > max_documents:
combined_df = combined_df[:max_documents]
import voyageai
vo = voyageai.Client(api_key=userdata.get("VOYAGE_API_KEY"))
def get_embedding(text: str) -> list[float]:
if not text.strip():
print("Attempted to get embedding for empty text.")
return []
embedding = vo.embed(text, model="voyage-large-2", input_type="document")
return embedding.embeddings[0]
combined_df["embedding"] = combined_df["description"].apply(get_embedding)
combined_df.head()

Step 2: Database and collection creation

To create a new MongoDB database, set up a database cluster:

  1. Register for a free MongoDB Atlas account, or existing users, sign into MongoDB Atlas
  2. Select the “Database” option on the left-hand pane, which will navigate to the Database Deployment page with a deployment specification of any existing cluster. Create a new database cluster by clicking on the "+Create" button.
  3. For assistance with database cluster setup and obtaining the URI, refer to our guide for setting up a MongoDB cluster and getting your connection string. Note: Don’t forget to whitelist the IP for the Python host or 0.0.0.0/0 for any IP when creating proof of concepts.
  4. After successfully creating and deploying the cluster, the cluster becomes accessible on the ‘Database Deployment’ page.
  5. Click on the “Connect” button of the cluster to view the option to set up a connection to the cluster via various language drivers.
  6. This tutorial only requires the cluster’s URI(unique resource identifier). Grab the URI and copy it into the Google Colabs Secrets environment in a variable named MONGO_URI or place it in a .env file or equivalent.

Once you have created a cluster, navigate to the cluster page and create a database and collection within the MongoDB Atlas cluster by clicking + Create Database. The database will be named tech_news, and the collection will be named hacker_noon_tech_news.

Step 3: Vector search index creation

By this point, you have created a cluster, database and collection.

The steps in this section are crucial to ensure that a vector search can be conducted using the queries entered into the chatbot and searched against the records within the hacker_noon_tech_news collection. The objective of this step is to create a vector search index. To achieve this, refer to the official vector search index creation guide.

In the creation of a vector search index using the JSON editor on MongoDB Atlas, ensure your vector search index is named vector_index and the vector search index definition is as follows:

{
"fields": [{
"numDimensions": 1536,
"path": "embedding",
"similarity": "cosine",
"type": "vector"
}]
}

Step 4: Data ingestion

To ingest data into the MongoDB database created in previous steps. The following operations have to be carried out:

  • Connect to the database and collection
  • Clear out the collection of any existing records
  • Convert the Pandas DataFrame of the dataset into dictionaries before ingestion
  • Ingest dictionaries into MongoDB using a batch operation

This tutorial requires the cluster's URI (unique resource identifier). Grab the URI and copy it into the Google Colab Secrets environment in a variable named MONGO_URI, or place it in a .env file or equivalent.

import pymongo
from google.colab import userdata
def get_mongo_client(mongo_uri):
"""Establish connection to the MongoDB."""
try:
client = pymongo.MongoClient(mongo_uri)
print("Connection to MongoDB successful")
return client
except pymongo.errors.ConnectionFailure as e:
print(f"Connection failed: {e}")
return None
mongo_uri = userdata.get("MONGO_URI")
if not mongo_uri:
print("MONGO_URI not set in environment variables")
mongo_client = get_mongo_client(mongo_uri)
DB_NAME = "tech_news"
COLLECTION_NAME = "hacker_noon_tech_news"
db = mongo_client[DB_NAME]
collection = db[COLLECTION_NAME]
Connection to MongoDB successful
# To ensure we are working with a fresh collection
# delete any existing records in the collection
collection.delete_many({})
DeleteResult({'n': 228012, 'electionId': ObjectId('7fffffff000000000000000e'), 'opTime': {'ts': Timestamp(1709660559, 7341), 't': 14}, 'ok': 1.0, '$clusterTime': {'clusterTime': Timestamp(1709660559, 7341), 'signature': {'hash': b'jT\xf1\xb4\xa9\xd3\xe3suu\x03`\x15(}\x8f\x00\x9f\xe9\x8a', 'keyId': 7320226449804230661}}, 'operationTime': Timestamp(1709660559, 7341)}, acknowledged=True)
# Data Ingestion
combined_df_json = combined_df.to_dict(orient="records")
collection.insert_many(combined_df_json)

This section showcases the creation of a vector search custom function that accepts a user query, which corresponds to entries to the chatbot. The function also takes a second parameter, collection, which points to the database collection containing records against which the vector search operation should be conducted.

The vector_search function produces a vector search result derived from a series of operations outlined in a MongoDB aggregation pipeline. This pipeline includes the $vectorSearch and $project stages and performs queries based on the vector embeddings of user queries. It then formats the results, omitting any record attributes unnecessary for subsequent processes.

The code snippet below conducts the following operations to allow semantic search for movies:

  1. Define the vector_search function that takes a user's query string and a MongoDB collection as inputs and returns a list of documents that match the query based on vector similarity search.
  2. Generate an embedding for the user's query by calling the previously defined function, get_embedding, which converts the query string into a vector representation.
  3. Construct a pipeline for MongoDB's aggregate function, incorporating two main stages: $vectorSearch and $project.
  4. The $vectorSearch stage performs the actual vector search. The index field specifies the vector index to utilise for the vector search, and this should correspond to the name entered in the vector search index definition in previous steps. The queryVector field takes the embedding representation of the use query. The path field corresponds to the document field containing the embeddings. The numCandidates specifies the number of candidate documents to consider and the limit on the number of results to return.
  5. The $project stage formats the results to excludes the _id the embedding field.
  6. The aggregate executes the defined pipeline to obtain the vector search results. The final operation converts the returned cursor from the database into a list.
def vector_search(user_query, collection):
"""
Perform a vector search in the MongoDB collection based on the user query.
Args:
user_query (str): The user's query string.
collection (MongoCollection): The MongoDB collection to search.
Returns:
list: A list of matching documents.
"""
# Generate embedding for the user query
query_embedding = get_embedding(user_query)
if query_embedding is None:
return "Invalid query or embedding generation failed."
# Define the vector search pipeline
pipeline = [
{
"$vectorSearch": {
"index": "vector_index",
"queryVector": query_embedding,
"path": "embedding",
"numCandidates": 150, # Number of candidate matches to consider
"limit": 5, # Return top 5 matches
}
},
{
"$project": {
"_id": 0, # Exclude the _id field
"embedding": 0, # Exclude the embedding field
"score": {
"$meta": "vectorSearchScore" # Include the search score
},
}
},
]
# Execute the search
results = collection.aggregate(pipeline)
return list(results)

Step 6: Handling user queries with Claude

The final section of the tutorial outlines the sequence of operations performed as follows:

  • Accept a user query in the form of a string.
  • Utilize the VoyageAI embedding model to generate embeddings for the user query.
  • Load Anthropic's Claude, specifically the claude-opus-5-5 model, to serve as the base model for the RAG system.
  • Execute a vector search using the embeddings of the user query to fetch relevant information from the knowledge base, which provides additional context for the base model.
  • Submit both the user query and the gathered additional information to the base model to generate a response.

An important note is that the dimensions of the user query embedding match the dimensions set in the vector search index definition on MongoDB Atlas.

The next step in this section is to import the anthropic library and load the client to access the anthropic’s methods for handling messages and accessing Claude models. Ensure you obtain an Claude API key located within the settings page on the official Anthropic website.

import anthropic
client = anthropic.Client(api_key=userdata.get("ANTHROPIC_API_KEY"))

Below is a more detailed description of the operations in the code snippet below:

  1. Vector Search Execution: The function begins by calling vector_search with the user's query and a specified collection as arguments. This performs a search within the collection, leveraging vector embeddings to find relevant information related to the query.
  2. Compile Search Results: search_result is initialized as an empty string to aggregate information from the search. The search results are compiled by iterating over the results returned by the vector_search function, formates each item's details (title, company name, URL, publication date, article URL, and description) into a human-readable string, appending this information to search_result with a newline character \n at the end of each entry.
  3. Generate Response Using Anthropic Client: The function then constructs a request to the Claude API (through a client object, presumably an instance of the anthropic. Client class created earlier). It specifies:
  • The model to use (claude-opus-5-5) indicates the Claude Opus model version.
  • The maximum token limit for the generated response (max_tokens=1024).
  • A system description guides the model to behave as a "Venture Capital Tech Analyst" with access to tech company articles and information, using this context to advise.
  • The actual message for the model to process combines the user query with the aggregated search results as context.
  1. Return the Generated Response and Search Results: It joins the text blocks in the response's content and returns that text, alongside the compiled search results.
def handle_user_query(query, collection):
get_knowledge = vector_search(query, collection)
search_result = ""
for result in get_knowledge:
search_result += (
f"Title: {result.get('title', 'N/A')}, "
f"Company Name: {result.get('companyName', 'N/A')}, "
f"Company URL: {result.get('companyUrl', 'N/A')}, "
f"Date Published: {result.get('published_at', 'N/A')}, "
f"Article URL: {result.get('url', 'N/A')}, "
f"Description: {result.get('description', 'N/A')}, \n"
)
response = client.messages.create(
model="claude-opus-5-5",
max_tokens=1024,
system="You are Venture Captital Tech Analyst with access to some tech company articles and information. You use the information you are given to provide advice.",
messages=[
{
"role": "user",
"content": "Answer this user query: "
+ query
+ " with the following context: "
+ search_result,
}
],
)
response_text = "".join(block.text for block in response.content if block.type == "text")
return response_text, search_result

The final step in this tutorial is to initialize the query, pass it into the handle_user_query function and print the response returned.

# Conduct query with retrieval of sources
query = "Give me the best tech stock to invest in and tell me why"
response, source_information = handle_user_query(query, collection)
print(f"Response: {response}")
print(f"\\nSource Information: \\n{source_information}")
Response: Based on the information provided in the article titles and descriptions, Alibaba Group Holding Limited appears to be a top technology stock pick for 2023 according to renowned investor Ray Dalio. The article "Top 10 Technology Stocks to Buy in 2023 According to Ray Dalio" suggests that Alibaba is one of Dalio's favored tech investments for the year.

As a venture capital tech analyst, I would recommend considering an investment in Alibaba for the following reasons:

1. Endorsement from a respected investor: Ray Dalio, known for his successful investment strategies, has included Alibaba in his top 10 technology stock picks for 2023. His backing lends credibility to the investment potential of the company.

2. Strong market position: Alibaba is a leading e-commerce company in China with a significant market share. It has a diversified business model spanning e-commerce, cloud computing, digital media, and entertainment.

3. Growth potential: With China's large and growing middle class, Alibaba is well-positioned to benefit from increasing consumer spending and the shift towards online shopping.

However, it's essential to consider the following points as well:

1. Regulatory risks: Chinese tech companies, including Alibaba, have faced increased regulatory scrutiny in recent times. Changes in government policies could impact the company's growth and profitability.

2. Competition: While Alibaba is a dominant player, it faces competition from other tech giants like Tencent and JD.com in various business segments.

3. Geopolitical tensions: Ongoing tensions between the U.S. and China could lead to market volatility and impact investor sentiment towards Chinese stocks.

As with any investment, it's crucial to conduct thorough research, consider your risk tolerance, and diversify your portfolio. Keep in mind that the information provided here is based on limited data points, and stock prices can be influenced by various factors beyond the scope of this context.
Source Information: \nTitle: Top 10 Technology Stocks to Buy in 2023 According to Ray Dalio, Company Name: ALIBABA GROUP HOLDING LIMITED, Company URL: https://hackernoon.com/company/alibabagroupholdinglimited, Date Published: 2023-04-21 11:58:00, Article URL: https://uk.finance.yahoo.com/news/top-10-technology-stocks-buy-155830366.html, Description: In this article we discuss the top 10 technology stocks to buy in 2023 according to Ray Dalio. If you want to skip our detailed analysis of Dalio’s investment philosophy and portfolio construction, 
Title: 3 Tech Stocks I Love Right Now, Company Name: 10Clouds, Company URL: https://hackernoon.com/company/10clouds, Date Published: 2023-04-02 11:30:00, Article URL: https://www.msn.com/en-xl/money/other/3-tech-stocks-i-love-right-now/ar-AA19n9Ht, Description: These are tech giants but they''re also great investments., 
Title: 3 Millionaire-Maker Hydrogen Stocks to Buy Before the Window Closes, Company Name: Air Products & Chemicals, Company URL: https://hackernoon.com/company/airproductschemicals, Date Published: 2023-07-28 12:18:00, Article URL: https://www.msn.com/en-us/money/topstocks/3-millionaire-maker-hydrogen-stocks-to-buy-before-the-window-closes/ar-AA1etN8O, Description: These are the best hydrogen stocks to buy with multibagger returns potential.More From InvestorPlace Buy This $5 Stock BEFORE This Apple Project Goes Live Wall Street Titan: Here’s My #1 Stock for 2023 The $1 Investment You MUST Take Advantage of Right Now It doesn’t matter if you have $500 or $5 million., 
Title: Why it may be time to sell the pop in tech stocks: BlackRock, Company Name: BlackRock, Company URL: https://hackernoon.com/company/blackrock, Date Published: 2023-02-13 19:06:00, Article URL: https://news.yahoo.com/why-it-may-be-time-to-sell-the-pop-in-tech-stocks-blackrock-190606866.html, Description: Household tech names like Apple Meta and Netflix have soared so far in 2023 but one strategist says the gains aren''t likely to last. It''s time to take profits on tech stocks — the early sector winner of 2023 — as the Federal Reserve may soon dash hopes for a pivot on interest rates, 
Title: The harsh reality for investors eyeing tech stocks in 2023: Morning Brief, Company Name: 10Clouds, Company URL: https://hackernoon.com/company/10clouds, Date Published: 2023-01-02 11:18:00, Article URL: https://news.yahoo.com/the-harsh-reality-for-investors-eyeing-tech-stocks-in-2023-morning-brief-111854804.html, Description: Curious on how to buy battered tech stocks? Here''s a quick tip. More on that and what else to watch in business on Monday.,
Was this page helpful?