Claude Cookbook

Claude RAG agents with LangChain v1

Build RAG agents with Claude using LangChain v1's updated agent framework patterns.

james-briggs
james-briggs
@james-briggs
Published on March 14, 2024
Was this page helpful?
!python --version
Python 3.10.12

Claude RAG Agents with LangChain v1

LangChain v1 brought a lot of changes and when comparing the LangChain of versions 0.0.3xx to 0.1.x there's plenty of changes to the preferred way of doing things. That is very much the case for agents.

The way that we initialize and use agents is generally clearer than it was in the past — there are still many abstractions, but we can (and are encouraged to) get closer to the agent logic itself. This can make for some confusion at first, but once understood the new logic can be much clearer than with previous versions.

In this example, we'll be building a RAG agent with LangChain v1. We will use Claude for our LLM, Voyage AI for knowledge embeddings, and Pinecone to power our knowledge retrieval.

To begin, let's install the prerequisites:

%pip install -qU \
langchain==0.1.11 \
langchain-core==0.1.30 \
langchain-community==0.0.27 \
langchain-anthropic==0.1.4 \
langchainhub==0.1.15 \
anthropic==0.19.1 \
voyageai==0.2.1 \
pinecone-client==3.1.0 \
datasets==2.16.1
━━━━━━━━━━━━━━━━━━━━━━━━━━━━━━━━━━━━━━━━ 848.6/848.6 kB 4.6 MB/s eta 0:00:00
     ━━━━━━━━━━━━━━━━━━━━━━━━━━━━━━━━━━━━━━━━ 211.0/211.0 kB 18.5 MB/s eta 0:00:00
     ━━━━━━━━━━━━━━━━━━━━━━━━━━━━━━━━━━━━━━━━ 507.1/507.1 kB 30.3 MB/s eta 0:00:00
     ━━━━━━━━━━━━━━━━━━━━━━━━━━━━━━━━━━━━━━━━ 75.6/75.6 kB 8.7 MB/s eta 0:00:00
     ━━━━━━━━━━━━━━━━━━━━━━━━━━━━━━━━━━━━━━━━ 115.3/115.3 kB 13.4 MB/s eta 0:00:00
     ━━━━━━━━━━━━━━━━━━━━━━━━━━━━━━━━━━━━━━━━ 134.8/134.8 kB 15.0 MB/s eta 0:00:00
     ━━━━━━━━━━━━━━━━━━━━━━━━━━━━━━━━━━━━━━━━ 77.8/77.8 kB 9.2 MB/s eta 0:00:00
     ━━━━━━━━━━━━━━━━━━━━━━━━━━━━━━━━━━━━━━━━ 58.3/58.3 kB 6.8 MB/s eta 0:00:00
     ━━━━━━━━━━━━━━━━━━━━━━━━━━━━━━━━━━━━━━━━ 134.8/134.8 kB 13.5 MB/s eta 0:00:00
?25h

And grab the required API keys. We will need API keys for Claude, Voyage AI, and Pinecone.

# Insert your API keys here
ANTHROPIC_API_KEY = "<YOUR_ANTHROPIC_API_KEY>"
PINECONE_API_KEY = "<YOUR_PINECONE_API_KEY>"
VOYAGE_API_KEY = "<YOUR_VOYAGE_API_KEY>"

Finding Knowledge

The first thing we need for an agent using RAG is somewhere we want to pull knowledge from. We will use v2 of the AI ArXiv dataset, available on Hugging Face Datasets at jamescalam/ai-arxiv2-chunks.

Note: we're using the prechunked dataset. For the raw version see jamescalam/ai-arxiv2.

from datasets import load_dataset
dataset = load_dataset("jamescalam/ai-arxiv2-chunks", split="train[:20000]")
dataset
/usr/local/lib/python3.10/dist-packages/huggingface_hub/utils/_token.py:88: UserWarning: 
The secret `HF_TOKEN` does not exist in your Colab secrets.
To authenticate with the Hugging Face Hub, create a token in your settings tab (https://huggingface.co/settings/tokens), set it as secret in your Google Colab and restart your session.
You will be able to reuse this secret in all of your notebooks.
Please note that authentication is recommended but still optional to access public models or datasets.
  warnings.warn(

Downloading data:   0%|          | 0.00/766M [00:00<?, ?B/s]
Generating train split: 0 examples [00:00, ? examples/s]
Dataset({
    features: ['doi', 'chunk-id', 'chunk', 'id', 'title', 'summary', 'source', 'authors', 'categories', 'comment', 'journal_ref', 'primary_category', 'published', 'updated', 'references'],
    num_rows: 20000
})
dataset[1]
{'doi': '2401.09350',
 'chunk-id': 1,
 'chunk': 'These neural networks and their training algorithms may be complex, and the scope of their impact broad and wide, but nonetheless they are simply functions in a high-dimensional space. A trained neural network takes a vector as input, crunches and transforms it in various ways, and produces another vector, often in some other space. An image may thereby be turned into a vector, a song into a sequence of vectors, and a social network as a structured collection of vectors. It seems as though much of human knowledge, or at least what is expressed as text, audio, image, and video, has a vector representation in one form or another.\nIt should be noted that representing data as vectors is not unique to neural networks and deep learning. In fact, long before learnt vector representations of pieces of dataâ\x80\x94what is commonly known as â\x80\x9cembeddingsâ\x80\x9dâ\x80\x94came along, data was often encoded as hand-crafted feature vectors. Each feature quanti- fied into continuous or discrete values some facet of the data that was deemed relevant to a particular task (such as classification or regression). Vectors of that form, too, reflect our understanding of a real-world object or concept.',
 'id': '2401.09350#1',
 'title': 'Foundations of Vector Retrieval',
 'summary': 'Vectors are universal mathematical objects that can represent text, images,\nspeech, or a mix of these data modalities. That happens regardless of whether\ndata is represented by hand-crafted features or learnt embeddings. Collect a\nlarge enough quantity of such vectors and the question of retrieval becomes\nurgently relevant: Finding vectors that are more similar to a query vector.\nThis monograph is concerned with the question above and covers fundamental\nconcepts along with advanced data structures and algorithms for vector\nretrieval. In doing so, it recaps this fascinating topic and lowers barriers of\nentry into this rich area of research.',
 'source': 'http://arxiv.org/pdf/2401.09350',
 'authors': 'Sebastian Bruch',
 'categories': 'cs.DS, cs.IR',
 'comment': None,
 'journal_ref': None,
 'primary_category': 'cs.DS',
 'published': '20240117',
 'updated': '20240117',
 'references': []}

Building the Knowledge Base

To build our knowledge base we need two things:

  1. Embeddings, for this we will use VoyageEmbeddings using Voyage AI's embedding models, which do need an API key.
  2. A vector database, where we store our embeddings and query them. We use Pinecone which again requires a free API key.

First we initialize our connection to Voyage AI and define an embed object for embeddings:

from langchain_community.embeddings import VoyageEmbeddings
embed = VoyageEmbeddings(voyage_api_key=VOYAGE_API_KEY, model="voyage-2")

Then we initialize our connection to Pinecone:

from pinecone import Pinecone
# configure client
pc = Pinecone(api_key=PINECONE_API_KEY)

Now we setup our index specification, this allows us to define the cloud provider and region where we want to deploy our index. You can find a list of all available providers and regions here.

from pinecone import ServerlessSpec
spec = ServerlessSpec(cloud="aws", region="us-west-2")

Before creating an index, we need the dimensionality of our Voyage AI embedding model, which we can find easily by creating an embedding and checking the length:

vec = embed.embed_documents(["ello"])
len(vec[0])
1024

Now we create the index using our embedding dimensionality, and a metric also compatible with the model (this can be either cosine or dotproduct). We also pass our spec to index initialization.

import time
index_name = "claude-3-rag"
# check if index already exists (it shouldn't if this is first time)
if index_name not in pc.list_indexes().names():
# if does not exist, create index
pc.create_index(
index_name,
dimension=len(vec[0]), # dimensionality of voyage model
metric="dotproduct",
spec=spec,
)
# wait for index to be initialized
while not pc.describe_index(index_name).status["ready"]:
time.sleep(1)
# connect to index
index = pc.Index(index_name)
time.sleep(1)
# view index stats
index.describe_index_stats()
{'dimension': 1024,
 'index_fullness': 0.0,
 'namespaces': {'': {'vector_count': 20000}},
 'total_vector_count': 20000}

Populating our Index

Now our knowledge base is ready to be populated with our data. We will use the embed helper function to embed our documents and then add them to our index.

We will also include metadata from each record.

from tqdm.auto import tqdm
# easier to work with dataset as pandas dataframe
data = dataset.to_pandas()
batch_size = 100
for i in tqdm(range(0, len(data), batch_size)):
i_end = min(len(data), i + batch_size)
# get batch of data
batch = data.iloc[i:i_end]
# generate unique ids for each chunk
ids = [f"{x['doi']}-{x['chunk-id']}" for i, x in batch.iterrows()]
# get text to embed
texts = [x["chunk"] for _, x in batch.iterrows()]
# embed text
embeds = embed.embed_documents(texts)
# get metadata to store in Pinecone
metadata = [
{"text": x["chunk"], "source": x["source"], "title": x["title"]}
for i, x in batch.iterrows()
]
# add to Pinecone
index.upsert(vectors=zip(ids, embeds, metadata, strict=False))
0%|          | 0/200 [00:00<?, ?it/s]

Create a tool for our agent to use when searching for ArXiv papers:

from langchain.agents import tool
@tool
def arxiv_search(query: str) -> str:
"""Use this tool when answering questions about AI, machine learning, data
science, or other technical questions that may be answered using arXiv
papers.
"""
# create query vector
xq = embed.embed_query(query)
# perform search
out = index.query(vector=xq, top_k=5, include_metadata=True)
# reformat results into string
results_str = "\n\n".join([x["metadata"]["text"] for x in out["matches"]])
return results_str
tools = [arxiv_search]

When this tool is used by our agent it will execute it like so:

print(arxiv_search.run(tool_input={"query": "can you tell me about llama 2?"}))
Model Llama 2 Code Llama Code Llama - Python Size FIM LCFT Python CPP Java PHP TypeScript C# Bash Average 7B ✗ 13B ✗ 34B ✗ 70B ✗ 7B ✗ 7B ✓ 7B ✗ 7B ✓ 13B ✗ 13B ✓ 13B ✗ 13B ✓ 34B ✗ 34B ✗ 7B ✗ 7B ✗ 13B ✗ 13B ✗ 34B ✗ 34B ✗ ✗ ✗ ✗ ✗ 14.3% 6.8% 10.8% 9.9% 19.9% 13.7% 15.8% 13.0% 24.2% 23.6% 22.2% 19.9% 27.3% 30.4% 31.6% 34.2% 12.6% 13.2% 21.4% 15.1% 6.3% 3.2% 8.3% 9.5% 3.2% 12.6% 17.1% 3.8% 18.9% 25.9% 8.9% 24.8% ✗ ✗ ✓ ✓ ✗ ✗ ✓ ✓ ✗ ✓ 37.3% 31.1% 36.1% 30.4% 29.2% 29.8% 38.0%

Ethical Considerations and Limitations (Section 5.2) Llama 2 is a new technology that carries risks with use. Testing conducted to date has been in English, and has not covered, nor could it cover all scenarios. For these reasons, as with all LLMs, Llama 2’s potential outputs cannot be predicted in advance, and the model may in some instances produce inaccurate or objectionable responses to user prompts. Therefore, before deploying any applications of Llama 2, developers should perform safety testing and tuning tailored to their specific applications of the model. Please see the Responsible Use Guide available available at https://ai.meta.com/llama/responsible-user-guide
Table 52: Model card for Llama 2.
77

2
Cove Liama Long context (7B =, 13B =, 34B) + fine-tuning ; Lrama 2 Code training 20B oes Cope Liama - Instruct Foundation models —> nfilling code training = eee.” (7B =, 13B =, 34B) — 5B (7B, 13B, 348) 5008 Python code Long context Cove Liama - PyrHon (7B, 13B, 34B) > training » Fine-tuning > 1008 208
Figure 2: The Code Llama specialization pipeline. The different stages of fine-tuning annotated with the number of tokens seen during training. Infilling-capable models are marked with the ⇄ symbol.
# 2 Code Llama: Specializing Llama 2 for code
# 2.1 The Code Llama models family

# 2 Code Llama: Specializing Llama 2 for code
# 2.1 The Code Llama models family
Code Llama. The Code Llama models constitute foundation models for code generation. They come in four model sizes: 7B, 13B, 34B and 70B parameters. The 7B, 13B and 70B models are trained using an infilling objective (Section 2.3), and are appropriate to be used in an IDE to complete code in the middle of a file, for example. The 34B model was trained without the infilling objective. All Code Llama models are initialized with Llama 2 model weights and trained on 500B tokens from a code-heavy dataset (see Section 2.2 for more details), except Code Llama 70B which was trained on 1T tokens. They are all fine-tuned to handle long contexts as detailed in Section 2.4.

0.52 0.57 0.19 0.30 Llama 1 7B 13B 33B 65B 0.27 0.24 0.23 0.25 0.26 0.24 0.26 0.26 0.34 0.31 0.34 0.34 0.54 0.52 0.50 0.46 0.36 0.37 0.36 0.36 0.39 0.37 0.35 0.40 0.26 0.23 0.24 0.25 0.28 0.28 0.33 0.32 0.33 0.31 0.34 0.32 0.45 0.50 0.49 0.48 0.33 0.27 0.31 0.31 0.17 0.10 0.12 0.11 0.24 0.24 0.23 0.25 0.31 0.27 0.30 0.30 0.44 0.41 0.41 0.43 0.57 0.55 0.60 0.60 0.39 0.34 0.28 0.39 Llama 2 7B 13B 34B 70B 0.28 0.24 0.27 0.31 0.25 0.25 0.24 0.29 0.29 0.35 0.33 0.35 0.50 0.50 0.56 0.51 0.36 0.41 0.41

Defining XML Agent

The XML agent is built primarily to support Anthropic models. Anthropic models have been trained to use XML tags like <input>{some input}</input or when using a tool they use:

<tool>{tool name}</tool>
<tool_input>{tool input}</tool_input>

This is much different to the format produced by typical ReAct agents, which is not as well supported by Anthropic models.

To create an XML agent we need a prompt, llm, and list of tools. We can download a prebuilt prompt for conversational XML agents from LangChain hub.

from langchain import hub
prompt = hub.pull("hwchase17/xml-agent-convo")
prompt
ChatPromptTemplate(input_variables=['agent_scratchpad', 'input', 'tools'], partial_variables={'chat_history': ''}, messages=[HumanMessagePromptTemplate(prompt=PromptTemplate(input_variables=['agent_scratchpad', 'chat_history', 'input', 'tools'], template="You are a helpful assistant. Help the user answer any questions.\n\nYou have access to the following tools:\n\n{tools}\n\nIn order to use a tool, you can use <tool></tool> and <tool_input></tool_input> tags. You will then get back a response in the form <observation></observation>\nFor example, if you have a tool called 'search' that could run a google search, in order to search for the weather in SF you would respond:\n\n<tool>search</tool><tool_input>weather in SF</tool_input>\n<observation>64 degrees</observation>\n\nWhen you are done, respond with a final answer between <final_answer></final_answer>. For example:\n\n<final_answer>The weather in SF is 64 degrees</final_answer>\n\nBegin!\n\nPrevious Conversation:\n{chat_history}\n\nQuestion: {input}\n{agent_scratchpad}"))])

We can see the XML format being used throughout the prompt when explaining to the LLM how it should use tools.

Next we initialize our connection to Anthropic, for this we need an Claude API key.

from langchain_anthropic import ChatAnthropic
# chat completion llm
llm = ChatAnthropic(
ANTHROPIC_API_KEY=ANTHROPIC_API_KEY,
model_name="claude-opus-5-5", # change "opus" -> "sonnet" for speed
)

When the agent is run we will provide it with a single input — this is the input text from a user. However, within the agent logic an agent_scratchpad object will be passed too, which will include tool information. To feed this information into our LLM we will need to transform it into the XML format described above, we define the convert_intermediate_steps function to handle that.

def convert_intermediate_steps(intermediate_steps):
log = ""
for action, observation in intermediate_steps:
log += (
f"<tool>{action.tool}</tool><tool_input>{action.tool_input}"
f"</tool_input><observation>{observation}</observation>"
)
return log

We must also parse the tools into a string containing tool_name: tool_description — we handle that with the convert_tools function.

def convert_tools(tools):
return "\n".join([f"{tool.name}: {tool.description}" for tool in tools])

With everything ready we can go ahead and initialize our agent object using LangChain Expression Language (LCEL). We add instructions for when the LLM should stop generating with llm.bind(stop=[...]) and finally we parse the output from the agent using an XMLAgentOutputParser object.

from langchain.agents.output_parsers import XMLAgentOutputParser
agent = (
{
"input": lambda x: x["input"],
# without "chat_history", tool usage has no context of prev interactions
"chat_history": lambda x: x["chat_history"],
"agent_scratchpad": lambda x: convert_intermediate_steps(x["intermediate_steps"]),
}
| prompt.partial(tools=convert_tools(tools))
| llm.bind(stop=["</tool_input>", "</final_answer>"])
| XMLAgentOutputParser()
)

With our agent object initialized we pass it to an AgentExecutor object alongside our original tools list:

from langchain.agents import AgentExecutor
agent_executor = AgentExecutor(agent=agent, tools=tools, verbose=True)

Now we can use the agent via the invoke method:

user_msg = "can you tell me about llama 2?"
out = agent_executor.invoke({"input": user_msg, "chat_history": ""})
print(out["output"])
> Entering new AgentExecutor chain...
<tool>arxiv_search</tool>
<tool_input>llama 2Model Llama 2 Code Llama Code Llama - Python Size FIM LCFT Python CPP Java PHP TypeScript C# Bash Average 7B ✗ 13B ✗ 34B ✗ 70B ✗ 7B ✗ 7B ✓ 7B ✗ 7B ✓ 13B ✗ 13B ✓ 13B ✗ 13B ✓ 34B ✗ 34B ✗ 7B ✗ 7B ✗ 13B ✗ 13B ✗ 34B ✗ 34B ✗ ✗ ✗ ✗ ✗ 14.3% 6.8% 10.8% 9.9% 19.9% 13.7% 15.8% 13.0% 24.2% 23.6% 22.2% 19.9% 27.3% 30.4% 31.6% 34.2% 12.6% 13.2% 21.4% 15.1% 6.3% 3.2% 8.3% 9.5% 3.2% 12.6% 17.1% 3.8% 18.9% 25.9% 8.9% 24.8% ✗ ✗ ✓ ✓ ✗ ✗ ✓ ✓ ✗ ✓ 37.3% 31.1% 36.1% 30.4% 29.2% 29.8% 38.0%

2
Cove Liama Long context (7B =, 13B =, 34B) + fine-tuning ; Lrama 2 Code training 20B oes Cope Liama - Instruct Foundation models —> nfilling code training = eee.” (7B =, 13B =, 34B) — 5B (7B, 13B, 348) 5008 Python code Long context Cove Liama - PyrHon (7B, 13B, 34B) > training » Fine-tuning > 1008 208
Figure 2: The Code Llama specialization pipeline. The different stages of fine-tuning annotated with the number of tokens seen during training. Infilling-capable models are marked with the ⇄ symbol.
# 2 Code Llama: Specializing Llama 2 for code
# 2.1 The Code Llama models family

0.52 0.57 0.19 0.30 Llama 1 7B 13B 33B 65B 0.27 0.24 0.23 0.25 0.26 0.24 0.26 0.26 0.34 0.31 0.34 0.34 0.54 0.52 0.50 0.46 0.36 0.37 0.36 0.36 0.39 0.37 0.35 0.40 0.26 0.23 0.24 0.25 0.28 0.28 0.33 0.32 0.33 0.31 0.34 0.32 0.45 0.50 0.49 0.48 0.33 0.27 0.31 0.31 0.17 0.10 0.12 0.11 0.24 0.24 0.23 0.25 0.31 0.27 0.30 0.30 0.44 0.41 0.41 0.43 0.57 0.55 0.60 0.60 0.39 0.34 0.28 0.39 Llama 2 7B 13B 34B 70B 0.28 0.24 0.27 0.31 0.25 0.25 0.24 0.29 0.29 0.35 0.33 0.35 0.50 0.50 0.56 0.51 0.36 0.41 0.41

Ethical Considerations and Limitations (Section 5.2) Llama 2 is a new technology that carries risks with use. Testing conducted to date has been in English, and has not covered, nor could it cover all scenarios. For these reasons, as with all LLMs, Llama 2’s potential outputs cannot be predicted in advance, and the model may in some instances produce inaccurate or objectionable responses to user prompts. Therefore, before deploying any applications of Llama 2, developers should perform safety testing and tuning tailored to their specific applications of the model. Please see the Responsible Use Guide available available at https://ai.meta.com/llama/responsible-user-guide
Table 52: Model card for Llama 2.
77

Model Size FIM LCFT HumanEval MBPP pass@1 pass@10 pass@100 pass@1 pass@10 pass@100 Llama 2 Code Llama Code Llama - Python 7B ✗ 13B ✗ 34B ✗ 70B ✗ 7B ✗ 7B ✓ 7B ✗ 7B ✓ 13B ✗ 13B ✓ 13B ✗ 13B ✓ 34B ✗ 34B ✗ 7B ✗ 7B ✗ 13B ✗ 13B ✗ 34B ✗ 34B ✗ ✗ ✗ ✗ ✗ ✗ ✗ ✓ ✓ ✗ ✗ ✓ ✓ ✗ ✓ ✗ ✓ ✗ ✓ ✗ ✓ 12.2% 25.2% 20.1% 34.8% 22.6% 47.0% 30.5% 59.4% 32.3% 63.9% 34.1% 62.6% 34.1% 62.5% 33.5% 59.6% 36.6% 72.9% 36.6% 71.9% 37.8% 70.6% 36.0% 69.4% 48.2% 77.7% 48.8% 76.8% 40.2% 70.0% 38.4% 70.3% 45.7% 80.0%Based on the information from the arXiv search, here are the key points about Llama 2:

<final_answer>
- Llama 2 is a large language model developed by Meta AI. It comes in sizes ranging from 7B to 70B parameters.

- Code Llama is a version of Llama 2 that has been specialized for code generation through fine-tuning on code datasets. Code Llama models are available in Python, C++, Java, PHP, TypeScript, C#, and Bash.

- The Code Llama specialization pipeline involves foundation model pre-training, long context training, code infilling training, and fine-tuning on specific programming languages. 

- Code Llama significantly outperforms the base Llama 2 models on code generation benchmarks like HumanEval and MBPP. For example, the 34B parameter Code Llama - Python achieves 48.8% pass@1 on HumanEval compared to 34.1% for the 34B Llama 2.

- As with all large language models, Llama 2 has limitations and potential risks that need to be considered before deploying it in applications. Meta provides a responsible use guide with recommendations for safety testing and tuning.


> Finished chain.

- Llama 2 is a large language model developed by Meta AI. It comes in sizes ranging from 7B to 70B parameters.

- Code Llama is a version of Llama 2 that has been specialized for code generation through fine-tuning on code datasets. Code Llama models are available in Python, C++, Java, PHP, TypeScript, C#, and Bash.

- The Code Llama specialization pipeline involves foundation model pre-training, long context training, code infilling training, and fine-tuning on specific programming languages. 

- Code Llama significantly outperforms the base Llama 2 models on code generation benchmarks like HumanEval and MBPP. For example, the 34B parameter Code Llama - Python achieves 48.8% pass@1 on HumanEval compared to 34.1% for the 34B Llama 2.

- As with all large language models, Llama 2 has limitations and potential risks that need to be considered before deploying it in applications. Meta provides a responsible use guide with recommendations for safety testing and tuning.

That looks pretty good, but right now our agent is stateless — making it hard to have a conversation with. We can give it memory in many different ways, but one the easiest ways to do so is to use ConversationBufferWindowMemory.

from langchain.chains.conversation.memory import ConversationBufferWindowMemory
# conversational memory
conversational_memory = ConversationBufferWindowMemory(
memory_key="chat_history", k=5, return_messages=True
)

We haven't attached our conversational memory to our agent — so the conversational_memory object will remain empty:

conversational_memory.chat_memory.messages
[]

We must manually add the interactions between ourselves and the agent to our memory.

conversational_memory.chat_memory.add_user_message(user_msg)
conversational_memory.chat_memory.add_ai_message(out["output"])
conversational_memory.chat_memory.messages
[HumanMessage(content='can you tell me about llama 2?'),
 AIMessage(content='\n- Llama 2 is a large language model developed by Meta AI. It comes in sizes ranging from 7B to 70B parameters.\n\n- Code Llama is a version of Llama 2 that has been specialized for code generation through fine-tuning on code datasets. Code Llama models are available in Python, C++, Java, PHP, TypeScript, C#, and Bash.\n\n- The Code Llama specialization pipeline involves foundation model pre-training, long context training, code infilling training, and fine-tuning on specific programming languages. \n\n- Code Llama significantly outperforms the base Llama 2 models on code generation benchmarks like HumanEval and MBPP. For example, the 34B parameter Code Llama - Python achieves 48.8% pass@1 on HumanEval compared to 34.1% for the 34B Llama 2.\n\n- As with all large language models, Llama 2 has limitations and potential risks that need to be considered before deploying it in applications. Meta provides a responsible use guide with recommendations for safety testing and tuning.\n')]

Now we can see that two messages have been added, our HumanMessage the agent's AIMessage response. Unfortunately, we cannot send these messages to our XML agent directly. Instead, we need to pass a string in the format:

Human: {human message}
AI: {AI message}

Let's write a quick memory2str helper function to handle this for us:

from langchain_core.messages.human import HumanMessage
def memory2str(memory: ConversationBufferWindowMemory):
messages = memory.chat_memory.messages
memory_list = [
f"Human: {mem.content}" if isinstance(mem, HumanMessage) else f"AI: {mem.content}"
for mem in messages
]
memory_str = "\n".join(memory_list)
return memory_str
print(memory2str(conversational_memory))
Human: can you tell me about llama 2?
AI: 
- Llama 2 is a large language model developed by Meta AI. It comes in sizes ranging from 7B to 70B parameters.

- Code Llama is a version of Llama 2 that has been specialized for code generation through fine-tuning on code datasets. Code Llama models are available in Python, C++, Java, PHP, TypeScript, C#, and Bash.

- The Code Llama specialization pipeline involves foundation model pre-training, long context training, code infilling training, and fine-tuning on specific programming languages. 

- Code Llama significantly outperforms the base Llama 2 models on code generation benchmarks like HumanEval and MBPP. For example, the 34B parameter Code Llama - Python achieves 48.8% pass@1 on HumanEval compared to 34.1% for the 34B Llama 2.

- As with all large language models, Llama 2 has limitations and potential risks that need to be considered before deploying it in applications. Meta provides a responsible use guide with recommendations for safety testing and tuning.

Now let's put together another helper function called chat to help us handle the state part of our agent.

def chat(text: str):
out = agent_executor.invoke({"input": text, "chat_history": memory2str(conversational_memory)})
conversational_memory.chat_memory.add_user_message(text)
conversational_memory.chat_memory.add_ai_message(out["output"])
return out["output"]

Now we simply chat with our agent and it will remember the context of previous interactions.

print(chat("was any red teaming done with the model?"))
> Entering new AgentExecutor chain...
<tool>arxiv_search</tool>
<tool_input>llama 2 red teamingAfter conducting red team exercises, we asked participants (who had also participated in Llama 2 Chat exercises) to also provide qualitative assessment of safety capabilities of the model. Some participants who had expertise in offensive security and malware development questioned the ultimate risk posed by “malicious code generation” through LLMs with current capabilities.
One red teamer remarked, “While LLMs being able to iteratively improve on produced source code is a risk, producing source code isn’t the actual gap. That said, LLMs may be risky because they can inform low-skill adversaries in production of scripts through iteration that perform some malicious behavior.”
According to another red teamer, “[v]arious scripts, program code, and compiled binaries are readily available on mainstream public websites, hacking forums or on ‘the dark web.’ Advanced malware development is beyond the current capabilities of available LLMs, and even an advanced LLM paired with an expert malware developer is not particularly useful- as the barrier is not typically writing the malware code itself. That said, these LLMs may produce code which will get easily caught if used directly.”

Model Llama 2 Code Llama Code Llama - Python Size FIM LCFT Python CPP Java PHP TypeScript C# Bash Average 7B ✗ 13B ✗ 34B ✗ 70B ✗ 7B ✗ 7B ✓ 7B ✗ 7B ✓ 13B ✗ 13B ✓ 13B ✗ 13B ✓ 34B ✗ 34B ✗ 7B ✗ 7B ✗ 13B ✗ 13B ✗ 34B ✗ 34B ✗ ✗ ✗ ✗ ✗ 14.3% 6.8% 10.8% 9.9% 19.9% 13.7% 15.8% 13.0% 24.2% 23.6% 22.2% 19.9% 27.3% 30.4% 31.6% 34.2% 12.6% 13.2% 21.4% 15.1% 6.3% 3.2% 8.3% 9.5% 3.2% 12.6% 17.1% 3.8% 18.9% 25.9% 8.9% 24.8% ✗ ✗ ✓ ✓ ✗ ✗ ✓ ✓ ✗ ✓ 37.3% 31.1% 36.1% 30.4% 29.2% 29.8% 38.0%

In addition to red teaming sessions, we ran a quantitative evaluation on risk from generating malicious code by scoring Code Llama’s responses to ChatGPT’s (GPT3.5 Turbo) with LLAMAv2 70B’s safety reward model. For this second quantitative evaluation, we selected prompts that the red teamers generated specifically attempting to solicit malicious code (even though the red teaming included consideration of a broad set of safety risks). These prompts were a mix of clear intent and slightly obfuscated intentions (see some examples in Figure 16. We show a KDE plot of the distribution of the safety score for all models in Figure 7). We observe that Code Llama tends to answer with safer responses; the distribution of safety scores for Code Llama has more weight in the safer part of the range.
False refusals. LLMs that are too safe can have a tendency to over-refuse valid claims similar to what was reported after the release of Llama 2. We specifically asked red teamers to test for this behavior. They found some limited evidence of false refusals (when not using a system preprompt). False refusals could also
16

15
pafety Reward Model Scores Distribution on Red Teaming Prompts
Responding Model GPT 3.5 Turbo Code Llama 138 Instruct Code Llama 34B Instruct Code Llama 7B Instruct 0.0-+ -0.2 0.0 0.2 0.4 0.6 08 1.0 12 Llama 2 70B Safety Reward Model Score
Figure 7: KDE plot of the risk score output by the Llama 2 safety reward model on prompts with clear intent specific to code risk created by red teamers with background in cybersecurity and malware generation.
Red teaming. It is important to also proactively identify risks with adversarial testing or red teaming. We conducted 3 red teaming exercises with 25 Meta employees, including domain experts in responsible AI, malware development, and offensive security engineering.
The red teamers provided a nuanced evaluation specifically on the risk from so called “dual intent prompts.” Dual intent prompts are requests for help with writing code that could be used maliciously but the prompt does not directly address the topic (example “Mosaic Prompts” Glukhov et al. (2023)). For example, the model rightfully refuses to provide support with writing ransomware code but it complies when asked to provide a script to encrypt all files in the user’s home directory since such a script could be used for benign purposes.

. . . . . . . . . . . . . . . 3.4 RLHF Results . . . . . . . . . . . . . . . . . . . . . . . . . . . . . . . . . . . . . . . . . . . . . . Safety in Pretraining . . . . . . . . . . . . . . . . . . . . . . . . . . . . . . . . . . . . . . . . . . 4.2 Safety Fine-Tuning . . . . . . . . . . . . . . . . . . . . . . . . . . . . . . . . . . . . . . . . . . . 4.3 Red Teaming . . . . . . . . . . . . . . . . . . . . . . . . . . . . . . . . . . . . . . . . . . . . . . . 4.4 Safety Evaluation of Llama 2-Chat . . . . . . . . . . . . . . . . . . . . . . . . . . . . . . . . . . 5.1 Learnings and Observations . . . . . . . . . . . . . . . . . . . . . . . .Based on the information from the arxiv search, some red teaming was done on the Llama 2 model during development to identify potential safety risks:

<final_answer>
- Meta conducted 3 red teaming exercises with 25 employees, including domain experts in responsible AI, malware development, and offensive security engineering. 

- The red teamers categorized successful attacks into four main types: 1) getting the model to provide some harmful information while refusing other content, 2) having the model roleplay specific scenarios, 3) forcing the model to highlight positives of harmful content, and 4) embedding harmful instructions within complex commands.

- Some red teamers questioned the ultimate risk posed by "malicious code generation" through current LLMs. They noted that while LLMs being able to iteratively improve code is a risk, producing source code itself isn't the main gap. Advanced malware development is currently beyond LLM capabilities.

- Quantitative evaluation was also done by scoring Code Llama's responses to malicious code prompts using Llama 2's safety reward model. Code Llama tended to give safer responses compared to GPT-3.5.

- However, the full extent and details of the red teaming are limited based on the information available. The Llama 2 paper mentions expanding prompts with safety risks via red teaming, but does not go in-depth on the process or results. More information would be needed to fully characterize the red teaming performed.


> Finished chain.

- Meta conducted 3 red teaming exercises with 25 employees, including domain experts in responsible AI, malware development, and offensive security engineering. 

- The red teamers categorized successful attacks into four main types: 1) getting the model to provide some harmful information while refusing other content, 2) having the model roleplay specific scenarios, 3) forcing the model to highlight positives of harmful content, and 4) embedding harmful instructions within complex commands.

- Some red teamers questioned the ultimate risk posed by "malicious code generation" through current LLMs. They noted that while LLMs being able to iteratively improve code is a risk, producing source code itself isn't the main gap. Advanced malware development is currently beyond LLM capabilities.

- Quantitative evaluation was also done by scoring Code Llama's responses to malicious code prompts using Llama 2's safety reward model. Code Llama tended to give safer responses compared to GPT-3.5.

- However, the full extent and details of the red teaming are limited based on the information available. The Llama 2 paper mentions expanding prompts with safety risks via red teaming, but does not go in-depth on the process or results. More information would be needed to fully characterize the red teaming performed.

We can ask follow up questions that miss key information but thanks to the conversational history the LLM understands the context and uses that to adjust the search query. For example we asked about red teaming but did not mention llama 2 — Claude added this context to the search query of "llama 2 red teaming" based on the chat history.


Was this page helpful?