Claude Cookbook

Retrieval-augmented generation using Pinecone

Connect Claude with Pinecone vector database for retrieval-augmented generation and semantic search.

Alex Albert
Alex Albert
@alexalbertt
Published on February 18, 2024
Was this page helpful?

Retrieval-Augmented Generation using Pinecone

This notebook demonstrates how to connect Claude with the data in your Pinecone vector database through a technique called retrieval-augmented generation (RAG). We will cover the following steps:

  1. Embedding a dataset using Voyage AI's embedding model
  2. Uploading the embeddings to a Pinecone index
  3. Retrieving information from the vector database
  4. Using Claude to answer questions with information from the database

Setup

First, let's install the necessary libraries and set the API keys we will need to use in this notebook. We will need to get a Claude API key, a free Pinecone API key, and a free Voyage AI API key.

%pip install anthropic datasets pinecone-client voyageai
# Insert your API keys here
ANTHROPIC_API_KEY = "<YOUR_ANTHROPIC_API_KEY>"
PINECONE_API_KEY = "<YOUR_PINECONE_API_KEY>"
VOYAGE_API_KEY = "<YOUR_VOYAGE_API_KEY>"

Download the dataset

Now let's download the Amazon products dataset which has over 10k Amazon product descriptions and load it into a DataFrame.

import pandas as pd
# Download the JSONL file
!wget https://www-cdn.anthropic.com/48affa556a5af1de657d426bcc1506cdf7e2f68e/amazon-products.jsonl
data = []
with open("amazon-products.jsonl") as file:
for line in file:
try:
data.append(eval(line)) # noqa: S307
except (SyntaxError, ValueError):
# Skip malformed lines in the dataset
pass
df = pd.DataFrame(data)
display(df.head())
len(df)

Vector Database

To create our vector database, we first need a free API key from Pinecone. Once we have the key, we can initialize the database as follows:

from pinecone import Pinecone
pc = Pinecone(api_key=PINECONE_API_KEY)

Next, we set up our index specification, which allows us to define the cloud provider and region where we want to deploy our index. You can find a list of all available providers and regions here.

from pinecone import ServerlessSpec
spec = ServerlessSpec(cloud="aws", region="us-west-2")

Then, we initialize the index. We will be using Voyage's "voyage-2" model for creating the embeddings, so we set the dimension to 1024.

import time
index_name = "amazon-products"
existing_indexes = [index_info["name"] for index_info in pc.list_indexes()]
# check if index already exists (it shouldn't if this is first time)
if index_name not in existing_indexes:
# if does not exist, create index
pc.create_index(
index_name,
dimension=1024, # dimensionality of voyage-2 embeddings
metric="dotproduct",
spec=spec,
)
# wait for index to be initialized
while not pc.describe_index(index_name).status["ready"]:
time.sleep(1)
# connect to index
index = pc.Index(index_name)
time.sleep(1)
# view index stats
index.describe_index_stats()

We should see that the new Pinecone index has a total_vector_count of 0, as we haven't added any vectors yet.

Embeddings

To get started with Voyage's embeddings, go here to get an API key.

Now let's set up our Voyage client and demonstrate how to create an embedding using the embed method. To learn more about using Voyage embeddings with Claude, see this notebook.

import voyageai
vo = voyageai.Client(api_key=VOYAGE_API_KEY)
texts = ["Sample text 1", "Sample text 2"]
result = vo.embed(texts, model="voyage-2", input_type="document")
print(result.embeddings[0])
print(result.embeddings[1])

Uploading data to the Pinecone index

With our embedding model set up, we can now take our product descriptions, embed them, and upload the embeddings to the Pinecone index.

from time import sleep
from tqdm.auto import tqdm
descriptions = df["text"].tolist()
batch_size = 100 # how many embeddings we create and insert at once
for i in tqdm(range(0, len(descriptions), batch_size)):
# find end of batch
i_end = min(len(descriptions), i + batch_size)
descriptions_batch = descriptions[i:i_end]
# create embeddings (try-except added to avoid RateLimitError. Voyage currently allows 300/requests per minute.)
done = False
while not done:
try:
res = vo.embed(descriptions_batch, model="voyage-2", input_type="document")
done = True
except Exception:
sleep(5)
embeds = [record for record in res.embeddings]
# create unique IDs for each text
ids_batch = [f"description_{idx}" for idx in range(i, i_end)]
# Create metadata dictionaries for each text
metadata_batch = [{"description": description} for description in descriptions_batch]
to_upsert = list(zip(ids_batch, embeds, metadata_batch, strict=False))
# upsert to Pinecone
index.upsert(vectors=to_upsert)

Making queries

With our index populated, we can start making queries to get results. We can take a natural language question, embed it, and query it against the index to return semantically similar product descriptions.

USER_QUESTION = (
"I want to get my daughter more interested in science. What kind of gifts should I get her?"
)
question_embed = vo.embed([USER_QUESTION], model="voyage-2", input_type="query")
results = index.query(vector=question_embed.embeddings, top_k=5, include_metadata=True)
results
{'matches': [{'id': 'description_1771',
              'metadata': {'description': 'Product Name: Scientific Explorer '
                                          'My First Science Kids Science '
                                          'Experiment Kit\n'
                                          '\n'
                                          'About Product: Experiments to spark '
                                          'creativity and curiosity | Grow '
                                          'watery crystals, create a rainbow '
                                          'in a plate, explore the science of '
                                          'color and more | Represents STEM '
                                          '(Science, Technology, Engineering, '
                                          'Math) principles – open ended toys '
                                          'to construct, engineer, explorer '
                                          'and experiment | Includes cross '
                                          'linked polyacrylamide, 3 color '
                                          'tablets, 3 mixing cups, 3 test '
                                          'tubes, caps and stand, pipette, '
                                          'mixing tray, magnifier and '
                                          'instructions | Recommended for '
                                          'children 4 years of age and older '
                                          'with adult supervision\n'
                                          '\n'
                                          'Categories: Toys & Games | Learning '
                                          '& Education | Science Kits & Toys'},
              'score': 0.772703767,
              'values': []},
             {'id': 'description_3133',
              'metadata': {'description': 'Product Name: Super Science Magnet '
                                          'Kit.\n'
                                          '\n'
                                          'About Product: \n'
                                          '\n'
                                          'Categories: Toys & Games | Learning '
                                          '& Education | Science Kits & Toys'},
              'score': 0.765997052,
              'values': []},
             {'id': 'description_1792',
              'metadata': {'description': 'Product Name: BRIGHT Atom Model - '
                                          'Student\n'
                                          '\n'
                                          'About Product: \n'
                                          '\n'
                                          'Categories: Toys & Games | Learning '
                                          '& Education | Science Kits & Toys'},
              'score': 0.765654,
              'values': []},
             {'id': 'description_1787',
              'metadata': {'description': 'Product Name: Thames & Kosmos '
                                          'Biology Genetics and DNA\n'
                                          '\n'
                                          'About Product: Learn the basics of '
                                          'genetics and DNA. | Assemble a '
                                          'model to see the elegant '
                                          'double-stranded Helical structure '
                                          "of DNA. | A parents' Choice Gold "
                                          'award winner | 20 experiments in '
                                          'the 48 page full color experiment '
                                          'manual and learning guide\n'
                                          '\n'
                                          'Categories: Toys & Games | Learning '
                                          '& Education | Science Kits & Toys'},
              'score': 0.765174091,
              'values': []},
             {'id': 'description_120',
              'metadata': {'description': 'Product Name: Educational Insights '
                                          "Nancy B's Science Club Binoculars "
                                          'and Wildlife Activity Journal\n'
                                          '\n'
                                          'About Product: From bird search and '
                                          'ecosystem challenges to creative '
                                          'writing and drawing exercises, this '
                                          'set is perfect for the nature lover '
                                          'in your life! | Includes 4x '
                                          'magnification binoculars and '
                                          '22-page activity journal packed '
                                          'with scientific activities! | '
                                          'Binoculars are lightweight, yet '
                                          'durable. | Supports STEM learning, '
                                          'providing hands-on experience with '
                                          'a key scientific tool. | Great '
                                          'introductory tool for young '
                                          'naturalists on-the-go! | Part of '
                                          "the Nancy B's Science Club line, "
                                          'designed to encourage scientific '
                                          'confidence. | Winner of the '
                                          "Parents' Choice Recommended Award. "
                                          '| Scientific experience designed '
                                          'specifically for kids ages 8-11.\n'
                                          '\n'
                                          'Categories: Electronics | Camera & '
                                          'Photo | Binoculars & Scopes | '
                                          'Binoculars'},
              'score': 0.765075564,
              'values': []}],
 'namespace': '',
 'usage': {'read_units': 6}}

These results are good, but we can optimize them even further. Using Claude, we can take the user's question and generate search keywords from it. This allows us to perform a wide, diverse search over the index to get more relevant product descriptions.

import anthropic
client = anthropic.Anthropic(api_key=ANTHROPIC_API_KEY)
def get_completion(prompt):
completion = client.completions.create(
model="claude-2.1",
prompt=prompt,
max_tokens_to_sample=1024,
)
return completion.completion
def create_keyword_prompt(question):
return f"""\n\nHuman: Given a question, generate a list of 5 very diverse search keywords that can be used to search for products on Amazon.
The question is: {question}
Output your keywords as a JSON that has one property "keywords" that is a list of strings. Only output valid JSON.\n\nAssistant:{{"""

With our Anthropic client setup and our prompt created, we can now begin to generate keywords from the question. We will output the keywords in a JSON object so we can easily parse them from Claude's output.

keyword_json = "{" + get_completion(create_keyword_prompt(USER_QUESTION))
print(keyword_json)
import json
# Extract the keywords from the JSON
data = json.loads(keyword_json)
keywords_list = data["keywords"]
print(keywords_list)

Now with our keywords in a list, let's embed each one, query it against the index, and return the top 3 most relevant product descriptions.

results_list = []
for keyword in keywords_list:
# get the embeddings for the keywords
query_embed = vo.embed([keyword], model="voyage-2", input_type="query")
# search for the embeddings in the Pinecone index
search_results = index.query(vector=query_embed.embeddings, top_k=3, include_metadata=True)
# append the search results to the list
for search_result in search_results.matches:
results_list.append(search_result["metadata"]["description"])
print(len(results_list))

Answering with Claude

Now that we have a list of product descriptions, let's format them into a search template Claude has been trained with and pass the formatted descriptions into another prompt.

# Formatting search results
def format_results(extracted: list[str]) -> str:
result = "\n".join(
[
f'<item index="{i + 1}">\n<page_content>\n{r}\n</page_content>\n</item>'
for i, r in enumerate(extracted)
]
)
return f"\n<search_results>\n{result}\n</search_results>"
def create_answer_prompt(results_list, question):
return f"""\n\nHuman: {format_results(results_list)} Using the search results provided within the <search_results></search_results> tags, please answer the following question <question>{question}</question>. Do not reference the search results in your answer.\n\nAssistant:"""

Finally, let's ask the original user's question and get our answer from Claude.

answer = get_completion(create_answer_prompt(results_list, USER_QUESTION))
print(answer)
To get your daughter more interested in science, I would recommend getting her an age-appropriate science kit or set that allows for hands-on exploration and experimentation. For example, for a younger child you could try a beginner chemistry set, magnet set, or crystal growing kit. For an older child, look for kits that tackle more advanced scientific principles like physics, engineering, robotics, etc. The key is choosing something that sparks her natural curiosity and lets her actively investigate concepts through activities, observations, and discovery. Supplement the kits with science books, museum visits, documentaries, and conversations about science she encounters in everyday life. Making science fun and engaging is crucial for building her interest.
Was this page helpful?