Claude Cookbook

Using the Wolfram Alpha LLM API as a tool with Claude

Integrate Wolfram Alpha LLM API as Claude tool for computational queries and answers.

Alex Albert
Alex Albert
@alexalbertt
Published on April 3, 2024
Was this page helpful?

Using the Wolfram Alpha LLM API as a Tool with Claude

In this recipe, we'll show you how to integrate the Wolfram Alpha LLM API as a tool for Claude to use. Claude will be able to send queries to the Wolfram Alpha API and receive computed responses, which it can then use to provide answers to user questions.

Step 1: Set up the environment

First, let's install the required libraries and set up the Claude API client. We also will need to set our APP ID for using WolframAlpha. You can sign up and create a new App ID for this project for free here.

import json
import urllib.parse
import requests
from anthropic import Anthropic
client = Anthropic()
# Replace 'YOUR_APP_ID' with your actual Wolfram Alpha AppID
WOLFRAM_APP_ID = "YOUR_APP_ID"
MODEL_NAME = "claude-haiku-5-5"

Step 2: Define the Wolfram Alpha LLM API tool

We'll define a tool that allows Claude to send queries to the Wolfram Alpha LLM API and receive the computed response.

import urllib.parse
import requests
def wolfram_alpha_query(query):
# URL-encode the query
encoded_query = urllib.parse.quote(query)
# Make a request to the Wolfram Alpha LLM API
url = (
f"https://www.wolframalpha.com/api/v1/llm-api?input={encoded_query}&appid={WOLFRAM_APP_ID}"
)
response = requests.get(url, timeout=30)
if response.status_code == 200:
return response.text
else:
return f"Error: {response.status_code}: {response.text}"
tools = [
{
"name": "wolfram_alpha",
"description": "A tool that allows querying the Wolfram Alpha knowledge base. Useful for mathematical calculations, scientific data, and general knowledge questions.",
"input_schema": {
"type": "object",
"properties": {
"search_query": {
"type": "string",
"description": "The query to send to the Wolfram Alpha API.",
}
},
"required": ["search_query"],
},
}
]

In this code, we define a wolfram_alpha_query function that takes a query as input, URL-encodes it, and sends a request to the Wolfram Alpha LLM API using the provided AppID. The function returns the computed response from the API if the request is successful, or an error message if there's an issue.

We then define the wolfram_alpha tool with an input schema that expects a single query property of type string.

Step 3: Interact with Claude

Now, let's see how Claude can interact with the Wolfram Alpha tool to answer user questions.

def process_tool_call(tool_name, tool_input):
if tool_name == "wolfram_alpha":
return wolfram_alpha_query(tool_input["search_query"])
def chat_with_claude(user_message):
print(f"\n{'=' * 50}\nUser Message: {user_message}\n{'=' * 50}")
prompt = f"""Here is a question: {user_message}. Please use the Wolfram Alpha tool to answer it. Do not reflect on the quality of the returned search results in your response."""
message = client.messages.create(
model=MODEL_NAME,
max_tokens=4096,
tools=tools,
messages=[{"role": "user", "content": prompt}],
)
print("\nInitial Response:")
print(f"Stop Reason: {message.stop_reason}")
print(f"Content: {message.content}")
if message.stop_reason == "tool_use":
tool_use = next(block for block in message.content if block.type == "tool_use")
tool_name = tool_use.name
tool_input = tool_use.input
print(f"\nTool Used: {tool_name}")
print("Tool Input:")
print(json.dumps(tool_input, indent=2))
tool_result = process_tool_call(tool_name, tool_input)
print("\nTool Result:")
print(str(json.dumps(tool_result, indent=2)))
response = client.messages.create(
model=MODEL_NAME,
max_tokens=2000,
tools=tools,
messages=[
{"role": "user", "content": prompt},
{"role": "assistant", "content": message.content},
{
"role": "user",
"content": [
{
"type": "tool_result",
"tool_use_id": tool_use.id,
"content": str(tool_result),
}
],
},
],
)
print("\nResponse:")
print(f"Stop Reason: {response.stop_reason}")
print(f"Content: {response.content}")
else:
response = message
final_response = None
for block in response.content:
if block.type == "text":
final_response = block.text
break
print(f"\nFinal Response: {final_response}")
return final_response

Step 4: Try it out!

Let's try giving Claude a few example questions now that it has access to Wolfram Alpha.

# Example usage
print(chat_with_claude("What are the 5 largest countries in the world by population?"))
print(chat_with_claude("Calculate the square root of 1764."))
print(chat_with_claude("What is the distance between Earth and Mars?"))
==================================================
User Message: What are the 5 largest countries in the world by population?
==================================================

Initial Response:
Stop Reason: tool_use
Content: [ContentBlock(text='<thinking>\nThe query "What are the 5 largest countries in the world by population?" can be answered well using the wolfram_alpha tool, which has knowledge about countries and populations. The search_query parameter is the only required parameter, and the query text provided by the user can be used directly as the search_query value without any additional information needed. \n</thinking>', type='text'), ContentBlockToolUse(id='toolu_01VCQ5xAzMNdyXYsepbSAJLY', input={'search_query': 'What are the 5 largest countries in the world by population?'}, name='wolfram_alpha', type='tool_use')]

Tool Used: wolfram_alpha
Tool Input:
{
  "search_query": "What are the 5 largest countries in the world by population?"
}

Tool Result:
"Query:\n\"What are the 5 largest countries in the world by population?\"\n\nInput interpretation:\n5 largest countries | by population\nin all countries, dependencies, and territories\n\nResult:\n1 | India | 1.43 billion people | \n2 | China | 1.43 billion people | \n3 | United States | 340 million people | \n4 | Indonesia | 278 million people | \n5 | Pakistan | 241 million people | \n\nNames:\n | full name | full native name\nIndia | Republic of India | Bh\u0101rat\u012bya Ga\u1e47ar\u0101jya\nChina | People's Republic of China | Zhonghua Renmin Gongheguo\nUnited States | United States of America | \nIndonesia | Republic of Indonesia | Republik Indonesia\nPakistan | Islamic Republic of Pakistan | Isl\u0101m\u012b Jumh\u016br\u012b-ye P\u0101kist\u0101n\n\nFlags:\nimage: https://www6b3.wolframalpha.com/Calculate/MSP/MSP2444241bhh00e1he97fd0000383004g53722f9bd?MSPStoreType=image/png&s=14\nWolfram Language code: Dataset[EntityValue[{Entity[\"Country\", \"India\"], Entity[\"Country\", \"China\"], Entity[\"Country\", \"UnitedStates\"], Entity[\"Country\", \"Indonesia\"], Entity[\"Country\", \"Pakistan\"]}, EntityProperty[\"Country\", \"Flag\"], \"EntityAssociation\"]]\n\nLocations:\nimage: https://www6b3.wolframalpha.com/Calculate/MSP/MSP2445241bhh00e1he97fd00002684a23aaahea47d?MSPStoreType=image/png&s=14\n\nGeographic properties:\ntotal area | total | 9.736 million mi^2 (square miles)\n | largest | 3.719 million mi^2 (square miles) (world rank: 3rd) (United States)\n | smallest | 307374 mi^2 (square miles) (world rank: 36th) (Pakistan)\nland area | total | 9.283 million mi^2 (square miles)\n | largest | 3.601 million mi^2 (square miles) (world rank: 2nd) (China)\n | smallest | 297637 mi^2 (square miles) (world rank: 36th) (Pakistan)\ncontinent | all | Asia | North America\n\nDemographics:\npopulation | total | 3.71 billion people\n | highest | 1.43 billion people (world rank: 1st) (2023 estimate) (India)\n | lowest | 241 million people (world rank: 5th) (2023 estimate) (Pakistan)\npopulation density | average | 390 people/mi^2\n | median | 385 people/mi^2\n | highest | 1226 people/mi^2 (world rank: 31st) (2021 estimate) (India)\n | lowest | 95.4 people/mi^2 (world rank: 183rd) (2021 estimate) (United States)\npopulation growth | average | 0.455 %/yr\n | median | 0.631 %/yr\n | highest | 1.83 %/yr (world rank: 56th) (2021 estimate) (Pakistan)\n | lowest | 0.004 %/yr (world rank: 188th) (2021 estimate) (China)\nlife expectancy | mean | 73 yr\n | median | 71.9 yr\n | highest | 78.9 yr (world rank: 66th) (2020 estimate) (United States)\n | lowest | 67.4 yr (world rank: 186th) (2020 estimate) (Pakistan)\nmedian age | median | 29.4 yr\n | highest | 37.9 yr (world rank: 70th) (2021 estimate) (China)\n | lowest | 20.2 yr (world rank: 191st) (2021 estimate) (Pakistan)\n\nCapital cities:\nIndia | New Delhi, Delhi\nChina | Beijing\nUnited States | Washington, District of Columbia\nIndonesia | Jakarta\nPakistan | Islamabad, F.C.T.\n\nEconomic properties:\nGDP | total | $48.51 trillion per year\n | median | $3.385 trillion per year\n | highest | $25.46 trillion per year (world rank: 1st) (2022 estimates) (United States)\n | lowest | $376.5 billion per year (world rank: 43rd) (2022 estimates) (Pakistan)\nGDP at parity | total | $73.22 trillion per year\n | median | $11.87 trillion per year\n | highest | $30.33 trillion per year (world rank: 1st) (2022 estimates) (China)\n | lowest | $1.518 trillion per year (world rank: 22nd) (2022 estimates) (Pakistan)\nreal GDP | total | $41.72 trillion per year\n | median | $2.955 trillion per year\n | highest | $20.95 trillion per year (world rank: 1st) (2022 estimates) (United States)\n | lowest | $362.2 billion per year (world rank: 37th) (2022 estimates) (Pakistan)\nGDP per capita | average | $13203 per year per person\n | median | $4788 per year per person\n | highest | $76399 per year per person (world rank: 12th) (2022 estimates) (United States)\n | lowest | $1597 per year per person (world rank: 197th) (2022 estimates) (Pakistan)\nGDP real growth | mean | +4.71% per year\n | median | +5.309% per year\n | highest | +7.003% per year (world rank: 38th) (2022 estimates) (India)\n | lowest | +2.062% per year (world rank: 157th) (2022 estimates) (United States)\nGini index | median | 0.371\n | highest | 0.398 (world rank: 102nd) (2018, 2020, 2021, and 2022 estimates) (United States)\n | lowest | 0.296 (world rank: 24th) (2018, 2020, 2021, and 2022 estimates) (Pakistan)\n | distribution | \nconsumer price inflation | mean | +8.15% per year\n | median | +6.7% per year\n | highest | +19.87% per year (world rank: 21st) (2022 estimates) (Pakistan)\n | lowest | +1.97% per year (world rank: 175th) (2022 estimates) (China)\n\nEmployment:\nunemployment rate | mean | 5.16%\n | median | 4.89%\n | highest | 7.33% (world rank: 74th highest) (2022 estimates) (India)\n | lowest | 3.55% (world rank: 162nd highest) (2022 estimates) (Indonesia)\nlong-term unemployment rate | mean | 1.57%\n | median | 1.42%\n | highest | 3.18% (world rank: 44th highest) (2010 and 2014 estimates) (India)\n | lowest | 0.127% (world rank: 111th highest) (2010 and 2014 estimates) (Pakistan)\nlabor force | highest | 781.8 million people (58.24% of population) (world rank: 1st) (2022 estimates) (China)\n | lowest | 78.91 million people (35.22% of population) (world rank: 6th) (2022 estimates) (Pakistan)\n | distribution | \neconomically active children | median | 3.7%\n | highest | 13% (world rank: 50th) (2010, 2011, and 2012 estimates) (Pakistan)\n | lowest | 1.7% (world rank: 90th) (2010, 2011, and 2012 estimates) (India)\n\nUN Human Development Index:\n | India | China | United States | Indonesia | Pakistan\nhealth | 0.743 (world rank: 131st) | 0.861 (world rank: 58th) | 0.911 (world rank: 36th) | 0.755 (world rank: 126th) | 0.713 (world rank: 137th)\neducation | 0.535 (world rank: 131st) | 0.631 (world rank: 108th) | 0.9 (world rank: 8th) | 0.622 (world rank: 112th) | 0.395 (world rank: 169th)\nliving standards | 0.61 (world rank: 126th) | 0.739 (world rank: 82nd) | 0.948 (world rank: 11th) | 0.696 (world rank: 103rd) | 0.592 (world rank: 133rd)\ntotal | 0.624 (world rank: 131st) | 0.738 (world rank: 90th) | 0.92 (world rank: 10th) | 0.689 (world rank: 113th) | 0.55 (world rank: 147th)\n(2015 estimate)\n\nWikipedia page hits history:\nimage: https://www6b3.wolframalpha.com/Calculate/MSP/MSP2448241bhh00e1he97fd00006a6g1ee3gbhghh18?MSPStoreType=image/png&s=14\n\nWolfram|Alpha website result for \"What are the 5 largest countries in the world by population?\":\nhttps://www6b3.wolframalpha.com/input?i=What+are+the+5+largest+countries+in+the+world+by+population%3F"

Response:
Stop Reason: end_turn
Content: [ContentBlock(text='According to Wolfram Alpha, the 5 largest countries in the world by population are:\n\n1. India - 1.43 billion people\n2. China - 1.43 billion people \n3. United States - 340 million people\n4. Indonesia - 278 million people\n5. Pakistan - 241 million people\n\nTogether these 5 countries account for about 3.71 billion people. India and China have the largest populations, each with around 1.43 billion people. The United States has the 3rd largest population at 340 million. Indonesia and Pakistan round out the top 5 with 278 million and 241 million people respectively.', type='text')]

Final Response: According to Wolfram Alpha, the 5 largest countries in the world by population are:

1. India - 1.43 billion people
2. China - 1.43 billion people 
3. United States - 340 million people
4. Indonesia - 278 million people
5. Pakistan - 241 million people

Together these 5 countries account for about 3.71 billion people. India and China have the largest populations, each with around 1.43 billion people. The United States has the 3rd largest population at 340 million. Indonesia and Pakistan round out the top 5 with 278 million and 241 million people respectively.
According to Wolfram Alpha, the 5 largest countries in the world by population are:

1. India - 1.43 billion people
2. China - 1.43 billion people 
3. United States - 340 million people
4. Indonesia - 278 million people
5. Pakistan - 241 million people

Together these 5 countries account for about 3.71 billion people. India and China have the largest populations, each with around 1.43 billion people. The United States has the 3rd largest population at 340 million. Indonesia and Pakistan round out the top 5 with 278 million and 241 million people respectively.

==================================================
User Message: Calculate the square root of 1764.
==================================================

Initial Response:
Stop Reason: tool_use
Content: [ContentBlock(text='<thinking>\nThe relevant tool to use for this query is wolfram_alpha, since the question is asking for a mathematical calculation. The wolfram_alpha tool takes a single required parameter:\nsearch_query: The query to send to the Wolfram Alpha API\n\nThe user\'s request directly provides the search query needed, which is "square root of 1764". So all the required parameters are available to make the API call.\n</thinking>', type='text'), ContentBlockToolUse(id='toolu_011CkyJcwahqGaL513uFhdYJ', input={'search_query': 'square root of 1764'}, name='wolfram_alpha', type='tool_use')]

Tool Used: wolfram_alpha
Tool Input:
{
  "search_query": "square root of 1764"
}

Tool Result:
"Query:\n\"square root of 1764\"\n\nInput:\nsqrt(1764)\n\nResult:\n42\n\nNumber line:\nimage: https://www6b3.wolframalpha.com/Calculate/MSP/MSP191312396298479fhh7a0000212h885f5h3d6gig?MSPStoreType=image/png&s=4\nWolfram Language code: NumberLinePlot[42]\n\nNumber name:\nforty-two\n\nAll 2nd roots of 1764:\n42 e^0 = 42 (real, principal root)\n\n42 e^(i \u03c0) = -42 (real root)\n\nPlot of all roots in the complex plane:\nimage: https://www6b3.wolframalpha.com/Calculate/MSP/MSP191412396298479fhh7a0000282bg11dc3e822ca?MSPStoreType=image/png&s=4\n\nWolfram|Alpha website result for \"square root of 1764\":\nhttps://www6b3.wolframalpha.com/input?i=square+root+of+1764"

Response:
Stop Reason: end_turn
Content: [ContentBlock(text='So the square root of 1764 is 42.', type='text')]

Final Response: So the square root of 1764 is 42.
So the square root of 1764 is 42.

==================================================
User Message: What is the distance between Earth and Mars?
==================================================

Initial Response:
Stop Reason: tool_use
Content: [ContentBlock(text='<thinking>\nThe wolfram_alpha tool is the relevant tool for answering this question about the distance between Earth and Mars, as it can provide scientific data like astronomical distances.\nThe search_query parameter can be filled in directly with the user\'s question "What is the distance between Earth and Mars?". No additional information is needed to fill the parameter.\nSince the search_query parameter is provided, the function can be called to answer the question.\n</thinking>', type='text'), ContentBlockToolUse(id='toolu_01PotM7Z1ooJ1PdK8QK1WgEu', input={'search_query': 'What is the distance between Earth and Mars?'}, name='wolfram_alpha', type='tool_use')]

Tool Used: wolfram_alpha
Tool Input:
{
  "search_query": "What is the distance between Earth and Mars?"
}

Tool Result:
"Query:\n\"What is the distance between Earth and Mars?\"\n\nInput interpretation:\nMars | distance from Earth\n\nCurrent result:\n2.078 au (astronomical units)\n\nHistory:\nimage: https://www6b3.wolframalpha.com/Calculate/MSP/MSP101d6f8bccif83bf9800004259ii3cbcih744h?MSPStoreType=image/png&s=19\n\nUnit conversions:\n3.109\u00d710^8 km (kilometers)\n\n3.109\u00d710^11 meters\n\n193.2 million miles\n\nComparisons as distance:\n \u2248 ( 0.024 \u2248 1/42 ) \u00d7 smallest distance from the Sun to the heliosheath ( 79 to 100 au )\n\n \u2248 2.1 \u00d7 mean Earth-Sun distance ( 1.0000010178 au )\n\nCorresponding quantities:\nLight travel time t in vacuum from t = x/c:\n | 17 minutes\n\nLight travel time t in an optical fiber t = 1.48x/c:\n | 26 minutes\n\nSolar radiation pressure from P = L_\u2609/(c4\u03c0r^2):\n | 1.1 \u03bcPa (micropascals)\n | (assuming solar constant \u2248 1.36 kW/m^2)\n\nOrbital properties:\ncurrent distance from Earth | 2.078 au\n17.29 light minutes\naverage distance from Earth | 1.7 au\n14.1 light minutes\ncurrent distance from Sun | 1.39 au\n11.56 light minutes\nlargest distance from Sun | 154.863553 million mi\n1.66599116 au\nsmallest distance from Sun | 128.402967 million mi\n1.38133346 au\norbital period | 1.8808476 a\n\nWolfram|Alpha website result for \"What is the distance between Earth and Mars?\":\nhttps://www6b3.wolframalpha.com/input?i=What+is+the+distance+between+Earth+and+Mars%3F"

Response:
Stop Reason: end_turn
Content: [ContentBlock(text='The current distance between Earth and Mars is 2.078 astronomical units (au), which is equivalent to 3.109×10^8 km or 193.2 million miles. \n\nThe average distance between the two planets is about 1.7 au or 140 million miles.\n\nMars orbits the Sun at an average distance of 1.52 au, ranging from a minimum of 1.38 au to a maximum of 1.67 au. Its orbital period is 1.88 Earth years.\n\nAt the current Earth-Mars distance of 2.078 au, light takes about 17 minutes to travel between the two planets. The solar radiation pressure at that distance is approximately 1.1 μPa (micropascals).', type='text')]

Final Response: The current distance between Earth and Mars is 2.078 astronomical units (au), which is equivalent to 3.109×10^8 km or 193.2 million miles. 

The average distance between the two planets is about 1.7 au or 140 million miles.

Mars orbits the Sun at an average distance of 1.52 au, ranging from a minimum of 1.38 au to a maximum of 1.67 au. Its orbital period is 1.88 Earth years.

At the current Earth-Mars distance of 2.078 au, light takes about 17 minutes to travel between the two planets. The solar radiation pressure at that distance is approximately 1.1 μPa (micropascals).
The current distance between Earth and Mars is 2.078 astronomical units (au), which is equivalent to 3.109×10^8 km or 193.2 million miles. 

The average distance between the two planets is about 1.7 au or 140 million miles.

Mars orbits the Sun at an average distance of 1.52 au, ranging from a minimum of 1.38 au to a maximum of 1.67 au. Its orbital period is 1.88 Earth years.

At the current Earth-Mars distance of 2.078 au, light takes about 17 minutes to travel between the two planets. The solar radiation pressure at that distance is approximately 1.1 μPa (micropascals).
Was this page helpful?