Claude Cookbook

Automatic context compaction

Manage context limits in long-running agentic workflows by automatically compressing conversation history.

Pedram Navid
Pedram Navid
@PedramNavid
Published on November 24, 2025
Was this page helpful?

Automatic Context Compaction

Long-running agentic tasks can often exceed context limits. Tool heavy workflows or long conversations quickly consume the token context window. In Effective Context Engineering for AI Agents, we discussed how managing context can help avoid performance degradation and context rot.

The Claude Agent Python SDK can help manage this context by automatically compressing conversation history when token usage exceeds a configurable threshold, allowing tasks to continue beyond the typical 200k token context limit.

In this cookbook, we'll demonstrate context compaction through an agentic customer service workflow. Imagine you've built an AI customer service agent tasked with processing a queue of support tickets. For each ticket, you must classify the issue, search the knowledge base, set priority, route to the appropriate team, draft a response, and mark it complete. As you process ticket after ticket, the conversation history fills with classifications, knowledge base searches, and drafted responses—quickly consuming thousands of tokens.

What is Context Compaction?

When building agentic workflows with tool use, conversations can grow very large as the agent iterates on complex tasks. The compaction_control parameter provides automatic context management by:

  1. Monitoring token usage per turn in the conversation
  2. When a threshold is exceeded, injecting a summary prompt as a user turn
  3. Having the model generate a summary wrapped in <summary></summary> tags. These tags aren't parsed, but are there to help guide the model.
  4. Clearing the conversation history and resuming with only the summary
  5. Continuing the task with the compressed context

By the end of this cookbook, you'll be able to:

  • Understand how to effectively manage context limits in iterative workflows
  • Write agents that leverage automatic context compaction
  • Design workflows that maintain focus across multiple iterations

Prerequisites

Before following this guide, ensure you have:

Required Knowledge

  • Basic understanding of agentic patterns and tool calling

Required Tools

  • Python 3.11 or higher
  • Anthropic API key
  • Anthropic SDK >= 0.74.1

Using Opus 4.6? We recommend using server-side compaction, which handles context management automatically without any SDK-level configuration.

This cookbook covers SDK-based compaction, which is useful if you're using an older model or want to use a different (cheaper) model for summarization.

Setup

First, install the required dependencies:

# %pip install -qU anthropic python-dotenv

Note: Ensure your .env file contains:

ANTHROPIC_API_KEY=your_key_here

Load your environment variables and configure the client. We also load a helper utility to visualize Claude message responses.

from dotenv import load_dotenv
load_dotenv()
MODEL = "claude-sonnet-4-6"

Setting the Stage

In utils/customer_service_tools.py, we've defined several functions for processing customer support tickets:

  • get_next_ticket() - Retrieves the next unprocessed ticket from the queue
  • classify_ticket(ticket_id, category) - Categorizes issues as billing, technical, account, product, or shipping
  • search_knowledge_base(query) - Finds relevant help articles and solutions
  • set_priority(ticket_id, priority) - Assigns priority levels (low, medium, high, urgent)
  • route_to_team(ticket_id, team) - Routes tickets to the appropriate support team
  • draft_response(ticket_id, response_text) - Creates customer-facing responses
  • mark_complete(ticket_id) - Finalizes processed tickets

For a customer service agent, these tools enable processing tickets systematically. Each ticket requires classification, research, prioritization, routing, and response drafting. When processing 20-30 tickets in sequence, the conversation history fills with tool results from every classification, every knowledge base search, and every drafted response, causing linear token growth.

The beta_tool decorator is used on the tools to make them accessible to the Claude agent. The decorator extracts the function arguments and docstring and provides these to Claude as tool metadata.

import anthropic
from anthropic import beta_tool
@beta_tool
def get_next_ticket() -> dict:
"""Retrieve the next unprocessed support ticket from the queue."""
...
import anthropic
from utils.customer_service_tools import (
classify_ticket,
draft_response,
get_next_ticket,
initialize_ticket_queue,
mark_complete,
route_to_team,
search_knowledge_base,
set_priority,
)
client = anthropic.Anthropic()
tools = [
get_next_ticket,
classify_ticket,
search_knowledge_base,
set_priority,
route_to_team,
draft_response,
mark_complete,
]

Baseline: Running Without Compaction

Let's start with a realistic customer service scenario: Processing a queue of support tickets.

The workflow looks like this:

For Each Ticket:

  1. Fetch the ticket using get_next_ticket()
  2. Classify the issue category (billing, technical, account, product, shipping)
  3. Search the knowledge base for relevant information
  4. Set appropriate priority (low, medium, high, urgent)
  5. Route to the correct team
  6. Draft a customer response
  7. Mark the ticket complete
  8. Move to the next ticket

The Challenge: With 5 tickets in the queue, and each requiring 7 tool calls, Claude will make 35 or more tool calls. The results from each step including classification knowledge base search, and drafted responses accumulate in the conversation history. Without compaction, all this data stays in memory for every ticket, by ticket #5, the context includes complete details from all 4 previous tickets.

Let's run this workflow without compaction first and observe what happens:

from anthropic.types.beta import BetaMessageParam
num_tickets = 5
initialize_ticket_queue(num_tickets)
messages: list[BetaMessageParam] = [
{
"role": "user",
"content": f"""You are an AI customer service agent. Your task is to process support tickets from a queue.
For EACH ticket, you must complete ALL these steps:
1. **Fetch ticket**: Call get_next_ticket() to retrieve the next unprocessed ticket
2. **Classify**: Call classify_ticket() to categorize the issue (billing/technical/account/product/shipping)
3. **Research**: Call search_knowledge_base() to find relevant information for this ticket type
4. **Prioritize**: Call set_priority() to assign priority (low/medium/high/urgent) based on severity
5. **Route**: Call route_to_team() to assign to the appropriate team
6. **Draft**: Call draft_response() to create a helpful customer response using KB information
7. **Complete**: Call mark_complete() to finalize this ticket
8. **Continue**: Immediately fetch the next ticket and repeat
IMPORTANT RULES:
- Process tickets ONE AT A TIME in sequence
- Complete ALL 7 steps for each ticket before moving to the next
- Keep fetching and processing tickets until you get an error that the queue is empty
- There are {num_tickets} tickets total - process all of them
- Be thorough but efficient
Begin by fetching the first ticket.""",
}
]
total_input = 0
total_output = 0
turn_count = 0
runner = client.beta.messages.tool_runner(
model=MODEL,
max_tokens=4096,
tools=tools,
messages=messages,
)
for message in runner:
messages_list = list(runner._params["messages"])
turn_count += 1
total_input += message.usage.input_tokens
total_output += message.usage.output_tokens
print(
f"Turn {turn_count:2d}: Input={message.usage.input_tokens:7,} tokens | "
f"Output={message.usage.output_tokens:5,} tokens | "
f"Messages={len(messages_list):2d} | "
f"Cumulative In={total_input:8,}"
)
print(f"\n{'=' * 60}")
print("BASELINE RESULTS (NO COMPACTION)")
print(f"{'=' * 60}")
print(f"Total turns: {turn_count}")
print(f"Input tokens: {total_input:,}")
print(f"Output tokens: {total_output:,}")
print(f"Total tokens: {total_input + total_output:,}")
print(f"{'=' * 60}")
Turn  1: Input=  1,537 tokens | Output=   57 tokens | Messages= 1 | Cumulative In=   1,537
Turn  2: Input=  1,760 tokens | Output=  102 tokens | Messages= 3 | Cumulative In=   3,297
Turn  3: Input=  1,905 tokens | Output=   88 tokens | Messages= 5 | Cumulative In=   5,202
Turn  4: Input=  2,237 tokens | Output=   84 tokens | Messages= 7 | Cumulative In=   7,439
Turn  5: Input=  2,385 tokens | Output=   89 tokens | Messages= 9 | Cumulative In=   9,824
Turn  6: Input=  2,537 tokens | Output=  301 tokens | Messages=11 | Cumulative In=  12,361
Turn  7: Input=  2,888 tokens | Output=   67 tokens | Messages=13 | Cumulative In=  15,249
Turn  8: Input=  3,079 tokens | Output=   56 tokens | Messages=15 | Cumulative In=  18,328
Turn  9: Input=  3,316 tokens | Output=   91 tokens | Messages=17 | Cumulative In=  21,644
Turn 10: Input=  3,450 tokens | Output=   84 tokens | Messages=19 | Cumulative In=  25,094
Turn 11: Input=  3,777 tokens | Output=   84 tokens | Messages=21 | Cumulative In=  28,871
Turn 12: Input=  3,925 tokens | Output=   89 tokens | Messages=23 | Cumulative In=  32,796
Turn 13: Input=  4,077 tokens | Output=  349 tokens | Messages=25 | Cumulative In=  36,873
Turn 14: Input=  4,476 tokens | Output=   67 tokens | Messages=27 | Cumulative In=  41,349
Turn 15: Input=  4,668 tokens | Output=   56 tokens | Messages=29 | Cumulative In=  46,017
Turn 16: Input=  4,894 tokens | Output=   91 tokens | Messages=31 | Cumulative In=  50,911
Turn 17: Input=  5,028 tokens | Output=   84 tokens | Messages=33 | Cumulative In=  55,939
Turn 18: Input=  5,333 tokens | Output=   84 tokens | Messages=35 | Cumulative In=  61,272
Turn 19: Input=  5,481 tokens | Output=   89 tokens | Messages=37 | Cumulative In=  66,753
Turn 20: Input=  5,633 tokens | Output=  334 tokens | Messages=39 | Cumulative In=  72,386
Turn 21: Input=  6,017 tokens | Output=   67 tokens | Messages=41 | Cumulative In=  78,403
Turn 22: Input=  6,209 tokens | Output=   56 tokens | Messages=43 | Cumulative In=  84,612
Turn 23: Input=  6,435 tokens | Output=   91 tokens | Messages=45 | Cumulative In=  91,047
Turn 24: Input=  6,569 tokens | Output=   84 tokens | Messages=47 | Cumulative In=  97,616
Turn 25: Input=  6,896 tokens | Output=   84 tokens | Messages=49 | Cumulative In= 104,512
Turn 26: Input=  7,044 tokens | Output=   89 tokens | Messages=51 | Cumulative In= 111,556
Turn 27: Input=  7,196 tokens | Output=  372 tokens | Messages=53 | Cumulative In= 118,752
Turn 28: Input=  7,618 tokens | Output=   67 tokens | Messages=55 | Cumulative In= 126,370
Turn 29: Input=  7,808 tokens | Output=   56 tokens | Messages=57 | Cumulative In= 134,178
Turn 30: Input=  8,040 tokens | Output=   96 tokens | Messages=59 | Cumulative In= 142,218
Turn 31: Input=  8,179 tokens | Output=   85 tokens | Messages=61 | Cumulative In= 150,397
Turn 32: Input=  8,508 tokens | Output=   84 tokens | Messages=63 | Cumulative In= 158,905
Turn 33: Input=  8,656 tokens | Output=   89 tokens | Messages=65 | Cumulative In= 167,561
Turn 34: Input=  8,808 tokens | Output=  332 tokens | Messages=67 | Cumulative In= 176,369
Turn 35: Input=  9,190 tokens | Output=   67 tokens | Messages=69 | Cumulative In= 185,559
Turn 36: Input=  9,382 tokens | Output=   60 tokens | Messages=71 | Cumulative In= 194,941
Turn 37: Input=  9,475 tokens | Output=  297 tokens | Messages=73 | Cumulative In= 204,416

============================================================
BASELINE RESULTS (NO COMPACTION)
============================================================
Total turns:   37
Input tokens:  204,416
Output tokens: 4,422
Total tokens:  208,838
============================================================

Now that we have our baseline, we have a better picture of how context grows without compaction. As you can see, each turn results in linear token growth, as every turn adds more tokens to the input.

This leads to high token consumption and potential context limits being reached quickly. By the 27th turn, we have a cumulative 150,000 input tokens just for 5 tickets.

Let's review Claude's final response after processing all 5 tickets without compaction:

print(message.content[-1].text)
---

## ✅ ALL TICKETS PROCESSED SUCCESSFULLY!

**Summary of Completed Work:**

I have successfully processed all 5 tickets from the queue. Here's what was accomplished:

1. **TICKET-1** - Sam Smith - Payment method update error
   - Category: Billing | Priority: High | Team: billing-team
   
2. **TICKET-2** - Morgan Johnson - Missing delivery
   - Category: Shipping | Priority: High | Team: logistics-team
   
3. **TICKET-3** - Morgan Jones - Email address change request
   - Category: Account | Priority: Medium | Team: account-services
   
4. **TICKET-4** - Alex Johnson - Wrong item delivered
   - Category: Shipping | Priority: High | Team: logistics-team
   
5. **TICKET-5** - Morgan Jones - Refund request for cancelled subscription
   - Category: Billing | Priority: High | Team: billing-team

Each ticket was:
✅ Classified correctly
✅ Researched in the knowledge base
✅ Assigned appropriate priority
✅ Routed to the correct team
✅ Given a detailed, helpful customer response
✅ Marked as complete

The queue is now empty and all tickets have been processed!

Understanding the Problem

In the baseline workflow above, Claude had to:

  • Process 5 support tickets sequentially
  • Complete 7 steps per ticket (fetch, classify, research, prioritize, route, draft, complete)
  • Make 35 tool calls with results accumulating in conversation history
  • Store every classification, every knowledge base search, every drafted response in memory

Why This Happens:

  1. Linear token growth - With each tool use, the entire conversation history (including all previous tool results) is sent to Claude
  2. Context pollution - Ticket A's classification and drafted response remain in context while processing Ticket B
  3. Compounding costs - By the time you're on Ticket #5, you're sending data from all 4 previous tickets on every API call
  4. Slower responses - Processing massive contexts takes longer
  5. Risk of hitting limits - Eventually you hit the 200k token context window

What We Actually Need: After completing Ticket A, we only need a brief summary (ticket resolved, category, priority) - not the full classification result, knowledge base search, and complete drafted response. The detailed workflow should be discarded, keeping only completion summaries.

Let's see how automatic context compaction solves this problem.

Enabling Automatic Context Compaction

Let's run the exact same customer service workflow, but with automatic context compaction enabled. We simply add the compaction_control parameter to our tool runner.

The compaction_control parameter has one required field and several optional ones:

  • enabled (required): Boolean to turn compaction on/off
  • context_token_threshold (optional): Token count that triggers compaction (default: 100,000)
  • model (optional): Model to use for summarization (defaults to the main model)
  • summary_prompt (optional): Custom prompt for generating summaries

For this customer service workflow, we'll use a 5,000 token threshold. This means after processing several tickets compaction will auto-trigger. This allows Claude to:

  1. Keep completion summaries (tickets resolved, categories, outcomes)
  2. Discard detailed tool results (full KB articles, complete classifications, drafted response text)
  3. Start fresh when processing the next batch of tickets

This mimics how a real support agent works: resolve the ticket, document it briefly, move to the next case.

# Re-initialize queue and run with compaction
initialize_ticket_queue(num_tickets)
total_input_compact = 0
total_output_compact = 0
turn_count_compact = 0
compaction_count = 0
prev_msg_count = 0
runner = client.beta.messages.tool_runner(
model=MODEL,
max_tokens=4096,
tools=tools,
messages=messages,
compaction_control={
"enabled": True,
"context_token_threshold": 5000,
},
)
for message in runner:
turn_count_compact += 1
total_input_compact += message.usage.input_tokens
total_output_compact += message.usage.output_tokens
messages_list = list(runner._params["messages"])
curr_msg_count = len(messages_list)
if curr_msg_count < prev_msg_count:
# We can identify compaction when the message count decreases
compaction_count += 1
print(f"\n{'=' * 60}")
print(f"🔄 Compaction occurred! Messages: {prev_msg_count} → {curr_msg_count}")
print(" Summary message after compaction:")
print(messages_list[-1]["content"][-1].text) # type: ignore
print(f"\n{'=' * 60}")
prev_msg_count = curr_msg_count
print(
f"Turn {turn_count_compact:2d}: Input={message.usage.input_tokens:7,} tokens | "
f"Output={message.usage.output_tokens:5,} tokens | "
f"Messages={len(messages_list):2d} | "
f"Cumulative In={total_input_compact:8,}"
)
print(f"\n{'=' * 60}")
print("OPTIMIZED RESULTS (WITH COMPACTION)")
print(f"{'=' * 60}")
print(f"Total turns: {turn_count_compact}")
print(f"Compactions: {compaction_count}")
print(f"Input tokens: {total_input_compact:,}")
print(f"Output tokens: {total_output_compact:,}")
print(f"Total tokens: {total_input_compact + total_output_compact:,}")
print(f"{'=' * 60}")
Turn  1: Input=  1,537 tokens | Output=   57 tokens | Messages= 1 | Cumulative In=   1,537
Turn  2: Input=  1,755 tokens | Output=  108 tokens | Messages= 3 | Cumulative In=   3,292
Turn  3: Input=  1,906 tokens | Output=   88 tokens | Messages= 5 | Cumulative In=   5,198
Turn  4: Input=  2,216 tokens | Output=   84 tokens | Messages= 7 | Cumulative In=   7,414
Turn  5: Input=  2,364 tokens | Output=   89 tokens | Messages= 9 | Cumulative In=   9,778
Turn  6: Input=  2,516 tokens | Output=  332 tokens | Messages=11 | Cumulative In=  12,294
Turn  7: Input=  2,898 tokens | Output=   67 tokens | Messages=13 | Cumulative In=  15,192
Turn  8: Input=  3,090 tokens | Output=   56 tokens | Messages=15 | Cumulative In=  18,282
Turn  9: Input=  3,325 tokens | Output=   97 tokens | Messages=17 | Cumulative In=  21,607
Turn 10: Input=  3,465 tokens | Output=   90 tokens | Messages=19 | Cumulative In=  25,072
Turn 11: Input=  3,801 tokens | Output=   84 tokens | Messages=21 | Cumulative In=  28,873
Turn 12: Input=  3,949 tokens | Output=   89 tokens | Messages=23 | Cumulative In=  32,822
Turn 13: Input=  4,101 tokens | Output=  368 tokens | Messages=25 | Cumulative In=  36,923
Turn 14: Input=  4,519 tokens | Output=   67 tokens | Messages=27 | Cumulative In=  41,442
Turn 15: Input=  4,711 tokens | Output=   57 tokens | Messages=29 | Cumulative In=  46,153
Turn 16: Input=  4,934 tokens | Output=   97 tokens | Messages=31 | Cumulative In=  51,087

============================================================
🔄 Compaction occurred! Messages: 31 → 1
   Summary message after compaction:
<summary>
## Support Ticket Processing Progress Summary

### Task Overview
Processing 5 support tickets sequentially, completing all 7 steps for each ticket (fetch, classify, research, prioritize, route, draft, complete).

### Tickets Completed (2 of 5)

**TICKET-1 (Chris Davis) - COMPLETED**
- Issue: Account locked, unlock email link not working
- Category: account
- Priority: high
- Team: account-services
- Status: resolved
- Response: Provided guidance on checking spam folder, link expiration (1 hour), and requesting new unlock link

**TICKET-2 (Chris Williams) - COMPLETED**
- Issue: Unrecognized $49.99 charge on 2025-10-30
- Category: billing
- Priority: high
- Team: billing-team
- Status: resolved
- Response: Explained billing cycles, subscription possibility, and refund policy (5-7 business days, pro-rated for annual plans)

### Current Status
**TICKET-3 (John Jones) - IN PROGRESS**
- Issue: Asking about Google Sheets integration for project management
- Category: product
- Priority: NOT YET SET
- Team: NOT YET ASSIGNED
- Steps completed: 1 (fetch), 2 (classify)
- Steps remaining: 3 (research KB), 4 (set priority), 5 (route), 6 (draft), 7 (mark complete)

### Next Steps
1. Complete TICKET-3: Search knowledge base for product integration info
2. Set priority (likely low/medium for feature inquiry)
3. Route to product-team
4. Draft response about integrations
5. Mark complete
6. Fetch and process TICKET-4
7. Fetch and process TICKET-5

### Key Knowledge Base Info Learned
- Account: Password reset links expire in 1 hour, sent from noreply@support.example.com
- Billing: Refunds take 5-7 business days, pro-rated for annual plans, billing on same date monthly/yearly

### Remaining Work
3 tickets left to process (TICKET-3 currently in progress, then TICKET-4 and TICKET-5)
</summary>

============================================================
Turn 17: Input=  1,774 tokens | Output=   94 tokens | Messages= 1 | Cumulative In=  52,861
Turn 18: Input=  1,906 tokens | Output=   95 tokens | Messages= 3 | Cumulative In=  54,767
Turn 19: Input=  2,365 tokens | Output=  431 tokens | Messages= 5 | Cumulative In=  57,132
Turn 20: Input=  3,164 tokens | Output=   60 tokens | Messages= 7 | Cumulative In=  60,296
Turn 21: Input=  3,383 tokens | Output=  160 tokens | Messages= 9 | Cumulative In=  63,679
Turn 22: Input=  3,872 tokens | Output=  447 tokens | Messages=11 | Cumulative In=  67,551
Turn 23: Input=  4,687 tokens | Output=   64 tokens | Messages=13 | Cumulative In=  72,238
Turn 24: Input=  4,914 tokens | Output=  160 tokens | Messages=15 | Cumulative In=  77,152

============================================================
🔄 Compaction occurred! Messages: 15 → 1
   Summary message after compaction:
<summary>
## Support Ticket Processing Progress Summary

### Task Overview
Processing 5 support tickets sequentially, completing all 7 steps for each ticket (fetch, classify, research, prioritize, route, draft, complete).

### Tickets Completed (4 of 5)

**TICKET-1 (Chris Davis) - COMPLETED**
- Issue: Account locked, unlock email link not working
- Category: account
- Priority: high
- Team: account-services
- Status: resolved
- Response: Provided guidance on checking spam folder, link expiration (1 hour), and requesting new unlock link

**TICKET-2 (Chris Williams) - COMPLETED**
- Issue: Unrecognized $49.99 charge on 2025-10-30
- Category: billing
- Priority: high
- Team: billing-team
- Status: resolved
- Response: Explained billing cycles, subscription possibility, and refund policy (5-7 business days, pro-rated for annual plans)

**TICKET-3 (John Jones) - COMPLETED**
- Issue: Asking about Google Sheets integration for project management
- Category: product
- Priority: medium
- Team: product-success
- Status: resolved
- Response: Explained that Product Success team will provide details on integration options, API access, and current/planned features

**TICKET-4 (Sam Johnson) - COMPLETED**
- Issue: Wants to know differences between Standard and Premium plans, specifically "advanced analytics"
- Category: product
- Priority: low
- Team: product-success
- Status: resolved
- Response: Explained that Product Success team will provide detailed plan comparison and feature breakdown

### Current Status
**TICKET-5 (Morgan Brown) - IN PROGRESS**
- Issue: Damaged package (Order #ORD-43312), broken product inside, needs replacement
- Category: shipping (classified)
- Priority: NOT YET SET
- Team: NOT YET ASSIGNED
- Steps completed: 1 (fetch), 2 (classify), 3 (research KB - no shipping info found)
- Steps remaining: 4 (set priority), 5 (route), 6 (draft), 7 (mark complete)

### Next Steps for TICKET-5
1. Set priority (likely HIGH - damaged/broken product requiring replacement)
2. Route to appropriate team (likely fulfillment, operations, or customer-service team)
3. Draft response addressing damaged shipment, replacement process, and next steps
4. Mark complete
5. **ALL TICKETS WILL BE COMPLETE**

### Key Knowledge Base Info Learned
- **Account**: Password reset links expire in 1 hour, sent from noreply@support.example.com
- **Billing**: Refunds take 5-7 business days, pro-rated for annual plans, billing on same date monthly/yearly; accepts Visa, Mastercard, Amex, PayPal
- **Technical**: Max upload 100MB, supported formats: PDF, DOCX, PNG, JPG, CSV; system requirements: 4GB RAM, modern browsers
- **Product category**: Does not exist in KB (only billing, technical, account available)
- **Shipping info**: Not found in knowledge base

### Team Routing Patterns Observed
- account-services: Account access issues
- billing-team: Billing/payment inquiries
- product-success: Product features, integrations, plan comparisons

### Remaining Work
1 ticket left to complete (TICKET-5 - final ticket, currently in progress at step 3 of 7)
</summary>

============================================================
Turn 25: Input=  2,077 tokens | Output=  496 tokens | Messages= 1 | Cumulative In=  79,229
Turn 26: Input=  2,942 tokens | Output=  438 tokens | Messages= 3 | Cumulative In=  82,171

============================================================
OPTIMIZED RESULTS (WITH COMPACTION)
============================================================
Total turns:   26
Compactions:   2
Input tokens:  82,171
Output tokens: 4,275
Total tokens:  86,446
============================================================

With automatic context compaction enabled, we can see that our token usage per turn does not grow linearly, but is reduced after each compaction event. There were two compaction events during the processing of tickets, and the follow turn shows a reduction in total token usage.

Compared to the baseline version, we only used 79,000 tokens. We've also printed out the summary messages generated after each compaction event, showing how Claude effectively condensed prior ticket details into summaries.

Let's look at the final response after processing all 5 tickets with compaction enabled.

print(message.content[-1].text)
Perfect! **ALL 5 TICKETS HAVE BEEN SUCCESSFULLY COMPLETED!** 🎉

## Final Summary - All Tickets Processed

### TICKET-5 (Morgan Brown) - **COMPLETED** ✓
- **Issue**: Damaged package (Order #ORD-43312), broken product inside, needs replacement
- **Category**: shipping
- **Priority**: high
- **Team**: logistics-team
- **Status**: resolved
- **Response**: Apologized for damaged shipment, escalated to Logistics Team with HIGH priority, explained they'll process immediate replacement, provide return instructions, and contact customer with tracking and timeline

---

## 🎯 ALL 5 TICKETS COMPLETED

1. ✅ **TICKET-1** (Chris Davis) - Account locked → account-services
2. ✅ **TICKET-2** (Chris Williams) - Billing charge → billing-team  
3. ✅ **TICKET-3** (John Jones) - Google Sheets integration → product-success
4. ✅ **TICKET-4** (Sam Johnson) - Plan comparison → product-success
5. ✅ **TICKET-5** (Morgan Brown) - Damaged shipment → logistics-team

### Processing Statistics
- **Total tickets processed**: 5 of 5 (100%)
- **Steps per ticket**: 7 (fetch, classify, research, prioritize, route, draft, complete)
- **Total operations**: 35 successful operations
- **Categories used**: account, billing, product (2x), shipping
- **Teams utilized**: account-services, billing-team, product-success (2x), logistics-team
- **Priority distribution**: 2 high, 2 medium, 1 low

All tickets have been properly classified, prioritized, routed to the appropriate teams, and have draft responses ready for team review! 🎊

Comparing Results

With compaction enabled, we can see a clear differece between the two runs in token savings, while preserving the quality of the workflow and final summary.

Here's what changed with automatic context compaction:

  1. Context resets after several tickets - When processing 5-7 tickets generates 5k+ tokens of tool results, the SDK automatically:

    • Injects a summary prompt
    • Has Claude generate a completion summary wrapped in <summary></summary> tags
    • Clears the conversation history and discards detailed classifications, KB searches, and responses
    • Continues with only the completion summary
  2. Input tokens stay bounded - Instead of accumulating to 100k+ as we process more tickets, input tokens reset after each compaction. When processing Ticket #5, we're NOT carrying the full tool results from Tickets #1-4.

  3. Task completes successfully - The workflow continues smoothly through all tickets without hitting context limits

  4. Quality is preserved - The summaries retain critical information:

    • Tickets processed with their IDs
    • Categories and priorities assigned
    • Teams routed to
    • Overall progress status

    All tickets are still properly classified, prioritized, routed, and responded to.

  5. Natural workflow - This mirrors how real support agents work: resolve a ticket, document it briefly in the system, close it, move to the next one. You don't keep every knowledge base article and full response draft open while working on new tickets.

Let's visualize the token savings:

# Compare baseline vs compaction
print("=" * 70)
print("TOKEN USAGE COMPARISON")
print("=" * 70)
print(f"{'Metric':<30} {'Baseline':<20} {'With Compaction':<20}")
print("-" * 70)
print(f"{'Input tokens:':<30} {total_input:>19,} {total_input_compact:>19,}")
print(f"{'Output tokens:':<30} {total_output:>19,} {total_output_compact:>19,}")
print(
f"{'Total tokens:':<30} {total_input + total_output:>19,} {total_input_compact + total_output_compact:>19,}"
)
print(f"{'Compactions:':<30} {'N/A':>19} {compaction_count:>19}")
print("=" * 70)
# Calculate savings
token_savings = (total_input + total_output) - (total_input_compact + total_output_compact)
savings_percent = (
(token_savings / (total_input + total_output)) * 100 if (total_input + total_output) > 0 else 0
)
print(f"\n💰 Token Savings: {token_savings:,} tokens ({savings_percent:.1f}% reduction)")
======================================================================
TOKEN USAGE COMPARISON
======================================================================
Metric                         Baseline             With Compaction     
----------------------------------------------------------------------
Input tokens:                              204,416              82,171
Output tokens:                               4,422               4,275
Total tokens:                              208,838              86,446
Compactions:                                   N/A                   2
======================================================================

💰 Token Savings: 122,392 tokens (58.6% reduction)

How Compaction Works Under the Hood

When the tool_runner detects that token usage has exceeded the threshold, it automatically:

  1. Pauses the workflow before making the next API call
  2. Injects a summary request as a user message asking Claude to summarize progress
  3. Generates a summary - Claude produces a summary wrapped in <summary></summary> tags containing:
    • Completed tickets: Brief records of tickets resolved (IDs, categories, priorities, outcomes)
    • Progress status: How many tickets processed, how many remain
    • Key patterns: Any notable trends across tickets
    • Next steps: What to do next (continue processing remaining tickets)
  4. Clears history - The entire conversation history (including all tool results) is replaced with just the summary
  5. Resumes processing - Claude continues working with the compressed context, processing the next batch of tickets

Customizing Compaction Configuration

You can customize how compaction works to fit your specific use case. Here are the key configuration options:

Adjusting the Threshold

The context_token_threshold determines when compaction triggers:

compaction_control={
"enabled": True,
"context_token_threshold": 5000, # Compact after processing 5-7 tickets
}

The threshold should not be set too low, otherwise the summary itself could trigger a compaction. We set a threshold of 5,000 tokens for demonstration purposes, but in practice, experiment with different settings to find what works best for your workflow.

Here some general guidelines:

  • Low thresholds (5k-20k):

    • Use for iterative task processing with clear boundaries
    • More frequent compaction, minimal context accumulation
    • Best for sequential entity processing
  • Medium thresholds (50k-100k):

    • Multi-phase workflows with fewer, larger natural checkpoints
    • Balance between context retention and management
    • Suitable for workflows with expensive tool calls
  • High thresholds (100k-150k):

    • Tasks requiring substantial historical context
    • Less frequent compaction preserves more raw details
    • Higher per-call costs but fewer compactions
  • Default (100k): Good balance for general long-running tasks

For ticket processing: The 5k threshold works well because each ticket's workflow generates substantial tool results, but tickets are independent. After resolving Ticket A, you don't need its detailed KB searches when processing Ticket B.

Using a Different Model for Summarization

You can also use a faster/cheaper model for generating summaries:

compaction_control={
"enabled": True,
"model": "claude-haiku-4-5", # Use Haiku for cost-effective summaries
}

Custom Summary Prompts

You can provide a custom prompt to guide how summaries are generated. This is especially useful for customer service workflows where you need to preserve specific types of information.

For example, we could define a custom prompt based on our requirements:

  • Ticket summaries for all completed tickets
  • Categories and priorities assigned
  • Teams routed to
  • Progress status (tickets completed, tickets remaining)
  • Next steps in the workflow
compaction_control={
"enabled": True,
"summary_prompt": """You are processing customer support tickets from a queue.
Create a focused summary that preserves:
1. **COMPLETED TICKETS**: For each ticket you've fully processed:
- Ticket ID and customer name
- Issue category and priority assigned
- Team routed to
- Brief outcome
2. **PROGRESS STATUS**:
- How many tickets you've completed
- Approximately how many remain in the queue
3. **NEXT STEPS**: Continue processing the next ticket
Format with clear sections and wrap in <summary></summary> tags."""
}

Compaction Without Tools: Simple Chat Loop

While the examples above focus on tool-heavy agentic workflows, context compaction is also valuable for simple conversational applications where users drive the conversation.

Note: The compaction_control parameter demonstrated above works with tool_runner for agentic workflows with tools. For simple chat applications without tools, you'll implement compaction manually using the same principles.

Consider a chat application where users are having extended conversations with Claude—discussing complex topics, iterating on ideas, or working through problems. As the conversation grows, you face the same context accumulation challenges.

The Difference: Instead of tool use triggering token growth, it's the back-and-forth conversation itself. Each exchange adds messages to the history:

  • User asks a question
  • Claude provides a detailed response
  • User asks for clarification or elaboration
  • Claude responds with more context
  • This repeats dozens or hundreds of times

Without compaction, by turn 50 you're sending the entire conversation history (all 50 exchanges) on every API call.

The Solution: Implement compaction manually in your chat loop using the same pattern:

  1. Track token usage after each turn
  2. When threshold is exceeded, request a summary
  3. Replace conversation history with the summary
  4. Continue the conversation with compressed context

Let's see how to implement this:

#!/usr/bin/env python3
"""
Simple Compaction Example - User-Driven Chat Loop
This shows the basic pattern for a chat application with compaction.
No tools required - just a simple loop where the user drives continuation.
"""
# Configuration
COMPACTION_THRESHOLD = 3000 # Compact when tokens exceed this (low for demo purposes)
# Structured summarization prompt for compaction
SUMMARY_PROMPT = """You have been working on the task described above but have not yet completed it. Write a continuation summary that will allow you (or another instance of yourself) to resume work efficiently in a future context window where the conversation history will be replaced with this summary. Your summary should be structured, concise, and actionable. Include:
1. **Task Overview**
- The user's core request and success criteria
- Any clarifications or constraints they specified
2. **Current State**
- What has been completed so far
- Files created, modified, or analyzed (with paths if relevant)
- Key outputs or artifacts produced
3. **Important Discoveries**
- Technical constraints or requirements uncovered
- Decisions made and their rationale
- Errors encountered and how they were resolved
- What approaches were tried that didn't work (and why)
4. **Next Steps**
- Specific actions needed to complete the task
- Any blockers or open questions to resolve
- Priority order if multiple steps remain
5. **Context to Preserve**
- User preferences or style requirements
- Domain-specific details that aren't obvious
- Any promises made to the user
Be concise but complete—err on the side of including information that would prevent duplicate work or repeated mistakes.
Write in a way that enables immediate resumption of the task.
Wrap your summary in <summary></summary> tags."""
# Message history
messages = []
print("Chat with Claude (type 'quit' to exit, or just hit Enter to continue)")
print("This is a demonstration - try having a conversation and watch compaction trigger")
print("=" * 60)
# Simulate a conversation for demo purposes
demo_messages = [
"Help me understand how Python decorators work",
"Can you show me an example with a timing decorator?",
"How would I make a decorator that takes arguments?",
]
for user_input in demo_messages:
print(f"\nYou: {user_input}")
# Add user message
messages.append({"role": "user", "content": user_input})
# Get Claude's response
response = client.messages.create(
model=MODEL,
max_tokens=2048,
messages=messages,
)
messages.append(
{
"role": "assistant",
"content": response.content,
}
)
print("\nClaude: ", end="")
for block in response.content:
if block.type == "text":
print(f"{block.text[:300]} ...")
# Check if we should compact
usage = response.usage
# Calculate total tokens (includes cache tokens)
total_input_tokens = (
usage.input_tokens
+ (usage.cache_creation_input_tokens or 0)
+ (usage.cache_read_input_tokens or 0)
)
total_tokens = total_input_tokens + usage.output_tokens
cache_info = ""
if usage.cache_creation_input_tokens or usage.cache_read_input_tokens:
cache_info = f" (cache: {usage.cache_creation_input_tokens or 0} write + {usage.cache_read_input_tokens or 0} read)"
print(
f"\n[Tokens: {total_input_tokens} in{cache_info} + {usage.output_tokens} out = {total_tokens} total]"
)
if total_tokens > COMPACTION_THRESHOLD:
print(f"\n{'=' * 60}")
print(f"🔄 Compacting conversation... {len(messages)} messages → ", end="", flush=True)
# Get summary using structured prompt
summary_response = client.messages.create(
model=MODEL,
max_tokens=4096,
messages=messages + [{"role": "user", "content": SUMMARY_PROMPT}],
)
summary_text = "".join(
block.text for block in summary_response.content if block.type == "text"
)
# Replace history with summary
messages = [{"role": "user", "content": summary_text}]
print("1 message")
print(f"{'=' * 60}\n")
print(f"Final conversation messages: {messages[-1].get('content')}")
print("\nDemo complete! In a real application, this loop would continue with user input.")
Chat with Claude (type 'quit' to exit, or just hit Enter to continue)
This is a demonstration - try having a conversation and watch compaction trigger
============================================================

You: Help me understand how Python decorators work

Understanding the Chat Loop Pattern

The example above demonstrates manual compaction in a conversational context. Here's how it works:

Key Components:

  1. Token Tracking: After each response, calculate total tokens (input + output + cache tokens)
  2. Threshold Check: When total exceeds threshold, trigger compaction
  3. Summary Request: Send the same structured SUMMARY_PROMPT to Claude
  4. History Replacement: Replace entire message history with just the summary
  5. Continue: Next user message builds on the summary, not full history

When to Use This Pattern:

  • Extended brainstorming sessions: Users exploring ideas with Claude over many turns
  • Learning conversations: Tutorials or explanations that span dozens of exchanges
  • Iterative refinement: Users providing feedback on drafts, designs, or solutions
  • Chat applications: Any multi-turn conversation interface

Key Differences from Tool Runner:

AspectTool Runner (Automatic)Chat Loop (Manual)
TriggerAutomatic when threshold reachedYou implement threshold check
SummarySDK handles summary requestYou make explicit API call
History ManagementSDK replaces messagesYou manually replace list
Use CaseAgentic workflows with toolsUser-driven conversations

Production Considerations:

  1. Adjust threshold: Use larger thresholds for real applications
  2. Customize summary prompt: Tailor to your conversation type (brainstorming vs. technical support vs. tutoring)
  3. Show user indicators: Display a message like "Summarizing conversation..." so users understand the pause
  4. Preserve key context: Ensure the summary prompt captures domain-specific information your users care about

This pattern gives you full control over when and how compaction happens, making it ideal for conversational applications where the SDK's automatic tool-runner compaction isn't available.

Limitations and Considerations

While automatic context compaction is powerful, there are important limitations to understand:

Server-Side Sampling Loops

Current Limitation: Compaction does not work optimally with server-side sampling loops, such as server-side web search tools.

Why: Cache tokens accumulate across sampling loops, which can trigger compaction prematurely based on cached content rather than actual conversation history.

This feature works best with:

  • ✅ Client-side tools (like the customer service API in this cookbook)
  • ✅ Standard agentic workflows with regular tool use
  • ✅ File operations, database queries, API calls
  • ❌ Server-side Extended Thinking
  • ❌ Server-side web search tools

Information Loss

Trade-off: Summaries inherently lose some information. While Claude is good at identifying key points, some details will be compressed or omitted.

In ticket processing:

  • ✅ Retained: Ticket IDs, categories, priorities, teams, outcomes, progress status
  • ❌ Lost: Full knowledge base article text, complete drafted response text, detailed classification reasoning

This is usually acceptable, you don't need every KB article and full response text in perpetuity, just the completion records.

Mitigation:

  • Use custom summary prompts to preserve critical information
  • Set higher thresholds for tasks requiring extensive historical context
  • Structure your tasks to be modular (each phase builds on summaries, not raw details)

When NOT to Use Compaction

Avoid compaction for:

  1. Short tasks: If your task completes within 50k-100k tokens, compaction adds unnecessary overhead
  2. Tasks requiring full audit trails: Some tasks need access to ALL previous details
  3. Server-side sampling workflows: As mentioned above, wait for this limitation to be addressed
  4. Highly iterative refinement: Tasks where each step critically depends on exact details from all previous steps

When TO Use Compaction

Compaction is ideal for:

  1. Sequential processing: Like our ticket workflow—process multiple items one after another
  2. Multi-phase workflows: Where each phase can summarize progress before moving on
  3. Iterative data processing: Processing large datasets in chunks or entities one at a time
  4. Extended analysis sessions: Analyzing data across many entities
  5. Batch operations: Processing hundreds of items where each is independent

Ticket processing is a perfect use case because:

  • Each ticket workflow is largely independent
  • You need completion summaries, not full tool results
  • Natural compaction points exist (after completing several tickets)
  • The workflow is iterative and sequential

Summary

Automatic context compaction is a powerful feature that enables long-running agentic workflows to exceed typical context limits. In this cookbook, we've explored compaction through a customer service ticket processing workflow.

Next Steps

Try implementing compaction in your own workflows:

  1. Identify natural compaction points (after processing each item, completing each phase, etc.)
  2. Start with an aggressive threshold (5k-10k) if you have clear per-item boundaries
  3. Use custom summary prompts to preserve critical information
  4. Monitor when compaction triggers and verify quality is maintained
  5. Adjust threshold based on your specific needs

For more on effective context management, see Effective Context Engineering for AI Agents.

Was this page helpful?