Cookbook

Using a calculator tool with Claude

Provide Claude with calculator tool for arithmetic operations and mathematical problem solving.

Alex Albert
Alex Albert
@alexalbertt
Published on April 3, 2024
Was this page helpful?

Using a Calculator Tool with Claude

In this recipe, we'll demonstrate how to provide Claude with a simple calculator tool that it can use to perform arithmetic operations based on user input. We'll define the calculator tool and show how Claude can interact with it to solve mathematical problems.

Step 1: Set up the environment

First, let's install the required libraries and set up the Claude API client.

python
%pip install anthropic
python
from anthropic import Anthropic
 
client = Anthropic()
MODEL_NAME = "claude-opus-4-1"

Step 2: Define the calculator tool

We'll define a simple calculator tool that can perform basic arithmetic operations. The tool will take a mathematical expression as input and return the result.

Note that we are calling eval on the outputted expression. This is bad practice and should not be used generally but we are doing it for the purpose of demonstration.

python
import re
 
 
def calculate(expression):
    # Remove any non-digit or non-operator characters from the expression
    expression = re.sub(r"[^0-9+\-*/().]", "", expression)
 
    try:
        # Evaluate the expression using the built-in eval() function
        # Note: eval is used here for demonstration purposes only.
        # In production, use a safer alternative like ast.literal_eval or a math parser.
        result = eval(expression)  # noqa: S307
        return str(result)
    except (SyntaxError, ZeroDivisionError, NameError, TypeError, OverflowError):
        return "Error: Invalid expression"
 
 
tools = [
    {
        "name": "calculator",
        "description": "A simple calculator that performs basic arithmetic operations.",
        "input_schema": {
            "type": "object",
            "properties": {
                "expression": {
                    "type": "string",
                    "description": "The mathematical expression to evaluate (e.g., '2 + 3 * 4').",
                }
            },
            "required": ["expression"],
        },
    }
]

In this example, we define a calculate function that takes a mathematical expression as input, removes any non-digit or non-operator characters using a regular expression, and then evaluates the expression using the built-in eval() function. If the evaluation is successful, the result is returned as a string. If an error occurs during evaluation, an error message is returned.

We then define the calculator tool with an input schema that expects a single expression property of type string.

Step 3: Interact with Claude

Now, let's see how Claude can interact with the calculator tool to solve mathematical problems.

python
def process_tool_call(tool_name, tool_input):
    if tool_name == "calculator":
        return calculate(tool_input["expression"])
 
 
def chat_with_claude(user_message):
    print(f"\n{'=' * 50}\nUser Message: {user_message}\n{'=' * 50}")
 
    message = client.messages.create(
        model=MODEL_NAME,
        max_tokens=4096,
        messages=[{"role": "user", "content": user_message}],
        tools=tools,
    )
 
    print("\nInitial Response:")
    print(f"Stop Reason: {message.stop_reason}")
    print(f"Content: {message.content}")
 
    if message.stop_reason == "tool_use":
        tool_use = next(block for block in message.content if block.type == "tool_use")
        tool_name = tool_use.name
        tool_input = tool_use.input
 
        print(f"\nTool Used: {tool_name}")
        print(f"Tool Input: {tool_input}")
 
        tool_result = process_tool_call(tool_name, tool_input)
 
        print(f"Tool Result: {tool_result}")
 
        response = client.messages.create(
            model=MODEL_NAME,
            max_tokens=4096,
            messages=[
                {"role": "user", "content": user_message},
                {"role": "assistant", "content": message.content},
                {
                    "role": "user",
                    "content": [
                        {
                            "type": "tool_result",
                            "tool_use_id": tool_use.id,
                            "content": tool_result,
                        }
                    ],
                },
            ],
            tools=tools,
        )
    else:
        response = message
 
    final_response = next(
        (block.text for block in response.content if hasattr(block, "text")),
        None,
    )
    print(response.content)
    print(f"\nFinal Response: {final_response}")
 
    return final_response

Step 4: Try it out!

Let's try giving Claude a few example math questions now that it has access to a calculator.

python
chat_with_claude("What is the result of 1,984,135 * 9,343,116?")
chat_with_claude("Calculate (12851 - 593) * 301 + 76")
chat_with_claude("What is 15910385 divided by 193053?")
==================================================
User Message: What is the result of 1,984,135 * 9,343,116?
==================================================

Initial Response:
Stop Reason: tool_use
Content: [ContentBlock(text='<thinking>\nThe calculator function is the relevant tool to answer this request, since it involves evaluating a mathematical expression.\n\nThe required parameter for the calculator function is:\nexpression: The mathematical expression to evaluate.\n\nThe human has directly provided the full expression to evaluate in their request: "1,984,135 * 9,343,116". This contains all the information needed for the required expression parameter.\n\nSo I have the necessary information to invoke the calculator tool.\n</thinking>', type='text'), ContentBlockToolUse(id='toolu_01V2mzqp5qkB5QucRFjJUJLD', input={'expression': '1984135 * 9343116'}, name='calculator', type='tool_use')]

Tool Used: calculator
Tool Input: {'expression': '1984135 * 9343116'}
Tool Result: 18538003464660
[ContentBlock(text='Therefore, the result of 1,984,135 * 9,343,116 is 18,538,003,464,660.', type='text')]

Final Response: Therefore, the result of 1,984,135 * 9,343,116 is 18,538,003,464,660.

==================================================
User Message: Calculate (12851 - 593) * 301 + 76
==================================================

Initial Response:
Stop Reason: tool_use
Content: [ContentBlock(text='<thinking>\nThe user has provided a mathematical expression to be evaluated: (12851 - 593) * 301 + 76\nThis can be handled by the calculator tool. Let\'s check if the required "expression" parameter is provided:\nexpression: "(12851 - 593) * 301 + 76" - This is directly provided by the user.\nSince the required parameter is present, we can proceed with calling the calculator tool.\n</thinking>', type='text'), ContentBlockToolUse(id='toolu_01Mrrfy9adBzzxvhfZwnyJAe', input={'expression': '(12851 - 593) * 301 + 76'}, name='calculator', type='tool_use')]

Tool Used: calculator
Tool Input: {'expression': '(12851 - 593) * 301 + 76'}
Tool Result: 3689734
[ContentBlock(text='So the final result of evaluating the expression (12851 - 593) * 301 + 76 is 3689734.', type='text')]

Final Response: So the final result of evaluating the expression (12851 - 593) * 301 + 76 is 3689734.

==================================================
User Message: What is 15910385 divided by 193053?
==================================================

Initial Response:
Stop Reason: tool_use
Content: [ContentBlock(text='<thinking>\nThe calculator function is the appropriate tool to answer this request, since it can perform basic arithmetic operations like division.\n\nThe calculator function requires a single parameter:\n- expression: The mathematical expression to evaluate\n\nIn this case, the user has provided the full expression to evaluate (15910385 divided by 193053). Since all the required information has been provided, we can proceed with calling the calculator function.\n</thinking>', type='text'), ContentBlockToolUse(id='toolu_01BfnN4LKp7oPRgmRzWeYdBG', input={'expression': '15910385 / 193053'}, name='calculator', type='tool_use')]

Tool Used: calculator
Tool Input: {'expression': '15910385 / 193053'}
Tool Result: 82.41459599177428
[ContentBlock(text='So 15910385 divided by 193053 equals 82.41459599177428.', type='text')]

Final Response: So 15910385 divided by 193053 equals 82.41459599177428.

'So 15910385 divided by 193053 equals 82.41459599177428.'
Was this page helpful?