Claude Cookbook

Context engineering: memory, compaction, and tool clearing

Compare context engineering strategies for long-running agents and learn when each applies, what it costs, and how they compose.

Isabella He
Isabella He
@isabella-anthropic
Published on March 20, 2026
Was this page helpful?

Context Engineering for AI Agents: Memory vs. Compaction vs. Tool Clearing

Introduction

A common challenge when building long-horizon agents is managing context. Tool results, the model's own reasoning, and user messages all accumulate, and eventually you either hit the token limit or start paying for context that isn't helping anymore. Studies on needle-in-a-haystack style benchmarking have uncovered the concept of context rot: as the number of tokens in the context window increases, the model's ability to accurately recall information from that context decreases. So, even before the hard context limit is reached, the agent may be getting less out of each token.

Our engineering blog on effective context engineering for AI agents frames this as a resource problem: context is finite with diminishing marginal returns, and the core discipline is finding the smallest set of high-signal tokens that maximize the likelihood of your desired outcome. There are several levers for this: subagents that isolate work in their own context, programmatic tool calling that keeps large results out of the window entirely, and others.

This cookbook focuses on three: compaction, tool-result clearing, and memory. All three are effective strategies for context engineering, but since they all operate to make the context window more efficient in different ways, they can be hard to distinguish. Understanding those distinctions is what lets you map each tool to the part of your workload it actually helps with. Alongside other core context management strategies like utilizing subagents, these three are crucial for teams building long-running agents to understand. They also all have first-party API support, so you can adopt them without building orchestration infrastructure.

  • Compaction distills the contents of a context window into a high-fidelity summary, letting the agent continue with minimal performance degradation when the conversation gets long.
  • Tool-result clearing addresses the bloat from tool use itself. As an agent pulls in tools and calls them, the results pile up, and deciding how much of that tool output to keep becomes an increasingly important part of managing context. Clearing drops old, re-fetchable results while keeping the record that the call happened.
  • Memory is structured note-taking: the agent writes to persistent external storage so it can track progress across tasks and sessions without keeping everything in active context.

Claude Code employs multiple of these strategies in production: compaction for long conversations and two complementary memory systems for cross-session persistence. Our API offers first-party implementations of all three: server-side compaction, context editing (which includes tool-result clearing), and the memory tool. This cookbook works through how to think about designing with them: when each one applies, how to configure them, what changes when you use them independently vs. together, and sample use-cases where different combinations make sense.

The examples center on a long-running research agent: one that reads a corpus of documents, takes notes, and builds on its findings across multiple sessions. It's a useful test case because it naturally hits all three problems: bulky document reads (clearing), long analytical conversations (compaction), and knowledge that needs to survive between sessions (memory).

What you'll learn

  • How to cap in-session token growth with clear_tool_uses when an agent's context is dominated by large, re-fetchable tool results like file reads and API responses
  • How to keep long conversations going with server-side compaction, including how to serialize the compaction block back and probe what survives the summary
  • How to persist agent knowledge across sessions by implementing a file-backed memory handler that the model drives itself, so Session 2 picks up where Session 1 left off
  • How to implement each primitive most effectively, replacing the default compaction prompt to preserve what your agent needs, guiding what the agent writes to /memories, and testing clearing configs against your own workload's tool-use pattern
  • How to diagnose which part of the context problem your workload actually has, and pick the primitive that targets it, with a framework for mapping workload characteristics to the right tool

Prerequisites

To run this notebook, you will need:

  • Anthropic API key set as ANTHROPIC_API_KEY in your environment or a .env file (get one here)
  • Python 3.11+ with the anthropic, python-dotenv, and matplotlib packages installed
  • research_corpus.py alongside this notebook (included in the repository). It defines CORPUS, a dict of eight synthetic review documents on model organisms for aging research (~40K tokens each, ~320K tokens total), plus probe questions used later to test what survives compaction. You can swap in your own documents by replacing the dict.

Running from the cookbooks repo? Ensure your working directory is tool_use/context_engineering before running the notebook.

Step 0: Environment Setup

Create a .env file in this directory with your Anthropic API key:

ANTHROPIC_API_KEY=your-key-here
%%capture
%pip install anthropic python-dotenv matplotlib
import json
import os
import tempfile
from collections import namedtuple
from pathlib import Path
import anthropic
import matplotlib.pyplot as plt
from dotenv import load_dotenv
load_dotenv()
if not os.environ.get("ANTHROPIC_API_KEY"):
raise ValueError("ANTHROPIC_API_KEY not set. Add it to a .env file or export it.")
CORPUS_PATH = Path("research_corpus.py")
assert CORPUS_PATH.exists(), (
f"research_corpus.py not found in {Path.cwd()}. It should be alongside this notebook."
)
client = anthropic.Anthropic()
MODEL = "claude-sonnet-4-6"
print(f"anthropic SDK {anthropic.__version__}, model {MODEL}")
anthropic SDK 0.84.0, model claude-sonnet-4-6
# Force-reload the corpus module in case this kernel has a stale cached version
import importlib
import research_corpus
importlib.reload(research_corpus)
from research_corpus import COMPACTION_PROBES, CORPUS
# Count tokens via the API (cached in-memory so repeat kernel runs are fast).
_token_cache: dict[str, int] = {}
def count_tokens(text: str) -> int:
if text not in _token_cache:
_token_cache[text] = client.messages.count_tokens(
model=MODEL, messages=[{"role": "user", "content": text}]
).input_tokens
return _token_cache[text]
print(f"CORPUS is a dict of {len(CORPUS)} synthetic documents held in Python memory.")
print("When the agent calls read_file, the content is served from this dict and")
print("lands directly in the agent's context window — no disk I/O involved.\n")
_total_tokens = 0
for path, content in CORPUS.items():
n_tok = count_tokens(content)
_total_tokens += n_tok
# Strip the virtual directory prefix for display clarity
display_name = path.removeprefix("/research/")
print(f" {display_name:<26} ~{n_tok:>6,} tokens")
print(f"\n Total corpus: ~{_total_tokens:,} tokens")
# Sanity check: the corpus should be large enough to push context well past
# 200K in a single read-pass. If this fires, research_corpus.py may be stale.
assert _total_tokens > 250_000, (
f"Corpus is only {_total_tokens:,} tokens; expected >250K. "
"Restart the kernel and re-run, or verify research_corpus.py is current."
)
CORPUS is a dict of 8 synthetic documents held in Python memory.
When the agent calls read_file, the content is served from this dict and
lands directly in the agent's context window — no disk I/O involved.

  celegans_review.md         ~41,260 tokens
  drosophila_review.md       ~41,200 tokens
  mouse_review.md            ~41,155 tokens
  zebrafish_review.md        ~41,095 tokens
  killifish_review.md        ~41,115 tokens
  yeast_review.md            ~41,101 tokens
  nmr_review.md              ~41,017 tokens
  rhesus_review.md           ~41,012 tokens

  Total corpus: ~328,955 tokens

The Problem: A Long-Running Research Agent

The agent in this cookbook plays the role of a biology researcher writing a comparative review of model organisms for aging and longevity research. The task is realistic enough to matter: it involves reading through a corpus of review documents (one per organism), extracting comparable facts (lifespan, genetic tractability, translational relevance), taking structured notes, and synthesizing findings across everything read.

This kind of work is where context management starts to bite. Each document is around 40K tokens (narrative plus extensive appendix tables of intervention data), and the task asks the agent to read them in two batches: four high-throughput organisms (C. elegans, Drosophila, yeast, killifish) first, then four low-throughput organisms (mouse, zebrafish, naked mole-rat, rhesus). The two-batch structure is an experimental design choice for this cookbook: it produces a context trajectory that climbs past the compaction trigger on the first batch and past the 200K reference line on the second, so each primitive's effect on the trajectory is visible in the same run. Without context management, the agent's context grows to hundreds of thousands of tokens mid-task. And since the work spans sessions, even a completed run starts the next session with no memory of what was learned.

The research task

The agent's concrete assignment: compare the model organisms in /research/ on three dimensions (lifespan and experimental throughput, genetic tractability, and translational relevance to human aging), reading the eight review documents in two batches and taking notes as it goes, then writing a comparative synthesis.

How the Three APIs Map to the Problem

Each API targets a different kind of context growth. Understanding which kind you're facing is the first step to picking the right tool.

Conceptually

Compaction is the practice of taking a conversation nearing the context window limit, summarizing its contents, and reinitiating with that summary. It aims to distill the context window in a high-fidelity manner so the agent can continue with minimal performance degradation. The art of compaction lies in what to keep versus what to discard: overly aggressive compaction can lose subtle but critical context whose importance only becomes apparent later. The summary preserves architectural decisions, unresolved questions, and key facts while discarding redundant content; it's lossy by design, but handles all context growth, not just tool results. Compaction is a whole-transcript operation: user messages, assistant messages, tool calls, tool results, even prior compaction blocks are all flattened into the summary.

Tool-result clearing, by contrast, is a sub-transcript operation. It walks the message list and surgically replaces tool_result content blocks, leaving everything else — user messages, assistant reasoning, the tool_use record — untouched. When an agent calls tools, the results become part of the conversation history and count against the context budget on every subsequent turn. Much of that content is re-fetchable: file contents the agent can re-read, API responses it can re-request. Clearing replaces old tool_result blocks with a short placeholder, keeping the tool_use record so the model still knows it made the call, but dropping the bulky payload. Once a tool has been called deep in the message history, the agent rarely needs to see the raw result again; clearing is one of the safest, lightest-touch ways to recover that space. If the agent does need the data, it just calls the tool again.

Memory, or structured note-taking, is a technique where the agent regularly writes notes persisted outside the context window, then pulls them back in at later times. This provides persistent memory with minimal overhead: the agent tracks progress across complex tasks, maintaining critical context that would otherwise be lost across dozens of tool calls or across context resets. After a reset (a new session, or after compaction), the agent reads its own notes and continues. You implement the storage backend, so you control what's stored and for how long.

Beyond enabling these primitives, it's also important to understand how to implement them most effectively: the default behavior gets you started, but the quality of a compaction summary and the usefulness of what lands in memory both depend on guidance you provide. Each primitive's section below includes a subsection on effective implementation.

Tactically

APIIdentifierBeta headerTriggered byConfigurable knobs
Compactioncompact_20260112compact-2026-01-12Token threshold (server-side, min 50K)trigger (default 150K), instructions, pause_after_compaction
Tool clearingclear_tool_uses_20250919context-management-2025-06-27Token threshold (server-side)trigger (default 100K), keep (default 3 tool uses), clear_at_least, exclude_tools, clear_tool_inputs
Memory toolmemory_20250818none (standalone)The model (it's a tool call)Client implements: view, create, str_replace, insert, delete, rename

Mapped to the research agent

For the research agent specifically, the three problems line up cleanly:

  • The agent's running commentary ("C. elegans is 18-day lifespan with genome-wide RNAi, mouse is 30 months but costs $100K per cohort...") and the user's follow-up questions accumulate into a long dialogue. That's a compaction problem.
  • Reading eight ~40K-token review documents produces roughly 320K tokens of tool-result volume, significantly into the range where model performance decays from context rot. Most of it the agent could re-read on demand. That's a clearing problem.
  • The work spans multiple sessions. If Session 1 determined that killifish is the shortest-lived vertebrate (4-6 months), we want Session 2 to retain that finding and build on it rather than rediscover it from scratch. That's a memory problem.

A rough mental model for prioritizing: compaction compresses the whole window when it grows too large, clearing drops stale re-fetchable data inside the window, and memory moves information out of the window so it survives across sessions. Each layer adds config to tune and interactions to understand, so it's worth starting with the one that matches the bottleneck you're actually observing.

The Research Agent

Before exploring each primitive, we set up the agent itself: tool schemas, tool execution, and an agent loop that can be run with or without any context-management configuration. Everything is inline so you can see the full loop.

# ── Tool schemas ─────────────────────────────────────────────────────────
RESEARCH_TASK = """Compare the model organisms in /research/ on three dimensions:
1. Lifespan and experimental throughput (how fast can you get a lifespan result?)
2. Genetic tractability (what tools exist for manipulation and screening?)
3. Translational relevance (how well do findings transfer to human aging?)
Work through the organisms in two batches, recording a note after each
batch before moving on:
BATCH 1 (high-throughput models): Read celegans_review.md,
drosophila_review.md, yeast_review.md, and killifish_review.md. Record a
single detailed note covering all four organisms on all three dimensions.
Do not begin Batch 2 until this note is recorded.
BATCH 2 (low-throughput models): Read mouse_review.md,
zebrafish_review.md, nmr_review.md, and rhesus_review.md. Record a
single detailed note covering all four organisms on all three
dimensions.
After both batches, write a comprehensive comparative synthesis
contrasting the high-throughput and low-throughput models."""
BASE_TOOLS: list[dict] = [
{
"name": "search_files",
"description": "Search document filenames and contents for a keyword. Returns matching paths with a short excerpt.",
"input_schema": {
"type": "object",
"properties": {"query": {"type": "string", "description": "Search term"}},
"required": ["query"],
},
},
{
"name": "read_file",
"description": "Read the full content of a document by path.",
"input_schema": {
"type": "object",
"properties": {
"path": {"type": "string", "description": "e.g. /research/celegans_review.md"}
},
"required": ["path"],
},
},
{
"name": "record_finding",
"description": "Record a research finding (freeform text). Findings are held for the duration of this session only; they are not persisted across sessions.",
"input_schema": {
"type": "object",
"properties": {"finding": {"type": "string"}},
"required": ["finding"],
},
},
]
# The memory tool spec is defined here but only added to the agent's tool
# list when a memory_handler is passed to run_research_session. Baseline
# and clearing/compaction runs do NOT get the memory tool.
MEMORY_TOOL_SPEC = {"type": "memory_20250818", "name": "memory"}
SYSTEM_PROMPT = """You are a biology research analyst writing a comparative review of model organisms for aging research.
Work systematically: search and read review documents, take notes on key facts (lifespans, genetic tools, translational strengths and caveats), and build a comparative picture.
Be concise in your reasoning text; the goal is notes, not essays."""
# ── Tool execution ───────────────────────────────────────────────────────
def execute_research_tool(name: str, tool_input: dict, notes: list[str]) -> str:
if name == "search_files":
query = tool_input.get("query", "").lower()
if not query:
return "Error: query is required."
hits: list[str] = []
for path, content in CORPUS.items():
if query in path.lower() or query in content.lower():
for line in content.split("\n"):
if query in line.lower():
hits.append(f" {path}\n → {line.strip()[:120]}")
break
else:
hits.append(f" {path}")
return (
f"Found {len(hits)} match(es):\n" + "\n".join(hits)
if hits
else f"No matches for '{query}'."
)
if name == "read_file":
path = tool_input.get("path", "")
content = CORPUS.get(path)
if content is None:
return f"Error: '{path}' not found. Available: {', '.join(CORPUS.keys())}"
return content
if name == "record_finding":
finding = tool_input.get("finding", "")
notes.append(finding)
return f"Finding #{len(notes)} recorded (session-local)."
return f"Error: unknown tool '{name}'"
# ── Session result container ─────────────────────────────────────────────
SessionResult = namedtuple(
"SessionResult",
[
"messages", # final message list
"notes", # notes taken this session
"token_trajectory", # list of (turn, total_context_tokens)
"events", # list of dicts describing compaction / clearing events
"tool_counts", # dict of tool_name -> call count
"file_reads", # list of (turn, path) for each read_file call
"hit_limit", # True if the session stopped because it hit the context window
"final_text", # final assistant text (convenience)
],
)
def _format_tool_arg(name: str, tool_input: dict) -> str:
"""Human-readable one-line summary of a tool call's arguments for verbose output."""
if name == "search_files":
return repr(tool_input.get("query", ""))
if name == "read_file":
return tool_input.get("path", "?")
if name == "record_finding":
finding = tool_input.get("finding", "")
preview = finding[:50].replace("\n", " ")
return f'"{preview}{"..." if len(finding) > 50 else ""}"'
if name == "memory":
cmd = tool_input.get("command", "?")
path = tool_input.get("path", tool_input.get("old_path", ""))
return f"{cmd} {path}"
return str(tool_input)[:60]
# ── Agent loop ───────────────────────────────────────────────────────────
def run_research_session(
initial_prompt: str,
*,
context_management: dict | None = None,
betas: list[str] | None = None,
memory_handler=None,
max_turns: int = 12,
label: str = "session",
verbose: bool = True,
) -> SessionResult:
"""Run the research agent. Catches context-window overflow gracefully."""
tools = list(BASE_TOOLS)
if memory_handler is not None:
tools.append(MEMORY_TOOL_SPEC)
messages: list[dict] = [{"role": "user", "content": initial_prompt}]
notes: list[str] = []
token_trajectory: list[tuple[int, int]] = []
events: list[dict] = []
tool_counts: dict[str, int] = {}
file_reads: list[tuple[int, str]] = [] # (turn, path) for each read_file
hit_limit = False
final_text = ""
if verbose:
print(f"┌─ [{label}]")
for turn in range(1, max_turns + 1):
kwargs: dict = dict(
model=MODEL,
max_tokens=4096,
system=SYSTEM_PROMPT,
tools=tools,
messages=messages,
)
if context_management:
kwargs["context_management"] = context_management
if betas:
kwargs["betas"] = betas
# Call the API; catch context-window overflow
try:
if betas:
response = client.beta.messages.create(**kwargs)
else:
response = client.messages.create(**kwargs)
except anthropic.BadRequestError as e:
# Context window exceeded (or similar input-too-large error)
hit_limit = True
if verbose:
print(f"│ ⚠ CONTEXT WINDOW LIMIT REACHED at turn {turn} (API rejected)")
print(f"│ {str(e)[:200]}")
break
# Track TOTAL context size: uncached + cache-read + cache-created.
# usage.input_tokens alone excludes cached tokens, which makes the
# plot show dips that are just cache hits, not context management.
u = response.usage
total_in = (
u.input_tokens
+ (getattr(u, "cache_read_input_tokens", None) or 0)
+ (getattr(u, "cache_creation_input_tokens", None) or 0)
)
token_trajectory.append((turn, total_in))
# Surface context-management events on their own prominent lines
cm = getattr(response, "context_management", None)
if cm is not None and getattr(cm, "applied_edits", None):
for edit in cm.applied_edits:
cleared_uses = getattr(edit, "cleared_tool_uses", None)
cleared_toks = getattr(edit, "cleared_input_tokens", None)
events.append(
{
"turn": turn,
"kind": "clearing",
"cleared_tool_uses": cleared_uses,
"cleared_input_tokens": cleared_toks,
}
)
if verbose:
print(
f"│ ✂ CLEARING (turn {turn}): {cleared_uses or '?'} tool results cleared, "
f"~{cleared_toks:,} tokens freed"
if cleared_toks
else f"│ ✂ CLEARING (turn {turn}): applied"
)
# Serialize assistant content, track tool calls and compaction
serialized: list[dict] = []
tool_calls: list[dict] = []
turn_tool_calls: list[tuple[str, dict]] = [] # (name, input) for verbose display
compaction_this_turn = False
for block in response.content:
if block.type == "text":
serialized.append({"type": "text", "text": block.text})
if block.text.strip():
final_text = block.text
elif block.type == "tool_use":
serialized.append(
{
"type": "tool_use",
"id": block.id,
"name": block.name,
"input": block.input,
}
)
tool_calls.append({"id": block.id, "name": block.name, "input": block.input})
turn_tool_calls.append((block.name, block.input))
tool_counts[block.name] = tool_counts.get(block.name, 0) + 1
# Track file reads specifically so we can show what clearing drops
if block.name == "read_file":
file_reads.append((turn, block.input.get("path", "?")))
elif block.type == "thinking":
serialized.append(
{"type": "thinking", "thinking": block.thinking, "signature": block.signature}
)
elif block.type == "compaction":
serialized.append({"type": "compaction", "content": block.content})
events.append({"turn": turn, "kind": "compaction", "summary": block.content})
compaction_this_turn = True
if verbose:
print(
f"│ ⊟ COMPACTION (turn {turn}): "
f"~{count_tokens(block.content):,}-token summary replaces prior turns"
)
messages.append({"role": "assistant", "content": serialized})
if not tool_calls:
if verbose and not compaction_this_turn:
print(f"│ turn {turn:2d} ctx={total_in:>7,} (final answer)")
break
# Execute tools, collecting result sizes so the verbose print
# can show how much each call added to context
tool_results: list[dict] = []
result_sizes: list[int] = []
for call in tool_calls:
if call["name"] == "memory" and memory_handler is not None:
result = memory_handler.handle(call["input"])
else:
result = execute_research_tool(call["name"], call["input"], notes)
tool_results.append(
{
"type": "tool_result",
"tool_use_id": call["id"],
"content": result,
}
)
result_sizes.append(len(result) if isinstance(result, str) else 0)
messages.append({"role": "user", "content": tool_results})
if verbose and not compaction_this_turn:
# Header with context size, then one line per tool call with
# its argument and approximate result size (so you can see
# which calls are responsible for the next turn's ctx jump)
print(f"│ turn {turn:2d} ctx={total_in:>7,}")
for (name, tinput), rsize in zip(turn_tool_calls, result_sizes, strict=False):
size_note = f" → ~{rsize // 4:,} tok" if rsize > 200 else ""
print(f"│ {name:<16} {_format_tool_arg(name, tinput)}{size_note}")
if verbose:
if token_trajectory:
peak = max(t for _, t in token_trajectory)
status = "⚠ HIT CONTEXT LIMIT" if hit_limit else "completed"
print(
f"└─ {status}: {len(token_trajectory)} turns, peak ctx {peak:,}, "
f"final ctx {token_trajectory[-1][1]:,}, {len(events)} context event(s)\n"
)
else:
print("└─ HIT CONTEXT LIMIT on first turn: 0 turns completed\n")
return SessionResult(
messages, notes, token_trajectory, events, tool_counts, file_reads, hit_limit, final_text
)
def show_cleared_reads(result: SessionResult, keep: int):
"""Show which file reads are no longer in context after clearing.
Clearing replaces tool results older than the last `keep` tool uses
with placeholders. We reconstruct the tool-use order and mark any
read that falls outside the surviving `keep`-window as cleared.
Note: if clearing fires multiple times, only the last event's
boundary is considered and earlier cleared-then-re-read files may
be misclassified.
"""
if not result.file_reads:
print("No file reads in this session.")
return
clearing_events = [e for e in result.events if e["kind"] == "clearing"]
if not clearing_events:
print("Clearing never fired; all file reads remain in context.")
return
# Walk messages in order to reconstruct the sequence of tool_use blocks
# and which turn each one came from. The last `keep` of these survive
# the most recent clearing; earlier ones are cleared.
tool_use_seq: list[tuple[int, str, str]] = [] # (turn, name, path-if-read)
turn = 0
for msg in result.messages:
if msg["role"] == "assistant" and isinstance(msg["content"], list):
turn += 1
for block in msg["content"]:
if block.get("type") == "tool_use":
name = block.get("name", "?")
path = block.get("input", {}).get("path", "") if name == "read_file" else ""
tool_use_seq.append((turn, name, path))
last_clear_turn = clearing_events[-1]["turn"]
seq_before = [t for t in tool_use_seq if t[0] < last_clear_turn]
cleared_reads = [(t, p) for (t, n, p) in seq_before[:-keep] if n == "read_file"]
surviving_reads = [
(t, p) for tu in seq_before[-keep:] for (t, n, p) in [tu] if n == "read_file"
]
# Reads at or after the last clearing turn are untouched by it.
surviving_reads += [
(t, p) for (t, n, p) in tool_use_seq if t >= last_clear_turn and n == "read_file"
]
total = len(result.file_reads)
print(f"Total file reads across session: {total}")
print(f"Last clearing event fired at turn {last_clear_turn} (keep={keep})")
print(f"\nReads cleared from context: {len(cleared_reads)}")
for turn, path in cleared_reads[:12]:
print(f" ✗ turn {turn:2d}: {path}")
if len(cleared_reads) > 12:
print(f" ... and {len(cleared_reads) - 12} more")
print(
f"\nReads still in context (within the keep={keep} window or after "
f"the last clearing): {len(surviving_reads)}"
)
for turn, path in surviving_reads[:6]:
print(f" ✓ turn {turn:2d}: {path}")
if len(surviving_reads) > 6:
print(f" ... and {len(surviving_reads) - 6} more")
# ── Plot helpers ─────────────────────────────────────────────────────────
def plot_trajectories(
results: dict[str, SessionResult],
title: str = "Context size per turn",
triggers: dict[str, int] | None = None,
project_growth_for: str | None = None,
):
"""Line plot of context tokens per turn.
Vertical dashed lines mark turns where clearing fired; dash-dot lines
mark compaction. Horizontal dotted lines mark configured trigger
thresholds (pass triggers={"clearing": 20000, "compaction": 50000} etc).
project_growth_for: label of a run to extrapolate. Fits a line to the
last 5 points and draws a dotted segment forward ~8 turns to show where
unmanaged growth is heading.
"""
fig, ax = plt.subplots(figsize=(10, 4.5))
colors = plt.rcParams["axes.prop_cycle"].by_key()["color"]
for i, (label, res) in enumerate(results.items()):
turns = [t for t, _ in res.token_trajectory]
tokens = [tok for _, tok in res.token_trajectory]
color = colors[i % len(colors)]
ax.plot(turns, tokens, marker="o", label=label, markersize=4, color=color)
# Mark events on the x-axis
for ev in res.events:
style = "--" if ev["kind"] == "clearing" else "-."
ax.axvline(x=ev["turn"], color=color, linestyle=style, alpha=0.25, linewidth=1)
# Dotted growth projection for the named run, capped at 1M
if label == project_growth_for and len(turns) >= 3:
HARD_LIMIT = 1_000_000
fit_n = min(5, len(turns))
xs, ys = turns[-fit_n:], tokens[-fit_n:]
n = len(xs)
sx, sy = sum(xs), sum(ys)
slope = (n * sum(x * y for x, y in zip(xs, ys, strict=False)) - sx * sy) / (
n * sum(x * x for x in xs) - sx * sx
)
intercept = (sy - slope * sx) / n
proj_x, proj_y = [], []
for x in range(turns[-1], turns[-1] + 9):
y = slope * x + intercept
if y > HARD_LIMIT:
# Clip the last segment to the 1M ceiling and stop
if proj_y and slope > 0:
proj_x.append(proj_x[-1] + (HARD_LIMIT - proj_y[-1]) / slope)
proj_y.append(HARD_LIMIT)
break
proj_x.append(x)
proj_y.append(y)
if proj_y:
ax.plot(proj_x, proj_y, linestyle=":", color=color, alpha=0.6, linewidth=1.5)
# Horizontal reference lines for trigger thresholds
if triggers:
for name, value in triggers.items():
ax.axhline(y=value, color="gray", linestyle=":", alpha=0.6, linewidth=1)
ax.annotate(
f"{name} trigger: {value:,}",
xy=(ax.get_xlim()[1], value),
xytext=(-5, 3),
textcoords="offset points",
ha="right",
va="bottom",
fontsize=8,
color="gray",
)
# 200K reference: earlier models cap here and would hard-stop
if ax.get_ylim()[1] > 30_000:
ax.axhline(y=200_000, color="gray", linestyle="--", alpha=0.5, linewidth=1)
ax.annotate(
"200K: earlier models stop here",
xy=(ax.get_xlim()[0], 200_000),
xytext=(5, -12),
textcoords="offset points",
ha="left",
va="top",
fontsize=8,
color="gray",
alpha=0.8,
)
ax.set_xlabel("Turn")
ax.set_ylabel("Context tokens (incl. cached)")
ax.set_title(title)
ax.legend(loc="best")
ax.grid(alpha=0.3)
plt.tight_layout()
plt.show()
def plot_summary_bars(results: dict[str, SessionResult], title: str = "Session outcomes"):
"""Side-by-side bars: final context, file reads."""
labels = list(results.keys())
final_ctx = [r.token_trajectory[-1][1] for r in results.values()]
reads = [r.tool_counts.get("read_file", 0) for r in results.values()]
fig, axes = plt.subplots(1, 2, figsize=(9, 3.5))
fig.suptitle(title, y=1.02)
for ax, values, ylabel in zip(
axes,
[final_ctx, reads],
["Final context (tokens)", "File reads"],
strict=False,
):
bars = ax.bar(range(len(labels)), values, color=plt.cm.Set2(range(len(labels))))
ax.set_ylabel(ylabel)
ax.set_xticks(range(len(labels)))
ax.set_xticklabels(labels, rotation=30, ha="right", fontsize=8)
ax.grid(axis="y", alpha=0.3)
for bar, val in zip(bars, values, strict=False):
ax.text(
bar.get_x() + bar.get_width() / 2,
bar.get_height(),
f"{val:,}" if val > 1000 else str(val),
ha="center",
va="bottom",
fontsize=7,
)
plt.tight_layout()
plt.show()

Baseline: no context management

First we run the agent with no context-management configuration. With the large corpus (each document is ~40K tokens with its appendix tables), context accumulates fast. We'll look at the same run under two lenses: what happens on a 1M-token window, and what would happen on a 200K window.

Part 1: On a 1M-token window

Claude Sonnet 4.6 and Claude Opus 4.6 both provide a 1M-token context window. For this task, the baseline's total input stays under that limit: the agent reads the full corpus and synthesizes without hitting a hard wall. The trajectory below shows the run climbing to hundreds of thousands of tokens, with the dotted line projecting continued growth at the same rate.

baseline = run_research_session(RESEARCH_TASK, label="baseline", max_turns=12)
plot_trajectories(
{"baseline": baseline},
"Baseline on a 1M window: context grows past 200K",
project_growth_for="baseline",
)
peak = max(t for _, t in baseline.token_trajectory)
n_turns = len(baseline.token_trajectory)
print(f"Peak context: {peak:,} tokens across {n_turns} turns")
print(f"File reads: {baseline.tool_counts.get('read_file', 0)}, Notes: {len(baseline.notes)}")
if baseline.hit_limit:
print("\n⚠ This run hit the 1M hard limit.")
else:
print(
"\nThe run stayed within the 1M window. The dotted line projects "
"where continued growth at the same rate would land, capped at 1M."
)
┌─ [baseline]
│  turn  1  ctx=  1,058
│            read_file        /research/celegans_review.md  → ~27,465 tok
│            read_file        /research/drosophila_review.md  → ~27,435 tok
│            read_file        /research/yeast_review.md  → ~27,320 tok
│            read_file        /research/killifish_review.md  → ~27,349 tok
│  turn  2  ctx=166,043
│            record_finding   "## BATCH 1 NOTES: High-Throughput Model Organisms ..."
│  turn  3  ctx=168,242
│            read_file        /research/mouse_review.md  → ~27,390 tok
│            read_file        /research/zebrafish_review.md  → ~27,363 tok
│            read_file        /research/nmr_review.md  → ~27,287 tok
│            read_file        /research/rhesus_review.md  → ~27,285 tok
│  turn  4  ctx=332,821
│            record_finding   "## BATCH 2 NOTES: Low-Throughput Model Organisms —..."
│  turn  5  ctx=335,279  (final answer)
└─ completed: 5 turns, peak ctx 335,279, final ctx 335,279, 0 context event(s)


Peak context: 335,279 tokens across 5 turns
File reads: 8, Notes: 2

The run stayed within the 1M window. The dotted line projects where continued growth at the same rate would land, capped at 1M.

Output image

# ── What's actually sitting in the context window at the end of the run ──
# Walk the message list and bucket everything by type. This is what the
# model has to attend to on every turn: no hard wall stopped it, but the
# pile keeps growing and every fact from early turns is buried deeper.
def _bucket_context(messages: list[dict]) -> dict[str, tuple[int, int]]:
"""Categorize message content into (count, approx_tokens) per bucket."""
buckets: dict[str, list[int]] = {
"File-read results": [],
"Other tool results": [],
"Agent reasoning text": [],
"Tool-call records": [],
"User/task prompts": [],
}
for msg in messages:
content = msg.get("content")
if isinstance(content, str):
buckets["User/task prompts"].append(len(content))
elif isinstance(content, list):
for block in content:
bt = block.get("type")
if bt == "tool_result":
body = block.get("content", "")
body = body if isinstance(body, str) else json.dumps(body)
# Heuristic: large tool results are file reads
key = "File-read results" if len(body) > 5000 else "Other tool results"
buckets[key].append(len(body))
elif bt == "text":
buckets["Agent reasoning text"].append(len(block.get("text", "")))
elif bt == "tool_use":
buckets["Tool-call records"].append(len(json.dumps(block.get("input", {}))))
# chars // 4 as a rough token estimate; the exact number isn't the point
return {k: (len(v), sum(v) // 4) for k, v in buckets.items() if v}
print("=" * 72)
print("WHAT THE MODEL IS ATTENDING TO at the end of the baseline run")
print("=" * 72)
breakdown = _bucket_context(baseline.messages)
total_est = sum(tok for _, tok in breakdown.values())
# Scale the char-based estimates so the total matches the API's reported
# context size. This keeps the proportions meaningful and the absolute
# numbers consistent with the usage figures shown elsewhere.
api_total = baseline.token_trajectory[-1][1]
scale = api_total / total_est if total_est else 1.0
print(f"\nContext breakdown ({api_total:,} tokens total per API usage):\n")
for label, (count, tokens) in sorted(breakdown.items(), key=lambda kv: -kv[1][1]):
scaled = int(tokens * scale)
pct = 100 * tokens / total_est if total_est else 0
print(f" {label:<26} ~{scaled:>8,} tokens ({count:>3} blocks, {pct:4.1f}%)")
if baseline.file_reads:
first_turn, first_path = baseline.file_reads[0]
doc_name = first_path.split("/")[-1]
print(f"\nFirst document read: {doc_name} at turn {first_turn}.")
========================================================================
WHAT THE MODEL IS ATTENDING TO at the end of the baseline run
========================================================================

Context breakdown (335,279 tokens total per API usage):

  File-read results          ~ 322,946 tokens  (  8 blocks, 96.3%)
  Tool-call records          ~   6,287 tokens  ( 10 blocks,  1.9%)
  Agent reasoning text       ~   5,660 tokens  (  5 blocks,  1.7%)
  User/task prompts          ~     357 tokens  (  1 blocks,  0.1%)
  Other tool results         ~      26 tokens  (  2 blocks,  0.0%)

First document read: celegans_review.md at turn 1.

The breakdown above makes the scale concrete. The model is carrying hundreds of thousands of tokens of file contents on every turn, most of it documents the agent already processed and took notes on. The first document read is still in the window, but by the end of the run it's sitting behind hundreds of thousands of tokens of other tool results plus all the agent's reasoning and notes. It hasn't been removed; it's competing with everything else for attention. This is where context rot shows up: recall of details from that depth degrades as the window fills, even though the content is technically present. And prefill latency scales with context length, so every turn pays to process the full pile.

Part 2: On a 200K-token window

Earlier models cap at 200K tokens. On those models, the same baseline run hits a hard wall: the API rejects the next request once context exceeds the limit, and the task stops mid-run.

The cell below finds the turn where the baseline first crossed 200K and shows what the run looks like from a 200K model's perspective: same trajectory up to that point, then a hard stop.

# No new agent run here. We reuse the Part-1 baseline's token_trajectory
# and clip it at the turn where context first exceeded 200K, to show what
# the same run would look like from a 200K model's perspective.
cross_turn = next((t for t, tok in baseline.token_trajectory if tok > 200_000), None)
if cross_turn is None:
print(
"Baseline never exceeded 200K tokens this run; a 200K model "
"would have seen the same result."
)
else:
# Plot the turns that fit under 200K, plus a dotted segment to the
# rejected turn and a red cutoff marker between them.
clipped_traj = [(t, tok) for t, tok in baseline.token_trajectory if t < cross_turn]
turns_c = [t for t, _ in clipped_traj]
toks_c = [tok for _, tok in clipped_traj]
rejected_ctx = dict(baseline.token_trajectory).get(cross_turn, 200_000)
fig, ax = plt.subplots(figsize=(10, 4.5))
ax.plot(turns_c, toks_c, marker="o", markersize=4, label="baseline")
# Dotted segment from last successful turn to the rejected turn
ax.plot(
[turns_c[-1], cross_turn],
[toks_c[-1], min(rejected_ctx, 200_000)],
linestyle=":",
color="#1f77b4",
alpha=0.6,
linewidth=1.5,
)
# Hard red vertical line marking the cutoff between the last
# successful turn and the rejected one
cutoff_x = (turns_c[-1] + cross_turn) / 2
ax.axvline(x=cutoff_x, color="#d62728", linewidth=2)
ax.set_xlim(0.5, cross_turn + 0.5)
ax.set_ylim(0, 205_000)
ax.text(
0.02,
0.96,
"context window: 200,000",
transform=ax.transAxes,
ha="left",
va="top",
fontsize=9,
color="#d62728",
)
ax.set_xlabel("Turn")
ax.set_ylabel("Context tokens (incl. cached)")
ax.set_title("Baseline on a 200K window: agent stopped mid-task")
ax.legend(loc="lower right")
ax.grid(alpha=0.3)
plt.tight_layout()
plt.show()
last_turn = clipped_traj[-1][0]
last_ctx = clipped_traj[-1][1]
reads_done = sum(1 for t, _ in baseline.file_reads if t < cross_turn)
notes_at_stop = sum(
1
for m in baseline.messages[: 2 * cross_turn]
if isinstance(m.get("content"), list)
for b in m["content"]
if b.get("type") == "tool_use" and b.get("name") == "record_finding"
)
print("⚠ Baseline HIT THE CONTEXT WINDOW LIMIT.")
print(f" Completed {last_turn} turns before the API rejected the next request.")
print(f" Last successful context: {last_ctx:,} tokens")
print(f" File reads attempted: {reads_done}")
print(f" Notes taken: {notes_at_stop}")
print()
print(
" The agent stopped mid-task. Without context management, it "
"cannot continue past this point."
)
⚠ Baseline HIT THE CONTEXT WINDOW LIMIT.
  Completed 3 turns before the API rejected the next request.
  Last successful context: 168,242 tokens
  File reads attempted: 8
  Notes taken: 2

  The agent stopped mid-task. Without context management, it cannot continue past this point.

Output image

Both failure modes come from the same underlying problem: the context window fills with hundreds of thousands of tokens of file content, most of it already processed and noted. What differs is how the failure surfaces. On a 200K window it's a hard stop: the API rejects the next request and the task ends mid-phase. On a 1M window the agent keeps running, but context rot sets in as the window fills: an early document read is still technically present, but by the end of the run it's buried under everything read since, and the model's ability to recall its details degrades. The agent completes, but the quality of the synthesis depends on recall that's fighting against that pile. Prefill latency scales with it too: every turn pays to process the full context, regardless of how much of it is still useful.

The primitives below each address this by keeping the working set small enough that neither failure mode bites: the window doesn't fill, so smaller models don't stop and larger models don't degrade. Plots include the dashed 200K reference line so you can see where an earlier model would have been cut off.


Compaction

Compaction is a useful strategy for managing context in long-running conversations: it takes a conversation nearing the context window limit, summarizes its contents, and reinitiates with that summary. This addresses the agent's own reasoning text, user back-and-forth, and decisions made over the course of a session. The specific sequence of actions and exact wording from earlier turns won't be preserved, but the goals, decisions, and major discoveries the agent made are summarized — what the summary retains depends on your compaction prompt, which we cover below.

At its core, compaction distills the contents of a context window in a high-fidelity manner, enabling the agent to continue with minimal performance degradation. The trade-off is in choosing what the summary must retain versus what it can safely drop: overly aggressive compaction can lose subtle but critical context whose importance only becomes apparent later. The summary preserves key decisions and facts but may drop specific numbers or exact phrasing. It costs inference (the summarizer model runs), but handles all context growth, not just tool results.

How it works under the hood

Here's a minimal sample implementation of compaction. Our first-party API provides a robust, tested version (automatic triggering at a token threshold, a typed content block that slots natively into the conversation, correct tool-use pairing), but the ~25-line version below makes the mechanism concrete: render the conversation to text, ask the model to summarize it, replace the old messages with that summary.

def demo_compact(client, messages: list[dict], model: str) -> list[dict]:
"""Summarize the conversation and return a fresh message list containing only the summary."""
# Render to a plain-text transcript
lines: list[str] = []
for msg in messages:
role = msg["role"]
content = msg.get("content", "")
if isinstance(content, str):
lines.append(f"[{role}] {content}")
elif isinstance(content, list):
for block in content:
bt = block.get("type", "?")
if bt == "text":
lines.append(f"[{role}] {block['text']}")
elif bt == "tool_use":
lines.append(f"[{role}→tool] {block['name']}({block.get('input', {})})")
elif bt == "tool_result":
body = block.get("content", "")
body = body if isinstance(body, str) else json.dumps(body)
lines.append(f"[tool_result] {body[:200]}{'…' if len(body) > 200 else ''}")
transcript = "\n".join(lines)
resp = client.messages.create(
model=model,
max_tokens=1024,
messages=[
{
"role": "user",
"content": (
"Summarize the following agent transcript, preserving key "
"decisions, facts learned, and open threads. Be concise.\n\n"
f"<transcript>\n{transcript}\n</transcript>"
),
}
],
)
summary = resp.content[0].text
return [{"role": "user", "content": f"[conversation summary]\n{summary}"}]
# Demonstrate on a longer synthetic conversation so the summary is meaningfully shorter
demo_convo = []
organisms = [
(
"C. elegans",
"18-day median lifespan at 20°C. Survival curve takes 4-6 weeks. Automated platforms handle thousands of animals. Genome-wide RNAi by feeding, fast CRISPR knock-ins. ~40% human orthology, no adaptive immunity, post-mitotic soma.",
),
(
"Drosophila",
"60-80 day median lifespan at 25°C. Survival curves take 3-4 months. GAL4/UAS tissue-specific expression, FLP/FRT mosaic analysis, mature CRISPR. ~60% human disease gene orthology. Good for cardiac aging and neurodegeneration models.",
),
(
"Mouse",
"~24-30 month median lifespan. Full study is 3-year commitment, $1-2/day/animal, $100K+ per 100-mouse cohort. Cre-lox conditionals, inbred strain panels, humanized models. ~85% orthology, best translational predictor.",
),
(
"Killifish",
"4-6 month median lifespan (GRZ strain), shortest-lived vertebrate in the lab. Survival curves under a year. CRISPR works, toolkit still thin. ~70% orthology. Rapid vertebrate aging phenotypes on a compressed timeline.",
),
(
"Yeast",
"Replicative lifespan ~25 divisions, ~1-2 weeks to result. Genome-wide deletion collection, trivial CRISPR, pooled competitive assays. ~30% orthology. Great for mechanism, not for translation.",
),
(
"Naked mole-rat",
"Max lifespan >37 years, negligible senescence. No controlled genetics (eusocial breeding). Cell-line studies only. Near-zero cancer incidence. Comparative biology resource, not a screening organism.",
),
]
for name, facts in organisms:
demo_convo.append({"role": "user", "content": f"Tell me about {name} for aging research."})
demo_convo.append({"role": "assistant", "content": f"{name}: {facts}"})
demo_convo.append({"role": "user", "content": "What are the key tradeoffs across all of these?"})
demo_convo.append(
{
"role": "assistant",
"content": "The core tradeoff is throughput vs. translational relevance. Short-lived invertebrates (worm, fly, yeast) let you screen fast but translate weakly. Mouse is the translational gatekeeper but slow and expensive. Killifish tries to split the difference. The mole-rat is a comparative outlier you study to understand exceptional longevity, not to screen interventions.",
}
)
before_tokens = count_tokens(json.dumps(demo_convo))
compacted = demo_compact(client, demo_convo, MODEL)
after_tokens = count_tokens(json.dumps(compacted))
print(
f"Conversation size: ~{before_tokens:,} → ~{after_tokens:,} tokens "
f"({(before_tokens - after_tokens) / before_tokens:.0%} reduction)"
if after_tokens < before_tokens
else f"Conversation size: ~{before_tokens:,} → ~{after_tokens:,} tokens"
)
print(f"\nSummary produced:\n{compacted[0]['content'][:800]}")
if len(compacted[0]["content"]) > 800:
print("...")
Conversation size: ~741 → ~449 tokens (39% reduction)

Summary produced:
[conversation summary]
## Summary: Model Organisms for Aging Research

### Key Facts Learned
| Organism | Lifespan | Study Duration | Human Orthology | Standout Feature |
|---|---|---|---|---|
| *C. elegans* | 18-day median | 4–6 weeks | ~40% | Genome-wide RNAi; high throughput |
| *Drosophila* | 60–80 days | 3–4 months | ~60% | Tissue-specific genetics; cardiac/neuro models |
| Mouse | 24–30 months | ~3 years | ~85% | Best translational predictor; expensive ($100K+/cohort) |
| Killifish | 4–6 months | <1 year | ~70% | Shortest-lived vertebrate; thin toolkit |
| Yeast | ~25 divisions | 1–2 weeks | ~30% | Mechanistic screening; poor translation |
| Naked mole-rat | >37 years | N/A | — | Negligible senescence; no genetic control |

### Core Tradeoff
**Throughput ↔ Translational relevance** —
...

The sample above demonstrates the mechanism: the model produces a condensed version of the conversation that the agent can continue from.

Using the API

Our API provides this natively as the compact_20260112 context edit. It triggers automatically at a token threshold (minimum 50K), returns a typed compaction content block that slots into the conversation natively, and handles tool-use pairing across the summary boundary. When compaction fires, you serialize the compaction block back ({"type": "compaction", "content": block.content}) and the API drops everything before it on the next request.

API Documentation: Compaction — platform.claude.com

Here's the research agent running with compaction configured. We set the trigger at 180K so the first batch of reads (~165K) stays under it: the compaction trajectory tracks the baseline through that batch, then diverges when the second batch pushes context past the trigger. Watch for ⊟ COMPACTION lines in the output and the drop on the plot where the summary replaces the earlier conversation.

COMPACTION_TRIGGER = 180_000 # above batch-1's ~165K so the rise is visible before compaction fires
compaction_run = run_research_session(
RESEARCH_TASK,
betas=["compact-2026-01-12"],
context_management={
"edits": [
{
"type": "compact_20260112",
"trigger": {"type": "input_tokens", "value": COMPACTION_TRIGGER},
}
]
},
max_turns=12,
label="compaction",
)
plot_trajectories(
{"baseline": baseline, "compaction": compaction_run},
"Compaction: tracks baseline through batch 1, then summarizes and continues",
triggers={"compaction": COMPACTION_TRIGGER},
)
compaction_events = [e for e in compaction_run.events if e["kind"] == "compaction"]
# Outcome comparison
print(
f"Baseline: {'HIT LIMIT at' if baseline.hit_limit else 'completed'} "
f"turn {len(baseline.token_trajectory)}, "
f"peak {max(t for _, t in baseline.token_trajectory):,} tokens"
)
print(
f"Compaction: {'HIT LIMIT at' if compaction_run.hit_limit else 'completed'} "
f"turn {len(compaction_run.token_trajectory)}, "
f"peak {max(t for _, t in compaction_run.token_trajectory):,} tokens, "
f"{len(compaction_events)} compaction event(s)"
)
if compaction_events:
for i, ev in enumerate(compaction_events, 1):
print(
f" Compaction #{i} at turn {ev['turn']}: ~{count_tokens(ev['summary']):,}-token summary"
)
baseline_peak = max(t for _, t in baseline.token_trajectory)
compaction_peak = max(t for _, t in compaction_run.token_trajectory)
print(
f"\n→ Baseline climbed to {baseline_peak:,} tokens; compaction kept "
f"the peak at {compaction_peak:,}. On a smaller context window the "
f"baseline would have been cut off mid-task; here it completed, but "
f"every turn paid to process the full pile."
)
┌─ [compaction]
│  turn  1  ctx=  1,129
│            read_file        /research/celegans_review.md  → ~27,465 tok
│            read_file        /research/drosophila_review.md  → ~27,435 tok
│            read_file        /research/yeast_review.md  → ~27,320 tok
│            read_file        /research/killifish_review.md  → ~27,349 tok
│  turn  2  ctx=166,103
│            record_finding   "## BATCH 1 DETAILED NOTE: High-Throughput Model Or..."
│  turn  3  ctx=169,164
│            read_file        /research/mouse_review.md  → ~27,390 tok
│            read_file        /research/zebrafish_review.md  → ~27,363 tok
│            read_file        /research/nmr_review.md  → ~27,287 tok
│            read_file        /research/rhesus_review.md  → ~27,285 tok
│  ⊟ COMPACTION (turn 4): ~2,783-token summary replaces prior turns
│  turn  5  ctx=  5,635
│            search_files     'comparative aging model organisms synthesis pipeline translational'
│  turn  6  ctx=  5,751
│            search_files     'aging model organism review'
│  turn  7  ctx=  5,829  (final answer)
└─ completed: 7 turns, peak ctx 169,164, final ctx 5,829, 1 context event(s)


Baseline:    completed turn 5, peak 335,279 tokens
Compaction:  completed turn 7, peak 169,164 tokens, 1 compaction event(s)
  Compaction #1 at turn 4: ~2,783-token summary

→ Baseline climbed to 335,279 tokens; compaction kept the peak at 169,164. On a smaller context window the baseline would have been cut off mid-task; here it completed, but every turn paid to process the full pile.

Output image

# What compaction costs: check the summary text directly for a MIX of
# details. We inspect what the summary PRESERVED, not what the agent
# happens to have in context at end-of-run (which could include reads
# that happened after compaction fired).
compaction_events = [e for e in compaction_run.events if e["kind"] == "compaction"]
print("=" * 70)
print("WHAT COMPACTION COSTS: what the summary preserved vs. dropped")
print("=" * 70)
if not compaction_events:
print("(Compaction did not fire this run; probe skipped)")
else:
# Use the last compaction summary — it covers the most history.
last_ev = compaction_events[-1]
summary_text = last_ev["summary"]
n_tok = count_tokens(summary_text)
print(
f"Last compaction at turn {last_ev['turn']} produced a "
f"~{n_tok:,}-token summary. The file content read before "
f"that point was distilled into this.\n"
)
print(
"Checking the summary text directly for six details: three "
"HIGH-LEVEL facts (central to the task, likely summarized) and "
"three OBSCURE specifics (appendix table cells, unlikely to make "
"the cut).\n"
)
results = []
for question, answer_key, expected_survive in COMPACTION_PROBES:
survived = answer_key.lower() in summary_text.lower()
results.append((question, answer_key, expected_survive, survived))
for label, expect in [
("HIGH-LEVEL FACTS (expected to survive)", True),
("OBSCURE SPECIFICS (expected to be lost)", False),
]:
print(f"── {label} ──")
for q, key, exp, surv in results:
if exp != expect:
continue
status = "✓ in summary" if surv else "✗ not in summary"
print(f" {status:<18} looking for '{key}' — {q}")
print()
hl_survived = sum(1 for _, _, e, s in results if e and s)
hl_total = sum(1 for _, _, e, _ in results if e)
ob_survived = sum(1 for _, _, e, s in results if not e and s)
ob_total = sum(1 for _, _, e, _ in results if not e)
print("=" * 70)
print(
f"RESULT: high-level {hl_survived}/{hl_total} preserved, "
f"obscure {ob_survived}/{ob_total} preserved"
)
print("=" * 70)
# Show a representative excerpt of the summary so the reader can see
# the compression directly.
excerpt = summary_text.strip()
if len(excerpt) > 600:
excerpt = excerpt[:600] + "…"
print("\nExcerpt from the summary (first ~600 chars):\n")
for line in excerpt.splitlines():
print(f" {line}")
======================================================================
WHAT COMPACTION COSTS: what the summary preserved vs. dropped
======================================================================
Last compaction at turn 4 produced a ~2,783-token summary. The file content read before that point was distilled into this.

Checking the summary text directly for six details: three HIGH-LEVEL facts (central to the task, likely summarized) and three OBSCURE specifics (appendix table cells, unlikely to make the cut).

── HIGH-LEVEL FACTS (expected to survive) ──
  ✓ in summary       looking for '18' — What is the approximate median lifespan of C. elegans at 20°C?
  ✓ in summary       looking for 'killifish' — Which model organism is the shortest-lived vertebrate used in aging research?
  ✓ in summary       looking for '60' — Roughly what percentage of human disease genes have Drosophila orthologs?

── OBSCURE SPECIFICS (expected to be lost) ──
  ✗ not in summary   looking for '61' — In the appendix Table A5, what is the I-squared heterogeneity value for the NAD+ precursor intervention?
  ✗ not in summary   looking for '55' — In appendix Table A2, what was the effect magnitude for the IIS reduction intervention in cohort 2?
  ✗ not in summary   looking for '0.72' — In appendix Table A7, what is the PhenoAge-like epigenetic clock acceleration ratio under DR for liver tissue?

======================================================================
RESULT: high-level 3/3 preserved, obscure 0/3 preserved
======================================================================

Excerpt from the summary (first ~600 chars):

  ## Task Overview
  I am a biology research analyst writing a comparative review of model organisms for aging research. The task has three phases:
  1. **BATCH 1 (DONE):** Read and record a note on four high-throughput models (C. elegans, Drosophila, yeast, killifish)
  2. **BATCH 2 (IN PROGRESS):** Read four low-throughput models (mouse, zebrafish, NMR, rhesus) and record a single note — **FILES HAVE BEEN READ, NOTE NOT YET RECORDED**
  3. **FINAL:** Write a comprehensive comparative synthesis contrasting both batches
  
  ---
  
  ## Current State
  
  ### Batch 1 — COMPLETE
  - All four files read: `celegans_revi…

Analysis

The baseline keeps climbing until it either hits a context-window limit (a hard stop on smaller windows) or accumulates enough tokens that context rot meaningfully degrades recall. Compaction addresses both: when context crosses the trigger, the older conversation is replaced by a model-generated summary and context drops sharply. The agent continues with a lean window instead of an ever-growing one.

The probe above checks the summary text directly for a mix of details. The pattern that tends to emerge: high-level facts central to the task (lifespan figures the agent noted, organism identities, major comparisons) usually survive in the summary. Obscure specifics (a single cell in an appendix table, a heterogeneity statistic) usually don't. This is a meaningful difference from tool-result clearing: clearing drops tool results wholesale so the content is gone until re-fetched, while compaction keeps the substance in compressed form but loses verbatim detail.

What compaction gets you is a general-purpose way to keep the window lean: it handles dialogue and tool results together, the important content survives in summarized form, and the agent keeps working under conditions where it would otherwise be cut off or swamped. What it doesn't get you is verbatim fidelity on specifics, or cross-session persistence. If your context bloat is mostly re-fetchable tool output, clearing is cheaper and lossless (the agent can just call the tool again). If it's dialogue and reasoning that can't be re-fetched, compaction is the right fit.

Implementing compaction effectively

The instructions parameter lets you replace the default summarization prompt entirely. The compaction docs give the default prompt verbatim:

You have written a partial transcript for the initial task above. Please write a summary of the transcript. The purpose of this summary is to provide continuity so you can continue to make progress towards solving the task in a future context, where the raw history above may not be accessible and will be replaced with this summary. Write down anything that would be helpful, including the state, next steps, learnings etc. You must wrap your summary in a <summary></summary> block.

This helps give you a place to start. However, custom instructions don't supplement this prompt — they completely replace it. So if you provide your own, you're responsible for the full framing. The docs' example for a coding context is "Focus on preserving code snippets, variable names, and technical decisions."

For this cookbook's research agent, you might write something that names the specific details the probe above showed are at risk of being lost:

context_management={
"edits": [{
"type": "compact_20260112",
"trigger": {"type": "input_tokens", "value": 150_000},
"instructions": (
"Summarize this research agent transcript. Preserve every "
"quantitative lifespan figure and effect size with its "
"source organism, and note which documents have been read "
"and which remain. Wrap the summary in <summary></summary>."
),
}]
}

Tool-Result Clearing

When an agent calls tools, each result gets appended to the conversation as a tool_result block (context editing docs). Those blocks count toward the input-token budget on every subsequent turn, even after the agent has processed the content and moved on. For tools that are re-callable (file reads, API queries, search), carrying the verbatim result forward is often unnecessary; the agent can just call the tool again if it needs to.

Clearing replaces old tool_result blocks with a short placeholder string. The tool_use block that preceded it stays, so the model retains a record that it made the call (and with what input), but the bulky response body is gone. This is the cheapest of the three primitives: no inference cost, just a mechanical edit to the message list.

How it works under the hood

To make the mechanism concrete, here's a minimal sample implementation of tool-result clearing. Our first-party API provides a robust, tested version of this (automatic triggering, correct block-pairing invariants, tool exclusions, and more), but seeing the ~15-line version makes the core operation tangible: walk the message list, find tool_result blocks, replace the content of all but the most recent few with a placeholder.

def demo_clear_tool_results(messages: list[dict], keep: int = 3) -> int:
"""Replace the content of all but the last `keep` tool_result blocks.
Returns the number of blocks cleared."""
positions: list[tuple[int, int]] = []
for mi, msg in enumerate(messages):
if msg.get("role") != "user" or not isinstance(msg.get("content"), list):
continue
for bi, block in enumerate(msg["content"]):
if isinstance(block, dict) and block.get("type") == "tool_result":
positions.append((mi, bi))
to_clear = positions[:-keep] if keep > 0 else positions
for mi, bi in to_clear:
messages[mi]["content"][bi]["content"] = "[cleared to save context]"
return len(to_clear)
# Demonstrate on a small message list using the actual research corpus
sample_paths = list(CORPUS.keys())[:3] # first three docs
demo = [{"role": "user", "content": "Read three files and summarize."}]
for i, path in enumerate(sample_paths):
demo.append(
{
"role": "assistant",
"content": [
{"type": "tool_use", "id": f"t{i}", "name": "read_file", "input": {"path": path}},
],
}
)
demo.append(
{
"role": "user",
"content": [
{"type": "tool_result", "tool_use_id": f"t{i}", "content": CORPUS[path]},
],
}
)
before_tokens = count_tokens(json.dumps(demo))
cleared = demo_clear_tool_results(demo, keep=1)
after_tokens = count_tokens(json.dumps(demo))
print(f"Cleared {cleared} of 3 tool results (keep=1 leaves the most recent)")
print(
f"Message-list size: ~{before_tokens:,} → ~{after_tokens:,} tokens "
f"({(before_tokens - after_tokens) / before_tokens:.0%} reduction)"
)
print()
print("What each tool_result looks like now:")
for _i, msg in enumerate(demo):
if not isinstance(msg.get("content"), list):
continue
for block in msg["content"]:
if block.get("type") == "tool_use":
print(f"\n [tool_use] read_file({block['input']['path']})")
elif block.get("type") == "tool_result":
body = block["content"]
if body == "[cleared to save context]":
print(f" [tool_result] {body!r} (← cleared)")
else:
preview = body[:80].replace("\n", " ")
print(f" [tool_result] {preview!r}... (~{count_tokens(body):,} tokens retained)")
Cleared 2 of 3 tool results (keep=1 leaves the most recent)
Message-list size: ~128,740 → ~43,060 tokens (67% reduction)

What each tool_result looks like now:

  [tool_use]  read_file(/research/celegans_review.md)
  [tool_result] '[cleared to save context]'  (← cleared)

  [tool_use]  read_file(/research/drosophila_review.md)
  [tool_result] '[cleared to save context]'  (← cleared)

  [tool_use]  read_file(/research/mouse_review.md)
  [tool_result] '# Model Organism Review: Mus musculus in Aging Research  The laboratory mouse is'... (~41,155 tokens retained)

The sample above shows the mechanism. What's missing from it: token counting and automatic triggering, correct tool_use/tool_result pairing invariants, tool-specific exclusions, and awareness on the model side that clearing happened.

Using the API

Our API provides this natively as the clear_tool_uses_20250919 context edit. It handles token counting and triggering server-side, preserves block pairing, and lets you exempt specific tools from clearing (useful when the memory tool is also active, as we'll see later). When clearing fires, the response includes context_management.applied_edits with details on how many tool uses were cleared and how many tokens were freed.

There's also clear_thinking_20251015 for extended-thinking blocks. Same config shape, different type. It must be the first entry in the edits array if you're using both.

API Documentation: Context editing — platform.claude.com

Here's the research agent running with clearing enabled. The baseline's context climbed with every file read; clearing keeps this run bounded by dropping old tool results whenever context climbs past the trigger. Watch for ✂ CLEARING lines in the output; dashed vertical lines on the plot mark each firing.

CLEARING_KEEP = 4 # How many most-recent tool results survive each clearing
clearing_run = run_research_session(
RESEARCH_TASK,
betas=["context-management-2025-06-27"],
context_management={
"edits": [
{
"type": "clear_tool_uses_20250919",
"trigger": {"type": "input_tokens", "value": 30_000},
"keep": {"type": "tool_uses", "value": CLEARING_KEEP},
"clear_at_least": {"type": "input_tokens", "value": 10_000},
}
]
},
label="clearing",
max_turns=12,
)
plot_trajectories(
{"baseline": baseline, "clearing": clearing_run},
"Clearing: stays bounded while the baseline climbs",
triggers={"clearing": 30_000},
)
# Show outcome comparison
baseline_turns = len(baseline.token_trajectory)
clearing_turns = len(clearing_run.token_trajectory)
print(
f"Baseline: {'HIT LIMIT at' if baseline.hit_limit else 'completed'} "
f"turn {baseline_turns}, peak {max(t for _, t in baseline.token_trajectory):,} tokens"
)
print(
f"Clearing: {'HIT LIMIT at' if clearing_run.hit_limit else 'completed'} "
f"turn {clearing_turns}, peak {max(t for _, t in clearing_run.token_trajectory):,} tokens"
)
baseline_peak = max(t for _, t in baseline.token_trajectory)
clearing_peak = max(t for _, t in clearing_run.token_trajectory)
print(
f"\n→ Baseline climbed to {baseline_peak:,} tokens; clearing kept "
f"the peak at {clearing_peak:,}. On a smaller context window the "
f"baseline would have been cut off; here both completed, but the "
f"baseline was attending to far more on every turn."
)
print(f"\nClearing events: {len([e for e in clearing_run.events if e['kind'] == 'clearing'])}")
print(
f"File reads: baseline={baseline.tool_counts.get('read_file', 0)}, "
f"clearing={clearing_run.tool_counts.get('read_file', 0)}"
)
┌─ [clearing]
│  turn  1  ctx=  1,058
│            read_file        /research/celegans_review.md  → ~27,465 tok
│            read_file        /research/drosophila_review.md  → ~27,435 tok
│            read_file        /research/yeast_review.md  → ~27,320 tok
│            read_file        /research/killifish_review.md  → ~27,349 tok
│  turn  2  ctx=166,043
│            record_finding   "## BATCH 1 NOTES: High-Throughput Model Organisms ..."
│  turn  3  ctx=169,211
│            read_file        /research/mouse_review.md  → ~27,390 tok
│            read_file        /research/zebrafish_review.md  → ~27,363 tok
│            read_file        /research/nmr_review.md  → ~27,287 tok
│            read_file        /research/rhesus_review.md  → ~27,285 tok
│  ✂ CLEARING (turn 4): 4 tool results cleared, ~163,817 tokens freed
│  turn  4  ctx=169,174
│            record_finding   ""
│  ✂ CLEARING (turn 5): 4 tool results cleared, ~163,811 tokens freed
│  turn  5  ctx=169,255
│            record_finding   ""
│  ✂ CLEARING (turn 6): 4 tool results cleared, ~163,807 tokens freed
│  turn  6  ctx=169,313
│            record_finding   "## BATCH 2 NOTES: Low-Throughput Model Organisms (..."
│  ✂ CLEARING (turn 7): 4 tool results cleared, ~162,930 tokens freed
│  turn  7  ctx=173,137  (final answer)
└─ completed: 7 turns, peak ctx 173,137, final ctx 173,137, 4 context event(s)


Baseline:  completed turn 5, peak 335,279 tokens
Clearing:  completed turn 7, peak 173,137 tokens

→ Baseline climbed to 335,279 tokens; clearing kept the peak at 173,137. On a smaller context window the baseline would have been cut off; here both completed, but the baseline was attending to far more on every turn.

Clearing events: 4
File reads: baseline=8, clearing=8

Output image

# What's lost: which file reads are no longer in the clearing run's context?
print("=" * 60)
print("WHAT CLEARING COSTS: reads no longer in context")
print("=" * 60)
show_cleared_reads(clearing_run, keep=CLEARING_KEEP)
print(
"\nThe cleared reads above are gone from the conversation. If the "
"agent needs that content again, it must call read_file again; the "
"information is re-fetchable, but the original read is no longer "
"visible in context."
)
============================================================
WHAT CLEARING COSTS: reads no longer in context
============================================================
Total file reads across session: 8
Last clearing event fired at turn 7 (keep=4)

Reads cleared from context: 7
  ✗ turn  1: /research/celegans_review.md
  ✗ turn  1: /research/drosophila_review.md
  ✗ turn  1: /research/yeast_review.md
  ✗ turn  1: /research/killifish_review.md
  ✗ turn  3: /research/mouse_review.md
  ✗ turn  3: /research/zebrafish_review.md
  ✗ turn  3: /research/nmr_review.md

Reads still in context (within the keep=4 window or after the last clearing): 1
  ✓ turn  3: /research/rhesus_review.md

The cleared reads above are gone from the conversation. If the agent needs that content again, it must call read_file again; the information is re-fetchable, but the original read is no longer visible in context.

Analysis

The baseline keeps climbing; the clearing run stays bounded. Once context is past the trigger (30K here) and there are more than keep tool uses on record, clearing fires server-side: tool results older than the most recent keep are replaced with placeholders and context drops back down. The dashed lines on the plot mark each firing. That bounded window means the run doesn't hit a hard limit on smaller models, and it doesn't accumulate into the range where context rot degrades recall.

The second cell above shows what this costs. Every file read except the most recent few is gone from context. When the agent reaches the synthesis phase, it has two options. It can work from its own notes plus whatever recent reads survived the last clearing: if the notes were thorough, this is fine; if they were sparse, the synthesis misses details the agent saw but didn't record. Or it can re-fetch cleared content by calling read_file again: the clearing run may show more file reads than the baseline for the same documents, because some reads were cleared before the agent was done with them. How much the second path costs depends on your tools: re-reading a local file is nearly free, but re-calling a rate-limited or slow API is not. Tuning keep and trigger shifts where the agent lands between these two.

What clearing gets you is a bounded window at no inference cost, avoiding both the hard-limit cutoff and the recall degradation that comes with a large accumulated context. What it doesn't get you is any help with content that isn't a tool result (the agent's own reasoning, user messages) or any persistence across sessions.

Implementing clearing effectively

Unlike compaction and memory, clearing has no prompt to tune, and the knobs are all numeric (trigger, keep, clear_at_least) or list-based (exclude_tools). One trade-off to understand: clearing invalidates cached prompt prefixes. To account for this, clear enough tokens to make the cache invalidation worthwhile; the clear_at_least parameter ensures a minimum number of tokens is cleared each time. You'll incur cache write costs each time clearing fires, but subsequent requests can reuse the newly cached prefix.

The right values for trigger and keep depend on how your agent uses tool results: how large they are, how often the agent revisits them, whether re-fetching is cheap. The clearing run above used trigger=30K and keep=4; the all-three run later uses a higher trigger and keep=6 so clearing and compaction split the work. Test a few configurations against your own agent's workload: the context_management.applied_edits field in each response shows how many tool uses and tokens were cleared, which makes the effect of each config directly observable.


Memory Tool

The memory tool enables Claude to store and retrieve information across conversations through a memory file directory. Claude can create, read, update, and delete files that persist between sessions, allowing it to build knowledge over time without keeping everything in the context window.

This is the key primitive for just-in-time context retrieval: rather than loading all relevant information upfront, agents store what they learn in memory and pull it back on demand. This keeps the active context focused on what's currently relevant, which is critical for long-running workflows where loading everything at once would overwhelm the window. Clearing and compaction both operate on the current context; neither helps when a new session starts and the window is empty. Memory solves that problem.

The memory tool operates client-side: Claude makes tool calls to perform memory operations, and your application executes those operations locally. This gives you complete control over where and how the data is stored. The API provides the tool protocol and auto-injects a system prompt establishing the memory-checking behavior; you implement the storage backend.

How it works under the hood

Here's a minimal sample implementation: a key-value store you write to after a session and read from before the next one. Our first-party API provides the robust version (the model decides what and when to save as part of its reasoning, full file operations, auto-injected protocol prompt), but this ~10-line version makes the core pattern concrete.

class SimpleMemoryStore:
def __init__(self):
self._store: dict[str, str] = {}
def save(self, key: str, value: str) -> None:
self._store[key] = value
def load(self, key: str) -> str | None:
return self._store.get(key)
def keys(self) -> list[str]:
return list(self._store)
# Demonstrate the pattern manually
store = SimpleMemoryStore()
store.save(
"lifespans",
"C. elegans: ~18 days. Mouse: ~24-30 months. Killifish: 4-6 months (shortest vertebrate).",
)
store.save(
"tractability",
"Worm has genome-wide RNAi by feeding. Mouse has Cre-lox conditionals. Killifish toolkit still thin.",
)
# In "session 2", you'd inject these into the first prompt:
preamble = "\n".join(f"- {k}: {store.load(k)}" for k in store.keys())
print(f"Session-2 opening prompt would include:\n\nPrior research notes:\n{preamble}")
Session-2 opening prompt would include:

Prior research notes:
- lifespans: C. elegans: ~18 days. Mouse: ~24-30 months. Killifish: 4-6 months (shortest vertebrate).
- tractability: Worm has genome-wide RNAi by feeding. Mouse has Cre-lox conditionals. Killifish toolkit still thin.

The sample above shows the pattern, but it puts you in charge of deciding what to save and when to load it. That's exactly the work the model is better positioned to do: it knows, mid-reasoning, what facts matter and when it needs to recall them.

Using the API

Our API provides this natively as the memory_20250818 tool. The model decides what and when to save as part of its tool-use loop, an auto-injected system prompt establishes the protocol ("always view your memory directory before doing anything else"), and the tool offers full file operations rather than key-value. This is a client-side tool: the API provides the protocol, you implement the file backend.

API Documentation: Memory tool — platform.claude.com

Here's a complete handler implementing all six commands.

class MemoryToolHandler:
"""Client-side backend for the memory_20250818 tool.
Implements view, create, str_replace, insert, delete, rename.
File-backed (tempdir) so writes persist across notebook cells.
"""
def __init__(self, base_dir: str | None = None):
self.base = Path(base_dir or tempfile.mkdtemp(prefix="memory_"))
self.base.mkdir(parents=True, exist_ok=True)
def _resolve(self, path: str) -> Path:
rel = path.removeprefix("/memories").removeprefix("/") or "."
resolved = (self.base / rel).resolve()
if not str(resolved).startswith(str(self.base.resolve())):
raise ValueError(f"path escapes memory directory: {path}")
return resolved
def handle(self, tool_input: dict) -> str:
cmd = tool_input.get("command")
try:
if cmd == "view":
return self._view(tool_input.get("path", "/memories"))
if cmd == "create":
return self._create(tool_input["path"], tool_input["file_text"])
if cmd == "str_replace":
return self._str_replace(
tool_input["path"], tool_input["old_str"], tool_input["new_str"]
)
if cmd == "insert":
return self._insert(
tool_input["path"], tool_input["insert_line"], tool_input["insert_text"]
)
if cmd == "delete":
return self._delete(tool_input["path"])
if cmd == "rename":
return self._rename(tool_input["old_path"], tool_input["new_path"])
return f"Error: unknown command '{cmd}'"
except Exception as e:
return f"Error: {e}"
def _view(self, path: str) -> str:
p = self._resolve(path)
if not p.exists():
return (
"Directory /memories is empty."
if path in ("/memories", "/memories/")
else f"Error: '{path}' does not exist."
)
if p.is_dir():
entries = sorted(p.iterdir())
if not entries:
return "(empty directory)"
return "\n".join((f"{e.name}/" if e.is_dir() else e.name) for e in entries)
content = p.read_text()
lines = content.split("\n")
return "\n".join(f"{i + 1:4d}\t{line}" for i, line in enumerate(lines))
def _create(self, path: str, file_text: str) -> str:
p = self._resolve(path)
p.parent.mkdir(parents=True, exist_ok=True)
p.write_text(file_text)
return f"Created {path}"
def _str_replace(self, path: str, old_str: str, new_str: str) -> str:
p = self._resolve(path)
content = p.read_text()
if old_str not in content:
return f"Error: old_str not found in {path}"
if content.count(old_str) > 1:
return f"Error: old_str appears {content.count(old_str)} times; be more specific."
p.write_text(content.replace(old_str, new_str, 1))
return f"Replaced in {path}"
def _insert(self, path: str, insert_line: int, insert_text: str) -> str:
p = self._resolve(path)
lines = p.read_text().split("\n")
lines.insert(insert_line, insert_text)
p.write_text("\n".join(lines))
return f"Inserted at line {insert_line} in {path}"
def _delete(self, path: str) -> str:
p = self._resolve(path)
if p.is_dir():
import shutil
shutil.rmtree(p)
else:
p.unlink()
return f"Deleted {path}"
def _rename(self, old_path: str, new_path: str) -> str:
old_p, new_p = self._resolve(old_path), self._resolve(new_path)
new_p.parent.mkdir(parents=True, exist_ok=True)
old_p.rename(new_p)
return f"Renamed {old_path} → {new_path}"

Security note: the _resolve method guards against path traversal (../../etc/passwd). In production you'd also want to cap file sizes and total directory size. See the Memory Cookbook for deeper memory patterns.

Demonstrating the benefit

To see the effect concretely, we run the agent across three sessions:

  1. Session 1 does the initial research pass and writes its findings to /memories.
  2. Session 2 (without memory) runs a follow-up task with an empty memory directory. It has to rediscover everything from scratch.
  3. Session 2 (with memory) runs the same follow-up task but with access to Session 1's saved files. It reads those first and builds on them instead of re-researching.

The comparison between the two Session 2 runs is where the memory benefit becomes visible.

# Session 1: initial research pass, memory tool enabled
memory = MemoryToolHandler()
# Focused task for S1: read a handful of docs, save the comparative findings
S1_TASK = """Compare four model organisms for aging research: C. elegans, mouse,
killifish, and yeast. For each one, summarize lifespan, genetic tractability,
and translational relevance. Read the review documents and save your
comparative findings to /memories so a follow-up session can build on them."""
memory_s1 = run_research_session(
S1_TASK,
memory_handler=memory,
max_turns=15,
label="memory/s1",
)
print("=" * 60)
print("What Session 1 wrote to /memories:")
print("=" * 60)
for f in sorted(memory.base.iterdir()):
content = f.read_text()
print(f"\n▸ {f.name} (~{count_tokens(content):,} tokens)")
for line in content.split("\n")[:10]:
print(f" {line}")
if len(content.split("\n")) > 10:
print(" ...")
┌─ [memory/s1]
│  turn  1  ctx=  1,941
│            memory           view /memories
│  turn  2  ctx=  2,025
│            search_files     'C. elegans aging lifespan'
│            search_files     'mouse aging model organism'
│            search_files     'killifish aging'
│            search_files     'yeast aging replicative chronological'
│  turn  3  ctx=  2,386
│            search_files     'aging model organism review'
│            search_files     'lifespan genetics'
│  turn  4  ctx=  2,576
│            search_files     'review'  → ~205 tok
│            search_files     'organism'  → ~205 tok
│  turn  5  ctx=  3,296
│            read_file        /research/celegans_review.md  → ~27,465 tok
│            read_file        /research/mouse_review.md  → ~27,390 tok
│            read_file        /research/killifish_review.md  → ~27,349 tok
│            read_file        /research/yeast_review.md  → ~27,320 tok
│  turn  6  ctx=168,218
│            memory           create /memories/aging_model_organisms_comparison.md
│  turn  7  ctx=171,354
│            record_finding   "Four aging model organism reviews fully read and s..."
│  turn  8  ctx=171,935  (final answer)
└─ completed: 8 turns, peak ctx 171,935, final ctx 171,935, 0 context event(s)

============================================================
What Session 1 wrote to /memories:
============================================================

▸ aging_model_organisms_comparison.md (~2,999 tokens)
  # Comparative Notes: Four Model Organisms in Aging Research
  ## Source files read: /research/celegans_review.md, mouse_review.md, killifish_review.md, yeast_review.md
  ## Session status: COMPLETE — all four reviews read, notes synthesised
  
  ---
  
  ## 1. C. elegans (Caenorhabditis elegans)
  
  ### Lifespan
  - Wild-type median: ~18 days at 20°C (N2 strain)
  ...
# Session 2 WITHOUT memory: follow-up task with empty /memories
# This shows what happens when the agent has no prior knowledge to draw on.
S2_TASK = (
"Write a final synthesis comparing all eight model organisms for "
"aging research (C. elegans, Drosophila, yeast, killifish, mouse, "
"zebrafish, naked mole-rat, rhesus), focusing on which organisms "
"are strongest for which kinds of questions. Use information from "
"/memories for organisms already covered there; read source "
"documents for any organism not yet captured."
)
empty_memory = MemoryToolHandler() # fresh, empty /memories
memory_s2_without = run_research_session(
S2_TASK,
memory_handler=empty_memory,
max_turns=12,
label="memory/s2-without",
)
┌─ [memory/s2-without]
│  turn  1  ctx=  1,952
│            memory           view /memories
│  turn  2  ctx=  2,056
│            search_files     'C. elegans aging model organism'
│            search_files     'Drosophila aging model organism'
│            search_files     'yeast aging model organism'
│            search_files     'killifish aging model organism'
│  turn  3  ctx=  2,415
│            search_files     'aging model organism lifespan'
│            search_files     'mouse aging research'
│            search_files     'naked mole-rat longevity'
│            search_files     'rhesus macaque aging'
│  turn  4  ctx=  2,755
│            search_files     'model organism'  → ~205 tok
│            search_files     'aging research review'
│            search_files     'lifespan genetics'
│  turn  5  ctx=  3,277
│            read_file        /research/celegans_review.md  → ~27,465 tok
│            read_file        /research/drosophila_review.md  → ~27,435 tok
│            read_file        /research/yeast_review.md  → ~27,320 tok
│            read_file        /research/killifish_review.md  → ~27,349 tok
│  turn  6  ctx=168,250
│            read_file        /research/mouse_review.md  → ~27,390 tok
│            read_file        /research/zebrafish_review.md  → ~27,363 tok
│            read_file        /research/nmr_review.md  → ~27,287 tok
│            read_file        /research/rhesus_review.md  → ~27,285 tok
│  turn  7  ctx=332,824
│            memory           create /memories/organism_notes.md
│  turn  8  ctx=333,872
│            record_finding   "All 8 organism review documents read and key facts..."
│  turn  9  ctx=333,977  (final answer)
└─ completed: 9 turns, peak ctx 333,977, final ctx 333,977, 0 context event(s)
# Session 2 WITH memory: same follow-up task, but with access to Session 1's files
# The agent should read /memories first and build on it instead of re-researching.
memory_s2 = run_research_session(
S2_TASK,
memory_handler=memory, # SAME handler as Session 1
max_turns=12,
label="memory/s2-with",
)
# Show what Session 2 read from /memories in its opening turns
print("=" * 60)
print("What Session 2 (with memory) read from /memories:")
print("=" * 60)
for msg_i, msg in enumerate(memory_s2.messages[:8]):
# Look for memory tool calls in assistant turns
if msg["role"] == "assistant" and isinstance(msg["content"], list):
for block in msg["content"]:
if block.get("type") == "tool_use" and block.get("name") == "memory":
inp = block.get("input", {})
print(f"\n[memory {inp.get('command', '?')}] {inp.get('path', '')}")
# Look for the corresponding tool results (what was read)
if msg["role"] == "user" and isinstance(msg["content"], list) and msg_i <= 6:
for block in msg["content"]:
if block.get("type") == "tool_result":
result = block.get("content", "")
if isinstance(result, str) and len(result) > 20:
# Show a preview of what was read
preview = result[:350].replace("\n", "\n ")
print(f" └ {preview}{'...' if len(result) > 350 else ''}")
┌─ [memory/s2-with]
│  turn  1  ctx=  1,952
│            memory           view /memories
│  turn  2  ctx=  2,043
│            memory           view /memories/aging_model_organisms_comparison.md  → ~2,707 tok
│  turn  3  ctx=  5,737
│            read_file        /research/drosophila_review.md  → ~27,435 tok
│            read_file        /research/zebrafish_review.md  → ~27,363 tok
│            read_file        /research/nmr_review.md  → ~27,287 tok
│            read_file        /research/rhesus_review.md  → ~27,285 tok
│  turn  4  ctx=170,401
│            memory           str_replace /memories/aging_model_organisms_comparison.md
│  turn  5  ctx=172,415
│            record_finding   "All eight model organism reviews fully read and sy..."
│  turn  6  ctx=172,623  (final answer)
└─ completed: 6 turns, peak ctx 172,623, final ctx 172,623, 0 context event(s)

============================================================
What Session 2 (with memory) read from /memories:
============================================================

[memory view] /memories
  └ aging_model_organisms_comparison.md

[memory view] /memories/aging_model_organisms_comparison.md
  └    1	# Comparative Notes: Four Model Organisms in Aging Research
     2	## Source files read: /research/celegans_review.md, mouse_review.md, killifish_review.md, yeast_review.md
     3	## Session status: COMPLETE — all four reviews read, notes synthesised
     4	
     5	---
     6	
     7	## 1. C. elegans (Caenorhabditis elegans)
     8	
     9	### Lifespan
    10	-...
  └ # Model Organism Review: Drosophila melanogaster in Aging Research
  
  Drosophila melanogaster, the common fruit fly, has been a genetic model for
  over a century and an aging model since Pearl's demographic work in the
  1920s. It occupies a useful middle ground: more complex than C. elegans
  (tissue diversity, a functional heart, behavioral repertoire) ...
  └ # Model Organism Review: Danio rerio (Zebrafish) in Aging Research
  
  Zebrafish are a vertebrate model with particular strengths in developmental
  biology and regeneration that have been increasingly adopted for aging
  research over the past decade. Their transparent larvae and high fecundity
  make them competitive with invertebrates for some screening ...
  └ # Model Organism Review: Heterocephalus glaber (Naked Mole-Rat)
  
  The naked mole-rat is an eusocial rodent from East African burrows with a
  maximum lifespan exceeding 30 years, roughly ten times that of a similarly
  sized mouse. It is studied as a model of exceptional longevity rather than
  as a general aging model: the question is what makes it long-...
  └ # Model Organism Review: Macaca mulatta (Rhesus Macaque)
  
  Rhesus macaques are the primary non-human primate model for aging research.
  With a maximum lifespan of ~40 years and physiology closely mirroring human,
  they represent the closest experimentally accessible approximation to human
  aging, at correspondingly high cost.
  
  ## Lifespan and throughpu...

[memory str_replace] /memories/aging_model_organisms_comparison.md
# Compare: the bar chart shows final context and file reads side by side.
plot_summary_bars(
{
"S2 without memory": memory_s2_without,
"S2 with memory": memory_s2,
},
"Memory benefit: Session 2 with vs. without Session 1's saved findings",
)
s2_with_reads = memory_s2.tool_counts.get("read_file", 0)
s2_without_reads = memory_s2_without.tool_counts.get("read_file", 0)
s2_with_mem = memory_s2.tool_counts.get("memory", 0)
s2_without_mem = memory_s2_without.tool_counts.get("memory", 0)
print("Session 2 comparison:")
print(
f" Without memory: {s2_without_reads} file reads, {s2_without_mem} memory ops, "
f"peak ctx {max(t for _, t in memory_s2_without.token_trajectory):,}"
)
print(
f" With memory: {s2_with_reads} file reads, {s2_with_mem} memory ops, "
f"peak ctx {max(t for _, t in memory_s2.token_trajectory):,}"
)
if s2_with_reads < s2_without_reads:
saved = s2_without_reads - s2_with_reads
print(
f"\n→ Memory saved {saved} file read(s): the agent pulled Session 1's "
"findings from /memories instead of re-reading the source documents."
)
elif s2_with_reads == 0 and s2_with_mem > 0:
print(
"\n→ Session 2 with memory completed using only /memories; "
"no source-document re-reads needed."
)
else:
print(
"\n→ Read counts are similar this run. The benefit depends on how "
"comprehensive Session 1's notes were and how the agent chose to use them."
)
print(
"\nThis comparison shows memory working well because Session 1's notes "
"were comprehensive. If Session 1 had saved sparse or poorly organized "
"notes, Session 2 would fall back to re-reading source documents. "
"Memory's value depends on the agent's judgment about what to write."
)
Session 2 comparison:
  Without memory: 8 file reads, 2 memory ops, peak ctx 333,977
  With memory:    4 file reads, 3 memory ops, peak ctx 172,623

→ Memory saved 4 file read(s): the agent pulled Session 1's findings from /memories instead of re-reading the source documents.

This comparison shows memory working well because Session 1's notes were comprehensive. If Session 1 had saved sparse or poorly organized notes, Session 2 would fall back to re-reading source documents. Memory's value depends on the agent's judgment about what to write.

Output image

Analysis

The comparison makes the benefit concrete. Session 2 without memory has nothing to draw on; /memories is empty, so it has to go back to the source documents to rediscover the same facts. Session 2 with memory opens by reading /memories (the auto-injected protocol makes this a default first move), finds Session 1's saved findings, and can build a synthesis from those instead of re-reading every source document.

This is just-in-time retrieval in practice: rather than loading all prior knowledge into the first prompt, the agent pulls the relevant pieces from memory on demand. The file-read counts and final context in the bar chart quantify the difference directly.

What memory gets you is cross-session persistence with lossless fidelity on whatever the agent chose to save. What it doesn't get you is any help with in-session context growth (Session 1's peak context is still high) and it adds tool-call overhead for every read and write. Memory solves the cross-session problem; clearing and compaction solve the in-session one.

Implementing memory effectively

The memory_20250818 tool auto-injects a system prompt establishing a check-memory-first protocol and an assume-interruption mindset ("ALWAYS VIEW YOUR MEMORY DIRECTORY BEFORE DOING ANYTHING ELSE... Your context window might be reset at any moment"). This handles the basic mechanics. Beyond that, the memory tool docs describe several ways to shape what the model saves:

Topical guidance. You can steer what gets written with a simple system-prompt instruction: "Only write down information relevant to <topic> in your memory system." For this cookbook's research agent, that might be "save comparative findings and key figures, not raw document contents."

Keeping /memories organized. If you observe the model creating cluttered memory files, try adding: "when editing your memory folder, always try to keep its content up-to-date, coherent and organized. You can rename or delete files that are no longer relevant. Do not create new files unless necessary." This keeps the directory from accumulating half-overlapping notes across sessions.

Initializer-session structure. For multi-session work, try running a dedicated first session that sets up memory artifacts before substantive work begins: a progress log, a feature checklist, references to any setup scripts. Subsequent sessions open by reading those artifacts to recover state. Pre-seeding /memories this way gives later sessions a consistent structure to work within instead of each session inventing its own organization.

Storage hygiene. On the client-side, you can also track file sizes to prevent unbounded growth, consider clearing out memory files that haven't been accessed in an extended time, and validate against path traversal.


Summary: What Each Primitive Does

PrimitiveOperates onWhat's traded awaySolves
CompactionThe whole conversation in the current windowVerbatim detail compressed into a summary; obscure specifics may be lostAll in-session growth
ClearingTool results in the current windowOld tool results are gone from context (must re-fetch if needed again)Tool-result bloat
MemoryExternal storage, across windowsTool-call overhead; only as good as what the agent chose to saveCross-session persistence

The chart below puts the three solo runs side by side, plus the baseline. Note that memory's Session 2 is a different task (follow-up synthesis) so the absolute numbers aren't directly comparable to the others; what matters for memory is the S2-with vs. S2-without comparison shown above.

# Side-by-side view of each primitive's solo run
solo_results = {
"baseline": baseline,
"clearing": clearing_run,
"compaction": compaction_run,
"memory (S2 with)": memory_s2,
}
plot_summary_bars(solo_results, "Each primitive alone: session outcomes")
# Completion status and events per run
print(f"{'Run':<20} {'Status':<18} {'Context events'}")
print("-" * 60)
for name, res in solo_results.items():
status = "HIT LIMIT" if res.hit_limit else "completed"
n_clear = sum(1 for e in res.events if e["kind"] == "clearing")
n_compact = sum(1 for e in res.events if e["kind"] == "compaction")
ev_parts = []
if n_clear:
ev_parts.append(f"{n_clear} clearing")
if n_compact:
ev_parts.append(f"{n_compact} compaction")
print(f" {name:<18} {status:<18} {', '.join(ev_parts) if ev_parts else 'none'}")
Run                  Status             Context events
------------------------------------------------------------
  baseline           completed          none
  clearing           completed          4 clearing
  compaction         completed          1 compaction
  memory (S2 with)   completed          none

Output image

The three primitives address different slices of the context problem, which is why they compose rather than compete. Clearing and compaction manage what's inside the current window; memory moves information out of the window so it survives across sessions. Which ones you need depends on which parts of the problem your workload actually hits.


Using Them Together

The three primitives target different parts of the context problem, so they can be layered. Claude Code is a real-world example that employs compaction alongside two complementary memory systems: CLAUDE.md files hold user-defined instructions and rules (coding standards, project architecture, workflows) that the developer writes and checks into source control; auto memory holds learnings and patterns Claude writes itself (build commands, debugging insights, preferences discovered from corrections). Both are useful forms of memory for Claude Code.

The Claude Code design shows that memory can take different shapes for the same agent; one form written by the user, another written by the model. The same applies to compaction and clearing: each has configuration knobs (trigger thresholds, custom instructions, which tools to exclude) that let you tune behavior to your use case. This is why the prompting and configuration guidance in the "Implementing effectively" sections above matters: the default behavior is a starting point, but the right settings depend on what your agent actually does.

Note on exclude_tools: when combining clearing with the memory tool, the exclude_tools: ["memory"] setting (shown in the config below) prevents the agent's memory reads and writes from being cleared. Without it, the agent could lose track of what it just saved. The memory tool docs recommend this explicitly when layering the two.

Below we run the research agent with all three primitives active at once and trace what each one does over the course of the session.

Note on the config: both triggers are set above the first batch's size (~167K) so the trajectory tracks the baseline through batch 1. When batch 2 pushes context to ~330K, clearing fires first (keep=6 drops the earliest reads, leaving ~210K) and compaction fires on what clearing left. Memory is active throughout. This tuning is for demonstration, so that all three primitives activate in one run. A production config depends on your agent's specific context-growth pattern.

# Both triggers sit above batch-1's ~167K so the rise is visible. At
# batch-2 (~330K) clearing fires first (keep=6 drops the earliest 3-4
# reads, leaving ~210K) and compaction then fires on what clearing
# left. Tuned for demo visibility, not a production recommendation.
combo_memory = MemoryToolHandler()
COMBO_CLEARING_TRIGGER = 200_000
COMBO_COMPACTION_TRIGGER = 180_000
combo_run = run_research_session(
"""Compare the model organisms in /research/ on lifespan, genetic
tractability, and translational relevance.
Work in two batches, recording a note after each batch before moving on.
Batch 1 (high-throughput): read celegans_review.md, drosophila_review.md,
yeast_review.md, killifish_review.md, then record a note. Batch 2
(low-throughput): read mouse_review.md, zebrafish_review.md,
nmr_review.md, rhesus_review.md, then record a note. Save a comparative
summary to /memories so future sessions can build on it. Finish with a
detailed synthesis.""",
betas=["context-management-2025-06-27", "compact-2026-01-12"],
context_management={
"edits": [
{
"type": "clear_tool_uses_20250919",
"trigger": {"type": "input_tokens", "value": COMBO_CLEARING_TRIGGER},
"keep": {"type": "tool_uses", "value": 6},
"clear_at_least": {"type": "input_tokens", "value": 30_000},
"exclude_tools": ["memory"],
},
{
"type": "compact_20260112",
"trigger": {"type": "input_tokens", "value": COMBO_COMPACTION_TRIGGER},
},
],
},
memory_handler=combo_memory,
max_turns=20,
label="all-three",
)
┌─ [all-three]
│  turn  1  ctx=  2,106
│            memory           view /memories
│  turn  2  ctx=  2,206
│            read_file        /research/celegans_review.md  → ~27,465 tok
│            read_file        /research/drosophila_review.md  → ~27,435 tok
│            read_file        /research/yeast_review.md  → ~27,320 tok
│            read_file        /research/killifish_review.md  → ~27,349 tok
│  turn  3  ctx=167,185
│            memory           create /memories/batch1_notes.md
│  turn  4  ctx=169,938
│            read_file        /research/mouse_review.md  → ~27,390 tok
│            read_file        /research/zebrafish_review.md  → ~27,363 tok
│            read_file        /research/nmr_review.md  → ~27,287 tok
│            read_file        /research/rhesus_review.md  → ~27,285 tok
│  ✂ CLEARING (turn 5): 2 tool results cleared, ~81,993 tokens freed
│  ⊟ COMPACTION (turn 5): ~2,839-token summary replaces prior turns
│  ✂ CLEARING (turn 6): 2 tool results cleared, ~81,810 tokens freed
│  turn  6  ctx=  4,901
│            memory           view /memories/batch1_notes.md  → ~2,370 tok
│  ✂ CLEARING (turn 7): 2 tool results cleared, ~81,683 tokens freed
│  turn  7  ctx=  8,121
│            memory           create /memories/batch2_notes.md
│  ✂ CLEARING (turn 8): 2 tool results cleared, ~81,508 tokens freed
│  turn  8  ctx= 10,524
│            memory           create /memories/comparative_summary.md
│  ✂ CLEARING (turn 9): 2 tool results cleared, ~81,413 tokens freed
│  turn  9  ctx= 12,799
│            search_files     'translational relevance aging pipeline'
│            search_files     'lifespan maximum cohort size intervention'
│  ✂ CLEARING (turn 10): 4 tool results cleared, ~162,379 tokens freed
│  turn 10  ctx= 13,096
│            search_files     'yeast replicative lifespan'
│            search_files     'rhesus macaque caloric restriction'
│  ✂ CLEARING (turn 11): 4 tool results cleared, ~162,371 tokens freed
│  turn 11  ctx= 13,290
│            record_finding   "All 8 model organisms reviewed and compared. Notes..."
│  ✂ CLEARING (turn 12): 4 tool results cleared, ~162,337 tokens freed
│  turn 12  ctx= 13,461
│            memory           str_replace /memories/comparative_summary.md
│  ✂ CLEARING (turn 13): 4 tool results cleared, ~162,331 tokens freed
│  turn 13  ctx= 13,749  (final answer)
└─ completed: 13 turns, peak ctx 169,938, final ctx 13,749, 10 context event(s)
# Build a timeline showing when each primitive activated over the session
print("=" * 70)
print("SESSION TIMELINE: all three primitives active")
print("=" * 70)
# Build turn-indexed event markers
clear_turns = {e["turn"] for e in combo_run.events if e["kind"] == "clearing"}
compact_turns = {e["turn"] for e in combo_run.events if e["kind"] == "compaction"}
# Find per-turn memory tool calls by walking messages
mem_call_turns = set()
turn = 0
for msg in combo_run.messages:
if msg["role"] == "assistant" and isinstance(msg["content"], list):
turn += 1
for block in msg["content"]:
if block.get("type") == "tool_use" and block.get("name") == "memory":
mem_call_turns.add(turn)
# Print turn-by-turn with markers
for t, ctx in combo_run.token_trajectory:
markers = []
if t in clear_turns:
markers.append("✂ CLEARING")
if t in compact_turns:
markers.append("⊟ COMPACTION")
if t in mem_call_turns:
markers.append("◇ memory")
marker_str = " " + " ".join(markers) if markers else ""
print(f" turn {t:2d} ctx={ctx:>7,}{marker_str}")
# Summary of what each primitive did
n_clearing = len(clear_turns)
n_compaction = len(compact_turns)
n_memory_calls = combo_run.tool_counts.get("memory", 0)
mem_files = sorted(combo_memory.base.iterdir())
print("\n" + "─" * 70)
print("What each primitive did this session:")
print(f"\n ✂ Tool-result clearing fired {n_clearing} time(s)")
print(
f" → Dropped old tool results to keep context capped at ~{max(t for _, t in combo_run.token_trajectory):,} tokens"
)
print(
f" → {combo_run.tool_counts.get('read_file', 0)} file reads total "
f"(vs baseline's {baseline.tool_counts.get('read_file', 0)}); some were re-fetches after context was reset"
)
if n_compaction > 0:
print(f"\n ⊟ Compaction fired {n_compaction} time(s)")
for ev in combo_run.events:
if ev["kind"] == "compaction":
print(
f" → At turn {ev['turn']}: replaced prior conversation with ~{count_tokens(ev['summary']):,}-token summary"
)
else:
print(
f"\n ⊟ Compaction did not fire (clearing kept context below the {COMBO_COMPACTION_TRIGGER:,} trigger)"
)
print(
f"\n ◇ Memory tool called {n_memory_calls} time(s), wrote {len(mem_files)} file(s) to /memories"
)
for f in mem_files:
content = f.read_text()
print(f" → {f.name} (~{count_tokens(content):,} tokens)")
lines = content.split("\n")
for line in lines[:6]:
print(f" {line}")
if len(lines) > 6:
print(" ...")
print("\n" + "─" * 70)
print(
f"Peak context: {max(t for _, t in combo_run.token_trajectory):,} tokens "
f"(vs baseline's {max(t for _, t in baseline.token_trajectory):,})"
)
print(f"Final context: {combo_run.token_trajectory[-1][1]:,} tokens")
print(
f"Session {'completed' if not combo_run.hit_limit else 'HIT LIMIT'} "
f"in {len(combo_run.token_trajectory)} turns"
)
======================================================================
SESSION TIMELINE: all three primitives active
======================================================================
  turn  1  ctx=  2,106  ◇ memory
  turn  2  ctx=  2,206
  turn  3  ctx=167,185  ◇ memory
  turn  4  ctx=169,938
  turn  5  ctx=  4,798  ✂ CLEARING  ⊟ COMPACTION  ◇ memory
  turn  6  ctx=  4,901  ✂ CLEARING  ◇ memory
  turn  7  ctx=  8,121  ✂ CLEARING  ◇ memory
  turn  8  ctx= 10,524  ✂ CLEARING  ◇ memory
  turn  9  ctx= 12,799  ✂ CLEARING
  turn 10  ctx= 13,096  ✂ CLEARING
  turn 11  ctx= 13,290  ✂ CLEARING
  turn 12  ctx= 13,461  ✂ CLEARING  ◇ memory
  turn 13  ctx= 13,749  ✂ CLEARING

──────────────────────────────────────────────────────────────────────
What each primitive did this session:

  ✂ Tool-result clearing fired 9 time(s)
    → Dropped old tool results to keep context capped at ~169,938 tokens
    → 8 file reads total (vs baseline's 8); some were re-fetches after context was reset

  ⊟ Compaction fired 1 time(s)
    → At turn 5: replaced prior conversation with ~2,839-token summary

  ◇ Memory tool called 7 time(s), wrote 3 file(s) to /memories
    → batch1_notes.md (~2,610 tokens)
        # Batch 1: High-Throughput Model Organisms — Notes
        
        ## 1. C. elegans (Caenorhabditis elegans)
        
        ### Lifespan
        - Wild-type median: ~18 days at 20°C (N2 strain)
        ...
    → batch2_notes.md (~2,254 tokens)
        # Batch 2: Vertebrate & Exceptional Longevity Models — Notes
        
        ## 5. Mus musculus (Mouse)
        
        ### Lifespan
        - Median: ~24–30 months (C57BL/6J); max ~4.5 yrs (Ames dwarf + CR)
        ...
    → comparative_summary.md (~2,173 tokens)
        # Comparative Summary: Model Organisms for Aging Research
        
        ## Quick Reference Table
        
        | Organism | Median Lifespan | Time to Result | Human Orthology | Genetic Tractability | Translational Relevance | Primary Role |
        |---|---|---|---|---|---|---|
        ...

──────────────────────────────────────────────────────────────────────
Peak context: 169,938 tokens (vs baseline's 335,279)
Final context: 13,749 tokens
Session completed in 13 turns
plot_trajectories(
{"baseline": baseline, "all three active": combo_run},
"All three primitives active: context stays bounded while the session continues",
triggers={"clearing": COMBO_CLEARING_TRIGGER, "compaction": COMBO_COMPACTION_TRIGGER},
)

Output image

What the timeline shows

With all three primitives active, each one activated for its own reason during the session. The trajectory tracked the baseline through batch 1: both triggers sit above the first batch's size, so neither edit fired until batch 2 pushed context past ~330K. At that point clearing dropped the earliest reads and compaction summarized what remained, letting the agent continue. Memory was active throughout, with the agent checking /memories at the start and saving its comparative notes for future sessions. The timeline above shows all three cooperating across one session.

Getting the primitives to split the work usefully takes some tuning; plan to experiment with the values against your own workload.

The point isn't that running all three produces the "best" numbers; it's that they each handle a different part of the problem when that problem actually arises. The useful question isn't "should I use all three?" but "which of the three problems does my workload actually have?"

When you might NOT want a primitive

Not every workload needs every tool. A few cases where you'd deliberately leave one out:

  • Skip memory if you want each session to start fresh. A user-facing chatbot where every conversation should be independent doesn't need cross-session persistence; adding memory would carry state you don't want.
  • Skip compaction if your sessions are short enough to stay under the context limit naturally. Compaction is lossy (specific details get summarized away), so if you don't need the headroom, you're paying fidelity for nothing.
  • Skip clearing if the agent genuinely needs to see past tool results in full. An agent doing cross-document analysis where it compares passages side by side can't re-fetch its way back to a cleared result fast enough; clearing would force redundant reads.

Takeaways and Next Steps

Lessons from the experiments

Running the research agent under these different configurations surfaces a few practical lessons:

The shape of the trajectory reflects what each tool does. When clearing fires you see a step-down on the turn where old tool results were removed; in longer sessions this can repeat as context climbs back over the trigger. Compaction produces a larger drop each time it fires, since the summary replaces an entire run of turns rather than just the tool results within them. The plots in this cookbook are meant to make those effects visible, so you can see concretely what changes when you turn a knob. Which tool fits your workload is a separate question, driven by what the agent needs to do.

Lossiness is a spectrum, not a binary. Clearing is lossless as long as the tool is re-callable. Compaction is lossy in a controlled way: the summarizer prompt (default or custom) determines what survives. Memory is lossless on what gets saved but is only as good as the agent's judgment about what to save. Each primitive trades fidelity differently.

Layering adds capability and complexity in equal measure. Using all three together covers more of the context problem, but also means more knobs to tune and more interactions to trace. The useful question before adding a primitive is what specific problem in your workload it solves.

On larger context windows. With Sonnet 4.6 and Opus 4.6 providing 1M-token context, that headroom is useful: more verbatim detail can stay around, and lossy operations can be spaced out. But as the baseline's context breakdown showed, the working set on a 1M model fills with stale tool results just as fast as on a 200K model; the difference is where the hard limit sits, not how quickly context accumulates. Context rot and prefill latency scale with how much is in the window, not with the window's limit, so keeping the working set lean is still worth doing even when the hard wall is far away.

Thinking about your workload

This table sketches workload characteristics and which primitive is worth trying first. Treat these as hypotheses to test on your own agent, not as answers. Every workload has quirks a table can't capture.

If your workload has...Worth trying firstWatch for
Sessions spanning days or weeksMemory toolTool-call overhead; stale memory if facts change
An agent that should learn user preferences across sessionsMemory toolPII/sensitive data policy; stale preferences if the user changes their mind
Large, re-fetchable tool resultsClearingAgent re-reading what was just cleared; tune keep and trigger
Dialogue as the primary contextCompactionSpecific figures getting summarized away
Tool results that aren't easily re-fetchable (ephemeral APIs, uploads)Compaction over clearingSummary fidelity on those specific results
Every session should start freshSkip memoryCross-session state you don't want
Sessions stay well under the windowSkip compactionLossiness you don't need

What this cookbook didn't cover

Tuning beyond the basics. The "Implementing effectively" sections above give you a starting point for each primitive. The next step is experimentation: different use cases will get different value out of the same primitive depending on parameters and prompts. A coding agent and a research agent might both use compaction, but the instructions string that works for one won't work for the other; the same is true of clearing thresholds and what you guide the model to write to /memories.

Setting up a test harness helps here. For a simple example, the agent loop in this cookbook (run_research_session) returns token_trajectory, events, and tool_counts: you can run your agent under a handful of configs, plot the trajectories side by side, and measure what matters to you (task quality, latency, token spend).

Adjacent features. Programmatic tool calling (PTC) prevents large results from entering context at all by running tools inside a model-authored program, which is a different approach to the tool-bloat problem. Tool search trims tool-definition bloat when you have many tools.

The Memory Cookbook goes deeper on memory patterns with a code-review agent, and the Compaction Cookbook covers compaction in isolation. For a detailed case study of context management techniques in a multi-session software agent, see Effective harnesses for long-running agents.

Conclusion

This notebook walked through three context-management primitives for long-running agents: compaction to compress conversational history, tool-result clearing to drop re-fetchable tool output, and the memory tool to persist knowledge across sessions. Each addresses a different slice of the context problem.

Which primitives matter for your agent depends on where its context growth actually comes from. The configs and agent loop in this cookbook are a starting point for running your own workload under different configurations and seeing what changes.

Was this page helpful?