Claude Cookbook

Creating a customer service agent with client-side tools

Build customer service chatbot with Claude using tools for customer lookup and order management.

Alex Albert
Alex Albert
@alexalbertt
Published on April 3, 2024
Was this page helpful?

Creating a Customer Service Agent with Client-Side Tools

In this recipe, we'll demonstrate how to create a customer service chatbot using Claude plus client-side tools. The chatbot will be able to look up customer information, retrieve order details, and cancel orders on behalf of the customer. We'll define the necessary tools and simulate synthetic responses to showcase the chatbot's capabilities.

Step 1: Set up the environment

First, let's install the required libraries and set up the Claude API client.

%pip install anthropic
import anthropic
client = anthropic.Client()
MODEL_NAME = "claude-opus-5-5"

Step 2: Define the client-side tools

Next, we'll define the client-side tools that our chatbot will use to assist customers. We'll create three tools: get_customer_info, get_order_details, and cancel_order.

tools = [
{
"name": "get_customer_info",
"description": "Retrieves customer information based on their customer ID. Returns the customer's name, email, and phone number.",
"input_schema": {
"type": "object",
"properties": {
"customer_id": {
"type": "string",
"description": "The unique identifier for the customer.",
}
},
"required": ["customer_id"],
},
},
{
"name": "get_order_details",
"description": "Retrieves the details of a specific order based on the order ID. Returns the order ID, product name, quantity, price, and order status.",
"input_schema": {
"type": "object",
"properties": {
"order_id": {
"type": "string",
"description": "The unique identifier for the order.",
}
},
"required": ["order_id"],
},
},
{
"name": "cancel_order",
"description": "Cancels an order based on the provided order ID. Returns a confirmation message if the cancellation is successful.",
"input_schema": {
"type": "object",
"properties": {
"order_id": {
"type": "string",
"description": "The unique identifier for the order to be cancelled.",
}
},
"required": ["order_id"],
},
},
]

Step 3: Simulate synthetic tool responses

Since we don't have real customer data or order information, we'll simulate synthetic responses for our tools. In a real-world scenario, these functions would interact with your actual customer database and order management system.

def get_customer_info(customer_id):
# Simulated customer data
customers = {
"C1": {"name": "John Doe", "email": "john@example.com", "phone": "123-456-7890"},
"C2": {"name": "Jane Smith", "email": "jane@example.com", "phone": "987-654-3210"},
}
return customers.get(customer_id, "Customer not found")
def get_order_details(order_id):
# Simulated order data
orders = {
"O1": {
"id": "O1",
"product": "Widget A",
"quantity": 2,
"price": 19.99,
"status": "Shipped",
},
"O2": {
"id": "O2",
"product": "Gadget B",
"quantity": 1,
"price": 49.99,
"status": "Processing",
},
}
return orders.get(order_id, "Order not found")
def cancel_order(order_id):
# Simulated order cancellation
if order_id in ["O1", "O2"]:
return True
else:
return False

Step 4: Process tool calls and return results

We'll create a function to process the tool calls made by Claude and return the appropriate results.

def process_tool_call(tool_name, tool_input):
if tool_name == "get_customer_info":
return get_customer_info(tool_input["customer_id"])
elif tool_name == "get_order_details":
return get_order_details(tool_input["order_id"])
elif tool_name == "cancel_order":
return cancel_order(tool_input["order_id"])

Step 5: Interact with the chatbot

Now, let's create a function to interact with the chatbot. We'll send a user message, process any tool calls made by Claude, and return the final response to the user.

import json
def chatbot_interaction(user_message):
print(f"\n{'=' * 50}\nUser Message: {user_message}\n{'=' * 50}")
messages = [{"role": "user", "content": user_message}]
response = client.messages.create(
model=MODEL_NAME, max_tokens=4096, tools=tools, messages=messages
)
print("\nInitial Response:")
print(f"Stop Reason: {response.stop_reason}")
print(f"Content: {response.content}")
while response.stop_reason == "tool_use":
tool_use = next(block for block in response.content if block.type == "tool_use")
tool_name = tool_use.name
tool_input = tool_use.input
print(f"\nTool Used: {tool_name}")
print("Tool Input:")
print(json.dumps(tool_input, indent=2))
tool_result = process_tool_call(tool_name, tool_input)
print("\nTool Result:")
print(json.dumps(tool_result, indent=2))
messages = [
{"role": "user", "content": user_message},
{"role": "assistant", "content": response.content},
{
"role": "user",
"content": [
{
"type": "tool_result",
"tool_use_id": tool_use.id,
"content": str(tool_result),
}
],
},
]
response = client.messages.create(
model=MODEL_NAME, max_tokens=4096, tools=tools, messages=messages
)
print("\nResponse:")
print(f"Stop Reason: {response.stop_reason}")
print(f"Content: {response.content}")
final_response = next(
(block.text for block in response.content if hasattr(block, "text")),
None,
)
print(f"\nFinal Response: {final_response}")
return final_response

Step 6: Test the chatbot

Let's test our customer service chatbot with a few sample queries.

chatbot_interaction("Can you tell me the email address for customer C1?")
chatbot_interaction("What is the status of order O2?")
chatbot_interaction("Please cancel order O1 for me.")
==================================================
User Message: Can you tell me the email address for customer C1?
==================================================

Initial Response:
Stop Reason: tool_use
Content: [ContentBlock(text='<thinking>The get_customer_info function retrieves a customer\'s name, email, and phone number given their customer ID. To call this function, I need the customer_id parameter. The user provided the customer ID "C1" in their request, so I have the necessary information to make the API call.</thinking>', type='text'), ContentBlockToolUse(id='toolu_019F9JHokMkJ1dHw5BEh28sA', input={'customer_id': 'C1'}, name='get_customer_info', type='tool_use')]

Tool Used: get_customer_info
Tool Input:
{
  "customer_id": "C1"
}

Tool Result:
{
  "name": "John Doe",
  "email": "john@example.com",
  "phone": "123-456-7890"
}

Response:
Stop Reason: end_turn
Content: [ContentBlock(text='The email address for customer C1 (John Doe) is john@example.com.', type='text')]

Final Response: The email address for customer C1 (John Doe) is john@example.com.

==================================================
User Message: What is the status of order O2?
==================================================

Initial Response:
Stop Reason: tool_use
Content: [ContentBlock(text='<thinking>\nBased on the provided functions, the most relevant one for this request is get_order_details, which takes an order_id parameter and returns details about that specific order, including the order status.\n\nThe user has provided an order ID in their request - "O2". So the required order_id parameter can be filled with this value.\n\nSince the required parameter is available, I can proceed with calling the get_order_details function to retrieve the order status for order O2.\n</thinking>', type='text'), ContentBlockToolUse(id='toolu_01K1u68uC94edXx8MVT35eR3', input={'order_id': 'O2'}, name='get_order_details', type='tool_use')]

Tool Used: get_order_details
Tool Input:
{
  "order_id": "O2"
}

Tool Result:
{
  "id": "O2",
  "product": "Gadget B",
  "quantity": 1,
  "price": 49.99,
  "status": "Processing"
}

Response:
Stop Reason: end_turn
Content: [ContentBlock(text='Based on the details returned from the get_order_details function, the status of order O2 is "Processing".', type='text')]

Final Response: Based on the details returned from the get_order_details function, the status of order O2 is "Processing".

==================================================
User Message: Please cancel order O1 for me.
==================================================

Initial Response:
Stop Reason: tool_use
Content: [ContentBlock(text='<thinking>\nThe relevant tool to cancel an order is the cancel_order function. \nThis function requires an order_id parameter.\nThe user provided the order ID "O1" in their request, so we have the necessary parameter to call the cancel_order function.\n</thinking>', type='text'), ContentBlockToolUse(id='toolu_01W3ZkP2QCrjHf5bKM6wvT2s', input={'order_id': 'O1'}, name='cancel_order', type='tool_use')]

Tool Used: cancel_order
Tool Input:
{
  "order_id": "O1"
}

Tool Result:
true

Response:
Stop Reason: end_turn
Content: [ContentBlock(text='Based on the confirmation received, your order O1 has been successfully cancelled. Please let me know if there is anything else I can assist you with.', type='text')]

Final Response: Based on the confirmation received, your order O1 has been successfully cancelled. Please let me know if there is anything else I can assist you with.

'Based on the confirmation received, your order O1 has been successfully cancelled. Please let me know if there is anything else I can assist you with.'

And that's it! We've created a customer service chatbot using Claude and client-side tools. The chatbot can look up customer information, retrieve order details, and cancel orders based on the user's requests. By defining clear tool descriptions and schemas, we enable Claude to effectively understand and utilize the available tools to assist customers.

Feel free to expand on this example by integrating with your actual customer database and order management system, and by adding more tools to handle a wider range of customer service tasks.

Was this page helpful?