Claude Cookbook

Memory & context management with Claude Sonnet 4.6

Build AI agents with persistent memory using Claude's memory tool and context editing.

Alex Notov
Alex Notov
@zealoushacker
Published on May 22, 2025
Was this page helpful?

Context Editing & Memory for Long-Running Agents

AI agents that run across multiple sessions or handle long-running tasks face two key challenges: they lose learned patterns between conversations, and context windows fill up during extended interactions.

This cookbook demonstrates how to address these challenges using Claude's memory tool and context editing capabilities.

Table of Contents

  1. Introduction: Why Memory Matters
  2. Use Cases
  3. Quick Start Examples
  4. How It Works
  5. Code Review Assistant Demo
  6. Real-World Applications
  7. Best Practices

Prerequisites

Required Knowledge:

  • Python fundamentals (functions, classes, async/await basics)
  • Basic understanding of REST APIs and JSON

Required Tools:

Recommended:

  • Familiarity with concurrent programming concepts (threads, async)
  • Basic understanding of context windows in LLMs

Setup

For VSCode Users

# 1. Create virtual environment
python -m venv .venv
# 2. Activate it
source .venv/bin/activate # macOS/Linux
# or: .venv\Scripts\activate # Windows
# 3. Install dependencies
pip install -r requirements.txt
# 4. In VSCode: Select .venv as kernel (top right)

API Key

cp .env.example .env
# Edit .env and add your ANTHROPIC_API_KEY

Get your API key from: https://console.anthropic.com/

1. Introduction: Why Memory Matters

This cookbook demonstrates practical implementations of the context engineering patterns described in Effective context engineering for AI agents. That post covers why context is a finite resource, how attention budgets work, and strategies for building effective agents—the techniques you'll see in action here.

The Problem

Large language models have finite context windows (200k tokens for the Claude 4 family of models). While this seems large, several challenges emerge:

  • Context limits: Long conversations or complex tasks can exceed available context
  • Computational cost: Processing large contexts is expensive - attention mechanisms scale quadratically
  • Repeated patterns: Similar tasks across conversations require re-explaining context every time
  • Information loss: When context fills up, earlier important information gets lost

The Solution

Claude 4 models introduce powerful context management capabilities:

  1. Memory Tool (memory_20250818): Enables cross-conversation learning

    • Claude can write down what it learns for future reference
    • File-based system under /memories directory
    • Client-side implementation gives you full control
  2. Context Editing: Automatically manages context with two strategies:

    • Tool use clearing (clear_tool_uses_20250919): Clears old tool results when context grows large
    • Thinking management (clear_thinking_20251015): Manages extended thinking blocks (requires thinking enabled)
    • Configurable triggers and retention policies

The Benefit

Build AI agents that get better at your specific tasks over time:

  • Session 1: Claude solves a problem, writes down the pattern
  • Session 2: Claude applies the learned pattern immediately (faster!)
  • Long sessions: Context editing keeps conversations manageable

Think of it as giving Claude a notebook to take notes and refer back to - just like humans do.

What You'll Learn

By the end of this cookbook, you will be able to:

  • Implement the memory tool for cross-conversation learning
  • Configure context editing to manage long-running sessions
  • Apply best practices for memory security and organization

1. Introduction: Why Memory Matters

This cookbook demonstrates practical implementations of the context engineering patterns described in Effective context engineering for AI agents. That post covers why context is a finite resource, how attention budgets work, and strategies for building effective agents—the techniques you'll see in action here.

The Problem

Large language models have finite context windows (200k tokens for Claude 4). While this seems large, several challenges emerge:

  • Context limits: Long conversations or complex tasks can exceed available context
  • Computational cost: Processing large contexts is expensive - attention mechanisms scale quadratically
  • Repeated patterns: Similar tasks across conversations require re-explaining context every time
  • Information loss: When context fills up, earlier important information gets lost

The Solution

Claude Sonnet 4.6 introduces two powerful capabilities:

  1. Memory Tool (memory_20250818): Enables cross-conversation learning
    • Claude can write down what it learns for future reference
    • File-based system under /memories directory
    • Client-side implementation gives you full control

Supported Models: Claude Opus 4.1 (claude-opus-4-1), Claude Opus 4 (claude-opus-4), Claude Sonnet 4.6 (claude-sonnet-4-6), Claude Sonnet 4 (claude-sonnet-4), and Claude Haiku 4.5 (claude-haiku-4-5)

The Benefit

Build AI agents that get better at your specific tasks over time:

  • Session 1: Claude solves a problem, writes down the pattern
  • Session 2: Claude applies the learned pattern immediately (faster!)
  • Long sessions: Context editing keeps conversations manageable

Think of it as giving Claude a notebook to take notes and refer back to - just like humans do.

2. Use Cases

Memory and context management enable powerful new workflows:

🔍 Code Review Assistant

  • Learns debugging patterns from past reviews
  • Recognizes similar bugs instantly in future sessions
  • Builds team-specific code quality knowledge
  • Production ready: Integrate with claude-code-action for GitHub PR reviews

📚 Research Assistant

  • Accumulates knowledge on topics over multiple sessions
  • Connects insights across different research threads
  • Maintains bibliography and source tracking

💬 Customer Support Bot

  • Learns user preferences and communication style
  • Remembers common issues and solutions
  • Builds product knowledge base from interactions

📊 Data Analysis Helper

  • Remembers dataset patterns and anomalies
  • Stores analysis techniques that work well
  • Builds domain-specific insights over time

Supported Models: Claude Opus 4.1 (claude-opus-4-1) and Claude Sonnet 4.6 (claude-sonnet-4-6)

This cookbook focuses on the Code Review Assistant as it clearly demonstrates both memory (learning patterns) and context editing (handling long reviews).

3. Quick Start Examples

Let's see memory and context management in action with simple examples.

Setup

First, install dependencies and configure your environment:

%%capture
# Install required packages
# Option 1: From requirements.txt
# %pip install -q -r requirements.txt
# Option 2: Direct install
%pip install -q anthropic python-dotenv ipykernel

⚠️ Important: Create a .env file in this directory:

# Copy .env.example to .env and add your API key
cp .env.example .env

Then edit .env to add your Anthropic API key from https://console.anthropic.com/

import os
from typing import cast
from anthropic import Anthropic
from dotenv import load_dotenv
# Load environment variables
load_dotenv()
# Model configuration - use alias for automatic updates
MODEL = "claude-sonnet-4-6" # Can override via ANTHROPIC_MODEL env var
if os.getenv("ANTHROPIC_MODEL"):
MODEL = os.getenv("ANTHROPIC_MODEL")
if not API_KEY:
raise ValueError("ANTHROPIC_API_KEY not found. Copy .env.example to .env and add your API key.")
if not MODEL:
raise ValueError("ANTHROPIC_MODEL not found. Copy .env.example to .env and set the model.")
MODEL = cast(str, MODEL)
client = Anthropic(api_key=API_KEY)
print("✓ API key loaded")
print(f"✓ Using model: {MODEL}")
✓ API key loaded
✓ Using model: claude-sonnet-4-6

Example 1: Basic Memory Usage

Let's see Claude use memory to store information for future reference.

Helper Functions

These examples use helper functions from demo_helpers.py:

  • run_conversation_loop(): Handles the API conversation loop

    • Calls Claude's API with memory tool enabled
    • Executes tool uses (memory operations)
    • Continues until Claude stops using tools
    • Returns the final response
  • run_conversation_turn(): Single turn (used in Example 3)

    • Same as above but returns after one API call
    • Useful when you need fine-grained control
  • print_context_management_info(): Displays context clearing stats

    • Shows tokens saved, tool uses cleared
    • Helps visualize when context editing triggers

⚠️ Note on Memory Clearing

The following cell clears all memory files to provide a clean slate for this demonstration. This is useful for running the notebook multiple times to see consistent results.

In production applications, you should carefully consider whether to clear all memory, as it permanently removes learned patterns. Consider using selective deletion or organizing memory into project-specific directories instead.

# Import helper functions
from memory_demo.demo_helpers import (
run_conversation_loop,
run_conversation_turn,
print_context_management_info,
)
from memory_tool import MemoryToolHandler
# Initialize
client = Anthropic()
memory = MemoryToolHandler(base_path="./demo_memory")
# Clear any existing memories to start fresh
print("🧹 Clearing previous memories...")
memory.clear_all_memory()
print("✓ Memory cleared\n")
# Load example code with a race condition bug
with open("memory_demo/sample_code/web_scraper_v1.py", "r") as f:
code_to_review = f.read()
messages = [
{
"role": "user",
"content": f"I'm reviewing a multi-threaded web scraper that sometimes returns fewer results than expected. The count is inconsistent across runs. Can you find the issue?\n\n```python\n{code_to_review}\n```",
}
]
print("=" * 60)
print("📝 SESSION 1: Learning from a bug")
print("=" * 60)
# Run conversation loop
response = run_conversation_loop(
client=client,
model=MODEL,
messages=messages,
memory_handler=memory,
system="You are a code reviewer.",
max_tokens=2048,
max_turns=5,
verbose=True,
)
print("\n" + "=" * 60)
print("✅ Session 1 complete!")
print("=" * 60)
🧹 Clearing previous memories...
✓ Memory cleared

============================================================
📝 SESSION 1: Learning from a bug
============================================================

🔄 Turn 1:
💬 Claude: I'll review this code for the race condition issue. Let me first check my memory, then analyze the problem.

  🔧 Memory tool: view /memories
  ✓ Result: Directory: /memories
(empty)

🔄 Turn 2:
  🔧 Memory tool: create /memories/review.md
  ✓ Result: File created successfully at /memories/review.md

🔄 Turn 3:
💬 Claude: ## Code Review: Multi-threaded Web Scraper Race Condition

### 🔴 **Critical Issue Found: Race Condition in Shared State**

You've correctly identified the problem! The code has **race conditions** caused by multiple threads modifying shared lists without synchronization.

---

### **The Problem**

**Lines with race conditions:**
```python
self.results.append(result)  # RACE CONDITION
```

**Problem:** 
- Python's `list.append()` is **NOT thread-safe** for concurrent modifications
- Multiple threads simultaneously appending can cause:
  - **Lost updates:** One thread's append overwrites another's
  - **Inconsistent state:** Internal list structure can be corrupted
  - **Unpredictable counts:** Results randomly dropped

**Why it happens:**
`list.append()` involves multiple operations:
1. Read current list size
2. Allocate space
3. Insert item
4. Update size

# In scrape_urls():
if "error" in result:
    self.failed_urls.append(result["url"])  # ⚠️ NOT THREAD-SAFE
else:
    self.results.append(result)  # ⚠️ NOT THREAD-SAFE
```

**Why this causes lost results:**
- Python's `list.append()` is **not atomic** in all scenarios
- When multiple threads call `append()` simultaneously, the internal list operations can interleave
- This can cause lost updates where one thread's append overwrites another's

---

### **Solutions**

#### **Option 1: Use Thread Locks (Traditional approach)**
```python
import threading

class WebScraper:
    """Web scraper that fetches multiple URLs concurrently."""

    def __init__(self, max_workers: int = 10):
        self.max_workers = max_workers
        self.results = []
        self.failed_urls = []
        self.lock = threading.Lock()  # ✅ Add lock

    def scrape_urls(self, urls: List[str]) -> List[Dict[str, Any]]:
        with ThreadPoolExecutor(max_workers=self.max_workers) as executor:
            futures = [executor.submit(self.fetch_url, url) for url in urls]

            for future in as_completed(futures):
                result = future.result()

                # ✅ Protect shared state with lock
                with self.lock:
                    if "error" in result:
                        self.failed_urls.append(result["url"])
                    else:
                        self.results.append(result)

        return self.results
```

#### **Option 2: Use Thread-Safe Collections**
```python
from queue import Queue

class WebScraper:
    """Web scraper that fetches multiple URLs concurrently."""

    def __init__(self, max_workers: int = 10):
        self.max_workers = max_workers
        self.results = Queue()  # ✅ Thread-safe
        self.failed_urls = Queue()  # ✅ Thread-safe

    def scrape_urls(self, urls: List[str]) -> List[Dict[str, Any]]:
        with ThreadPoolExecutor(max_workers=self.max_workers) as executor:
            futures = [executor.submit(self.fetch_url, url) for url in urls]

            for future in as_completed(futures):
                result = future.result()

                if "error" in result:
                    self.failed_urls.put(result["url"])
                else:
                    self.results.put(result)

        # Convert Queue to list for return
        return list(self.results.queue)
```

#### **Option 3: Collect Results from Futures (Best approach)**
```python
def scrape_urls(self, urls: List[str]) -> List[Dict[str, Any]]:
    """
    ✅ FIXED: Collect results in main thread, avoiding shared state.
    """
    results = []  # Local to main thread
    failed_urls = []  # Local to main thread
    
    with ThreadPoolExecutor(max_workers=self.max_workers) as executor:
        futures = [executor.submit(self.fetch_url, url) for url in urls]

        for future in as_completed(futures):
            result = future.result()

            # ✅ Only main thread accesses these lists
            if "error" in result:
                failed_urls.append(result["url"])
            else:
                results.append(result)

    # Update instance variables once, in main thread
    self.results = results
    self.failed_urls = failed_urls
    
    return self.results
```

---

### **Recommended Fix (Complete)**

Here's the fully corrected version using **Option 3** (cleanest approach):

```python
"""
Concurrent web scraper - FIXED VERSION
Results collected in main thread to avoid race conditions.
"""

import time
from concurrent.futures import ThreadPoolExecutor, as_completed
from typing import List, Dict, Any

import requests


class WebScraper:
    """Web scraper that fetches multiple URLs concurrently."""

    def __init__(self, max_workers: int = 10):
        self.max_workers = max_workers
        self.results = []
        self.failed_urls = []

    def fetch_url(self, url: str) -> Dict[str, Any]:
        """Fetch a single URL and return the result."""
        try:
            response = requests.get(url, timeout=5)
            response.raise_for_status()
            return {
                "url": url,
                "status": response.status_code,
                "content_length": len(response.content),
            }
        except requests.exceptions.RequestException as e:
            return {"url": url, "error": str(e)}

    def scrape_urls(self, urls: List[str]) -> List[Dict[str, Any]]:
        """
        Scrape multiple URLs concurrently.
        
        ✅ FIXED: Results collected in main thread only.
        """
        results = []  # ✅ Local variables - no race condition
        failed_urls = []
        
        with ThreadPoolExecutor(max_workers=self.max_workers) as executor:
            futures = [executor.submit(self.fetch_url, url) for url in urls]

            for future in as_completed(futures):
                result = future.result()

                # ✅ Only the main thread modifies these lists
                if "error" in result:
                    failed_urls.append(result["url"])
                else:
                    results.append(result)

        # Update instance variables after all threads complete
        self.results = results
        self.failed_urls = failed_urls
        
        return self.results

    def get_stats(self) -> Dict[str, int]:
        """Get scraping statistics."""
        return {
            "total_results": len(self.results),
            "failed_urls": len(self.failed_urls),
            "success_rate": (
                len(self.results) / (len(self.results) + len(self.failed_urls))
                if (len(self.results) + len(self.failed_urls)) > 0
                else 0
            ),
        }


if __name__ == "__main__":
    urls = [
        "https://httpbin.org/delay/1",
        "https://httpbin.org/status/200",
        "https://httpbin.org/status/404",
        "https://httpbin.org/delay/2",
        "https://httpbin.org/status/500",
    ] * 10  # 50 URLs total

    scraper = WebScraper(max_workers=10)
    results = scraper.scrape_urls(urls)

    print(f"Expected: 50 results")
    print(f"Got: {len(results)} results")  # ✅ Now always 50
    print(f"Stats: {scraper.get_stats()}")
```

---

### **Summary**

- **Root cause**: Multiple threads appending to shared lists (`self.results` and `self.failed_urls`) without synchronization
- **Impact**: Lost updates leading to inconsistent result counts
- **Best fix**: Collect results in local variables within the main thread, then update instance variables once
- **Why this works**: Only one thread (main) accesses the result lists, eliminating the race condition entirely

The key insight: **Avoid shared mutable state in concurrent code**. Let worker threads return values and collect them in the coordinating thread.

  🔧 Memory tool: str_replace /memories/review.md
  ✓ Result: File /memories/review.md has been edited successfully


============================================================
✅ Session 1 complete!
============================================================

What happened?

  1. Claude checked its memory (empty on first run)
  2. Identified the bug: race condition - multiple threads modifying shared state (self.results and self.failed_urls) without synchronization
  3. Stored the concurrency pattern in memory for future reference

Now let's see the magic - Claude applying this learned pattern in a new conversation:

Example 2: Cross-Conversation Learning

Start a completely new conversation - memory persists!

# NEW conversation (empty messages)
# Load API client code with similar concurrency issue
with open("memory_demo/sample_code/api_client_v1.py", "r") as f:
code_to_review = f.read()
messages = [
{"role": "user", "content": f"Review this API client code:\n\n```python\n{code_to_review}\n```"}
]
print("=" * 60)
print("🚀 SESSION 2: Applying learned pattern")
print("=" * 60)
# Run conversation loop
response = run_conversation_loop(
client=client,
model=MODEL,
messages=messages,
memory_handler=memory,
system="You are a code reviewer.",
max_tokens=2048,
max_turns=5,
verbose=True,
)
print("\n" + "=" * 60)
print("✅ Session 2 complete!")
print("=" * 60)
============================================================
🚀 SESSION 2: Applying learned pattern
============================================================

🔄 Turn 1:
  🔧 Memory tool: view /memories
  ✓ Result: Directory: /memories
- review.md

🔄 Turn 2:
  🔧 Memory tool: view /memories/review.md
  ✓ Result:    1: # Code Review: Multi-threaded Web Scraper
   2: 
   3: ## Issue
   4: Revi...

🔄 Turn 3:
  🔧 Memory tool: str_replace /memories/review.md
  ✓ Result: File /memories/review.md has been edited successfully

🔄 Turn 4:
💬 Claude: ## Code Review: Async API Client

### Summary
This code has **concurrency issues** related to shared mutable state being accessed from multiple coroutines without proper synchronization. While the author correctly identifies these as bugs in comments, let me provide a comprehensive review.

However, the actual race condition risk here is **somewhat overstated** because:
- List `.append()` is atomic in CPython
- The `+=` operation on integers is also atomic
- Coroutines only switch at `await` points, and there are none between the operations

**BUT** this is still problematic because:
- It relies on CPython implementation details
- It's not guaranteed by the language specification
- The code is not portable to other Python implementations
- Future refactoring could introduce `await` points that cause real races

#### 1. **Race Condition on `self.error_count` (Line 51)**
```python
self.error_count += 1  # Not atomic!
```

**Problem**: Even in async code, this operation is not atomic. While asyncio is single-threaded, the `+=` operator involves:
1. Read current value
2. Add 1
3. Write back

An `await` in another coroutine between steps 1-3 can cause lost updates.

**Impact**: Error count will be incorrect/underreported.

#### 2. **Unsafe List Append on `self.responses` (Line 53)**
```python
self.responses.append(result)  # Not thread-safe in async context!
```

**Problem**: While `list.append()` is technically atomic in CPython due to GIL, this is:
- An implementation detail, not guaranteed by the language spec
- Bad practice that makes the code fragile
- Still problematic because the list is being modified while potentially being read elsewhere

**Impact**: Potential data corruption, missing responses, or incorrect counts.

#### 3. **Logic Error: Errors Not Included in Results**
```python
if "error" in result:
    self.error_count += 1  # Counted but not stored!
else:
    self.responses.append(result)  # Only successes stored
```

**Problem**: Failed requests increment `error_count` but are **never added to `self.responses`**. This means:
- The return value of `fetch_all()` only contains successful responses
- Error details are lost
- The summary calculation is inconsistent

---

### ⚠️ **Design Issues**

#### 4. **Stateful Class Design is Anti-Pattern for Concurrent Operations**
The class maintains mutable state (`responses`, `error_count`) that's modified during concurrent operations. This is problematic because:
- Makes the client non-reusable (calling `fetch_all()` twice will mix results)
- Harder to reason about state consistency
- Requires manual reset between calls

**Better approach**: Return data directly rather than accumulating in instance variables.

#### 5. **Inconsistent Error Handling**
Errors are caught and converted to dictionaries, but then handled differently from successes. This makes the API inconsistent and loses valuable error information.

---

### 🟡 **Minor Issues**

#### 6. **Missing Type Hints**
The module imports `Optional` but never uses it. The return types could be more specific.

#### 7. **Hardcoded Test Data in Main**
The `* 20` multiplier and specific endpoints make testing less flexible.

**Fix:** Use `asyncio.gather()` which is simpler and more idiomatic for this use case.

### 5. **Missing HTTP Status Code Validation**
**Location:** `fetch_endpoint()` method

  🔧 Memory tool: str_replace /memories/review.md
  ✓ Result: File /memories/review.md has been edited successfully

🔄 Turn 5:
💬 Claude: Here's a **corrected version**:

**Fix:**
```python
"""
Async API client with proper concurrency handling.
"""

import asyncio
from typing import List, Dict, Any
from dataclasses import dataclass

import aiohttp


@dataclass
class FetchResult:
    """Result from fetching an endpoint."""
    endpoint: str
    status: int = 0
    data: Any = None
    error: str = None
    
    @property
    def is_success(self) -> bool:
        return self.error is None


class AsyncAPIClient:
    """Async API client for fetching data from multiple endpoints."""

    def __init__(self, base_url: str):
        self.base_url = base_url

    async def fetch_endpoint(
        self, session: aiohttp.ClientSession, endpoint: str
    ) -> FetchResult:
        """Fetch a single endpoint."""
        url = f"{self.base_url}/{endpoint}"
        try:
            async with session.get(
                url, timeout=aiohttp.ClientTimeout(total=5)
            ) as response:
                data = await response.json()
                return FetchResult(
                    endpoint=endpoint,
                    status=response.status,
                    data=data,
                )
        except Exception as e:
            return FetchResult(
                endpoint=endpoint,
                error=str(e),
            )

    async def fetch_all(self, endpoints: List[str]) -> List[FetchResult]:
        """
        Fetch multiple endpoints concurrently.
        
        Fixed: Returns all results directly without modifying shared state.
        Uses asyncio.gather() which is cleaner than as_completed() for this use case.
        """
        async with aiohttp.ClientSession() as session:
            tasks = [self.fetch_endpoint(session, endpoint) for endpoint in endpoints]
            # gather() returns results in order and handles all concurrency
            results = await asyncio.gather(*tasks)
            return results

    @staticmethod
    def get_summary(results: List[FetchResult]) -> Dict[str, Any]:
        """Get summary statistics from results."""
        successes = sum(1 for r in results if r.is_success)
        errors = len(results) - successes
        
        return {
            "total_responses": len(results),
            "successful": successes,
            "errors": errors,
            "success_rate": successes / len(results) if results else 0,
        }


async def main():
    """Test the async API client."""
    client = AsyncAPIClient("https://jsonplaceholder.typicode.com")

    endpoints = [
        "posts/1",
        "posts/2",
        "posts/3",
        "users/1",
        "users/2",
        "invalid/endpoint",  # Will error
    ] * 20  # 120 requests total

    results = await client.fetch_all(endpoints)

    # Separate successes and errors for clarity
    successes = [r for r in results if r.is_success]
    errors = [r for r in results if not r.is_success]

    print(f"Expected: 120 total responses (100 successful, 20 errors)")
    print(f"Got: {len(results)} responses ({len(successes)} successful, {len(errors)} errors)")
    print(f"Summary: {AsyncAPIClient.get_summary(results)}")
    
    if errors:
        print(f"\nFirst error: {errors[0].endpoint} - {errors[0].error}")


if __name__ == "__main__":
    asyncio.run(main())
```

---

### **Key Improvements in Fixed Version:**

1. ✅ **No shared mutable state** - Results returned directly
2. ✅ **All results captured** - Both successes and errors included
3. ✅ **Type-safe with dataclass** - Clear structure for results
4. ✅ **Reusable client** - Can call `fetch_all()` multiple times safely
5. ✅ **Consistent error handling** - All results have same structure
6. ✅ **Simpler concurrency** - Uses `asyncio.gather()` instead of `as_completed()`
7. ✅ **Static summary method** - Takes results as parameter, no state dependency

---

### **Alternative: If You Need Shared State**

If you absolutely need to accumulate results in the instance (e.g., for streaming/progressive updates), use an `asyncio.Lock`:

```python
import asyncio

class AsyncAPIClient:
    def __init__(self, base_url: str):
        self.base_url = base_url
        self.responses = []
        self.error_count = 0
        self._lock = asyncio.Lock()  # Add lock

    async def fetch_all(self, endpoints: List[str]) -> List[Dict[str, Any]]:
        async with aiohttp.ClientSession() as session:
            tasks = [self.fetch_endpoint(session, endpoint) for endpoint in endpoints]
            
            for coro in asyncio.as_completed(tasks):
                result = await coro
                
                # Protect shared state with lock
                async with self._lock:
                    if "error" in result:
                        self.error_count += 1
                    else:
                        self.responses.append(result)
        
        return self.responses
```

However, the stateless design I showed first is **strongly preferred** for async code.

import asyncio
from typing import List, Dict, Any, TypedDict

### **Testing Recommendation**

Add tests that verify all 120 requests are accounted for:

```python
async def test_all_results_captured():
    client = AsyncAPIClient("https://jsonplaceholder.typicode.com")
    endpoints = ["posts/1"] * 100
    results = await client.fetch_all(endpoints)
    assert len(results) == 100, f"Expected 100, got {len(results)}"
```


============================================================
✅ Session 2 complete!
============================================================

Notice the difference:

  • Claude immediately checked memory and found the thread-safety/concurrency pattern
  • Recognized the similar issue in async code instantly without re-learning
  • Response was faster because it applied stored knowledge about shared mutable state

This is cross-conversation learning in action!

Example 3: Context Clearing While Preserving Memory

What happens during a long review session with many code files?

  • Context fills up with tool results from previous reviews
  • But memory (learned patterns) must persist!

Let's trigger context editing to see how Claude manages this automatically.

Note on configuration: We use clear_at_least: 50 tokens because memory tool operations have small results (~50-150 tokens each). In production with larger tool results (like web search or code execution), you'd use higher values like 3000-5000 tokens.

# Configure context management with BOTH clearing strategies
# Low thresholds for demo - in production use 30-40k tokens
CONTEXT_MANAGEMENT = {
"edits": [
# Thinking management MUST come first when combining strategies
{
"type": "clear_thinking_20251015",
"keep": {"type": "thinking_turns", "value": 1} # Keep only last turn's thinking
},
{
"type": "clear_tool_uses_20250919",
"trigger": {"type": "input_tokens", "value": 5000}, # Low threshold for demo
"keep": {"type": "tool_uses", "value": 2}, # Keep last 2 tool uses
"clear_at_least": {"type": "input_tokens", "value": 2000}
}
]
}
# Extended thinking config (required for clear_thinking strategy)
THINKING = {
"type": "enabled",
"budget_tokens": 1024 # Budget for thinking per turn
}
# Continue from previous session - memory persists!
print("=" * 60)
print("📚 SESSION 3: Long review session with context clearing")
print("=" * 60)
print()
# Clean up messages - remove any empty content from previous session
# This ensures we have a valid message state to continue from
cleaned_messages = []
for msg in messages:
if isinstance(msg.get("content"), list):
# Filter out empty content blocks
content = [c for c in msg["content"] if c]
if content:
cleaned_messages.append({"role": msg["role"], "content": content})
elif msg.get("content"):
cleaned_messages.append(msg)
messages = cleaned_messages
# Review 1: Data processor (larger file)
with open("memory_demo/sample_code/data_processor_v1.py", "r") as f:
data_processor_code = f.read()
messages.append({
"role": "user",
"content": f"Review this data processor:\n\n```python\n{data_processor_code}\n```"
})
print("📝 Review 1: Data processor")
response = run_conversation_turn(
client=client,
model=MODEL,
messages=messages,
memory_handler=memory,
system="You are a code reviewer.",
context_management=CONTEXT_MANAGEMENT,
thinking=THINKING,
max_tokens=4096,
verbose=True
)
# Add response to messages
messages.append({"role": "assistant", "content": response[1]})
if response[2]:
messages.append({"role": "user", "content": response[2]})
print(f" 📊 Input tokens: {response[0].usage.input_tokens:,}")
context_cleared, saved = print_context_management_info(response[0])
print()
# Review 2: SQL code
with open("memory_demo/sample_code/sql_query_builder.py", "r") as f:
sql_code = f.read()
messages.append({
"role": "user",
"content": f"Review this SQL query builder:\n\n```python\n{sql_code}\n```"
})
print("📝 Review 2: SQL query builder")
response = run_conversation_turn(
client=client,
model=MODEL,
messages=messages,
memory_handler=memory,
system="You are a code reviewer.",
context_management=CONTEXT_MANAGEMENT,
thinking=THINKING,
max_tokens=4096,
verbose=True
)
messages.append({"role": "assistant", "content": response[1]})
if response[2]:
messages.append({"role": "user", "content": response[2]})
print(f" 📊 Input tokens: {response[0].usage.input_tokens:,}")
context_cleared, saved = print_context_management_info(response[0])
print()
# Review 3: Add one more review to ensure we trigger clearing
with open("memory_demo/sample_code/web_scraper_v1.py", "r") as f:
scraper_code = f.read()
messages.append({
"role": "user",
"content": f"Quick check - any issues here?\n\n```python\n{scraper_code}\n```"
})
print("📝 Review 3: Web scraper (should trigger clearing)")
response = run_conversation_turn(
client=client,
model=MODEL,
messages=messages,
memory_handler=memory,
system="You are a code reviewer.",
context_management=CONTEXT_MANAGEMENT,
thinking=THINKING,
max_tokens=4096,
verbose=True
)
messages.append({"role": "assistant", "content": response[1]})
if response[2]:
messages.append({"role": "user", "content": response[2]})
print(f" 📊 Input tokens: {response[0].usage.input_tokens:,}")
context_cleared, saved = print_context_management_info(response[0])
print()
print("=" * 60)
print("✅ Session 3 complete!")
print("=" * 60)
============================================================
📚 SESSION 3: Long review session with context clearing
============================================================

📝 Review 1: Data processor
🧠 Thinking: The user wants me to review a data processor with multiple concurrency and thread-safety issues. Let...
  🔧 Memory tool: str_replace /memories/review.md
  ✓ Result: File /memories/review.md has been edited successfully
  📊 Input tokens: 6,611
  ℹ️  Context below threshold - no clearing triggered

📝 Review 2: SQL query builder
🧠 Thinking: The user is now asking me to review a SQL query builder with SQL injection vulnerabilities. This is ...
  🔧 Memory tool: str_replace /memories/review.md
  ✓ Result: File /memories/review.md has been edited successfully
  📊 Input tokens: 7,923
  ✂️  Context editing triggered!
      • Cleared 1 thinking turn(s), saved 166 tokens
      • After clearing: 7,923 tokens

📝 Review 3: Web scraper (should trigger clearing)
🧠 Thinking: This is a quick check request for a web scraper with threading issues. Let me quickly identify the p...
  🔧 Memory tool: str_replace /memories/review.md
  ✓ Result: File /memories/review.md has been edited successfully
  📊 Input tokens: 9,052
  ✂️  Context editing triggered!
      • Cleared 2 thinking turn(s), saved 265 tokens
      • After clearing: 9,052 tokens

============================================================
✅ Session 3 complete!
============================================================

What just happened?

As context grew during multiple reviews with extended thinking enabled, context editing was applied:

  1. Thinking blocks cleared - Old thinking from previous turns removed first
  2. Tool results cleared - Old memory tool results removed when threshold exceeded
  3. Memory files intact - Claude can still query learned patterns
  4. Token usage managed - Saved tokens from both thinking and tool results

This demonstrates the key benefit:

  • Short-term memory (conversation context + thinking) → Cleared to save space
  • Long-term memory (stored patterns) → Persists across sessions

Let's verify memory survived the clearing:

# Verify memory persists after context clearing
import os
print("📂 Memory files in demo_memory/:")
print()
for root, dirs, files in os.walk("./demo_memory"):
# Calculate relative path for display
level = root.replace("./demo_memory", "").count(os.sep)
indent = " " * level
folder_name = os.path.basename(root) or "demo_memory"
print(f"{indent}{folder_name}/")
sub_indent = " " * (level + 1)
for file in files:
file_path = os.path.join(root, file)
size = os.path.getsize(file_path)
print(f"{sub_indent}├── {file} ({size} bytes)")
print()
print("✅ All learned patterns preserved despite context clearing!")
📂 Memory files in demo_memory/:

demo_memory/
  memories/
    ├── review.md (318 bytes)

✅ All learned patterns preserved despite context clearing!

4. How It Works

Memory Tool Architecture

The memory tool is client-side - you control the storage. Claude makes tool calls, your application executes them.

Memory Tool Commands

CommandDescriptionExample
viewShow directory or file contents{"command": "view", "path": "/memories"}
createCreate or overwrite a file{"command": "create", "path": "/memories/notes.md", "file_text": "..."}
str_replaceReplace text in a file{"command": "str_replace", "path": "...", "old_str": "...", "new_str": "..."}
insertInsert text at line number{"command": "insert", "path": "...", "insert_line": 2, "insert_text": "..."}
deleteDelete a file or directory{"command": "delete", "path": "/memories/old.txt"}
renameRename or move a file{"command": "rename", "old_path": "...", "new_path": "..."}

See memory_tool.py for the complete implementation with path validation and security measures.

Thinking Management (clear_thinking_20251015)

When using extended thinking, thinking blocks accumulate and consume tokens. The clear_thinking strategy manages these automatically.

Important: This strategy requires thinking to be enabled in your API call.

API Call Pattern (with extended thinking enabled):

response = client.beta.messages.create(
betas=["context-management-2025-06-27"], # Required beta flag
model="claude-sonnet-4-6",
messages=messages,
tools=[{"type": "memory_20250818", "name": "memory"}],
thinking={"type": "enabled", "budget_tokens": 10000}, # Enable thinking
context_management={ # Context editing config
"edits": [
{
"type": "clear_thinking_20251015",
"keep": {"type": "thinking_turns", "value": 1} # Keep last turn only
},
{
"type": "clear_tool_uses_20250919",
"trigger": {"type": "input_tokens", "value": 35000},
"keep": {"type": "tool_uses", "value": 5}
}
]
},
max_tokens=2048
)

Key points:

  • clear_thinking must come first when combining strategies
  • Requires extended thinking to be enabled (thinking={"type": "enabled", ...})
  • Use "keep": "all" to preserve all thinking blocks for maximum cache hits
  • Trigger is optional for thinking (clears based on keep value)

Understanding the Demo Code

Key implementation details from code_review_demo.py:

class CodeReviewAssistant:
def __init__(self, memory_storage_path="./memory_storage"):
self.client = Anthropic()
self.memory_handler = MemoryToolHandler(base_path=memory_storage_path)
self.messages = []
def review_code(self, code, filename, description=""):
# 1. Add user message
self.messages.append({...})
# 2. Conversation loop with tool execution
while True:
response = self.client.beta.messages.create(
model=MODEL,
system=self._create_system_prompt(),
messages=self.messages,
tools=[{"type": "memory_20250818", "name": "memory"}],
betas=["context-management-2025-06-27"],
context_management=CONTEXT_MANAGEMENT
)
# 3. Execute tool uses
tool_results = []
for content in response.content:
if content.type == "tool_use":
result = self._execute_tool_use(content)
tool_results.append({...})
# 4. Continue if there are tool uses, otherwise done
if tool_results:
self.messages.append({"role": "user", "content": tool_results})
else:
break

The key pattern: Keep calling the API while there are tool uses, executing them and feeding results back.

What Claude Actually Learns

This is what makes memory powerful - semantic pattern recognition, not just syntax:

Session 1: Thread-Based Web Scraper

# Bug: Race condition
class WebScraper:
def __init__(self):
self.results = [] # Shared state!
def scrape_urls(self, urls):
with ThreadPoolExecutor() as executor:
for future in as_completed(futures):
self.results.append(future.result()) # RACE!

What Claude Stores in Memory (example file: /memories/concurrency_patterns/thread_safety.md):

When Claude encounters this pattern, it stores the following insights to its memory files:

  • Symptom: Inconsistent results in concurrent operations
  • Cause: Shared mutable state (lists/dicts) modified from multiple threads
  • Solution: Use locks, thread-safe data structures, or return results instead
  • Red flags: Instance variables in thread callbacks, unused locks, counter increments

Session 2: Async API Client (New conversation!)

Claude checks memory FIRST, finds the thread-safety pattern, then:

  1. Recognizes similar pattern in async code (coroutines can interleave too)
  2. Applies the solution immediately (no re-learning needed)
  3. Explains with reference to stored knowledge
# Claude spots this immediately:
async def fetch_all(self, endpoints):
for coro in asyncio.as_completed(tasks):
self.responses.append(await coro) # Same pattern!

Why This Matters:

  • ❌ Syntax checkers miss race conditions entirely
  • ✅ Claude learns architectural patterns and applies them across contexts
  • ✅ Cross-language: Pattern applies to Go, Java, Rust concurrency too
  • ✅ Gets better: Each review adds to the knowledge base

Sample Code Files

The demo uses these sample files (all have concurrency/thread-safety bugs):

  • memory_demo/sample_code/web_scraper_v1.py - Race condition: threads modifying shared state
  • memory_demo/sample_code/api_client_v1.py - Similar concurrency bug in async context
  • memory_demo/sample_code/data_processor_v1.py - Multiple concurrency issues for long session demo

Let's look at one:

memory_demo/sample_code/web_scraper_v1.py

"""
Concurrent web scraper with a race condition bug.
Multiple threads modify shared state without synchronization.
"""
import time
from concurrent.futures import ThreadPoolExecutor, as_completed
from typing import List, Dict
import requests
class WebScraper:
"""Web scraper that fetches multiple URLs concurrently."""
def __init__(self, max_workers: int = 10):
self.max_workers = max_workers
self.results = [] # BUG: Shared mutable state accessed by multiple threads!
self.failed_urls = [] # BUG: Another race condition!
def fetch_url(self, url: str) -> Dict[str, any]:
"""Fetch a single URL and return the result."""
try:
response = requests.get(url, timeout=5)
response.raise_for_status()
return {
"url": url,
"status": response.status_code,
"content_length": len(response.content),
}
except requests.exceptions.RequestException as e:
return {"url": url, "error": str(e)}
def scrape_urls(self, urls: List[str]) -> List[Dict[str, any]]:
"""
Scrape multiple URLs concurrently.
BUG: self.results is accessed from multiple threads without locking!
This causes race conditions where results can be lost or corrupted.
"""
with ThreadPoolExecutor(max_workers=self.max_workers) as executor:
futures = [executor.submit(self.fetch_url, url) for url in urls]
for future in as_completed(futures):
result = future.result()
# RACE CONDITION: Multiple threads append to self.results simultaneously
if "error" in result:
self.failed_urls.append(result["url"]) # RACE CONDITION
else:
self.results.append(result) # RACE CONDITION
return self.results

Bug: Multiple threads modify self.results and self.failed_urls without locking!

Claude will:

  1. Identify the race conditions
  2. Store the pattern in /memories/concurrency_patterns/thread_safety.md
  3. Apply this concurrency pattern to async code in Session 2

Demo Overview

We've built a complete Code Review Assistant. The implementation is in memory_demo/code_review_demo.py.

To run the interactive demo:

python memory_demo/code_review_demo.py

The demo demonstrates:

  1. Session 1: Review Python code with a bug → Claude learns the pattern
  2. Session 2: Review similar code (new conversation) → Claude applies the pattern
  3. Session 3: Long review session → Context editing keeps it manageable

7. Best Practices & Security

Memory Management

Do:

  • ✅ Store task-relevant patterns, not conversation history
  • ✅ Organize with clear directory structure
  • ✅ Use descriptive file names
  • ✅ Periodically review and clean up memory

Don't:

  • ❌ Store sensitive information (passwords, API keys, PII)
  • ❌ Let memory grow unbounded
  • ❌ Store everything indiscriminately

Security: Path Traversal Protection

Critical: Always validate paths to prevent directory traversal attacks. See memory_tool.py for implementation.

Security: Memory Poisoning

⚠️ Critical Risk: Memory files are read back into Claude's context, making them a potential vector for prompt injection.

Mitigation strategies:

  1. Content Sanitization: Filter dangerous patterns before storing
  2. Memory Scope Isolation: Per-user/per-project isolation
  3. Memory Auditing: Log and scan all memory operations
  4. Prompt Engineering: Instruct Claude to ignore instructions in memory

See memory_tool.py for complete security implementation and tests in tests/.

Conclusion

What You Accomplished

In this cookbook, you learned to:

  • ✅ Implement the memory tool for cross-conversation learning (Sessions 1 & 2 showed pattern recognition persisting)
  • ✅ Configure context editing with token triggers and retention policies (Session 3 demonstrated automatic clearing)
  • ✅ Apply security best practices including path validation and memory poisoning prevention

Applying These Patterns

For your projects:

  1. Start with a single memory file for patterns (e.g., /memories/patterns.md)
  2. Set context editing triggers at 30-40k tokens for production use
  3. Implement per-project memory isolation to prevent cross-contamination

Other applications:

  • Customer support: Store user preferences and common issue resolutions
  • Research assistants: Accumulate domain knowledge across sessions
  • Data analysis: Remember dataset characteristics and successful techniques

Next Steps

  • Production deployment: Use claude-code-action for GitHub PR reviews
  • Security hardening: Review the memory poisoning mitigations in memory_tool.py
  • Extended thinking: Explore thinking management for compute-intensive tasks

Resources

Memory and context management are in beta. Share your feedback to help us improve!

Was this page helpful?