Claude Cookbook

Programmatic tool calling (PTC)

Reduce latency and token consumption by letting Claude write code that calls tools programmatically in the code execution environment.

Pedram Navid
Pedram Navid
@PedramNavid
Published on November 24, 2025
Was this page helpful?

Programatic Tool Calling (PTC) with the Claude API

Programmatic Tool Calling (PTC) allows Claude to write code that calls tools programmatically within the Code Execution environment, rather than requiring round-trips through the model for each tool invocation. This substantially reduces end-to-end latency for multiple tool calls, and can dramatically reduce token consumption by allowing the model to write code that removes irrelevant context before it hits the model’s context window (for example, by grepping for key information within large and noisy files).

When faced with third-party APIs and tools that you may not be able to modify directly, PTC can help reduce usage of context by allowing Claude to write code that can be invoked in the Code Execution environment.

In this cookbook, we will work with a mock API for team expense management. The API is designed to require multiple invocations and will return large results which help illustrate the benefits of Programmatic Tool Calling.

By the end of this cookbook, you'll be able to:

  • Understand the difference between regular tool calling and programatic tool calling (PTC)
  • Write agents that leverage PTC

Prerequisites

Before following this guide, ensure you have:

Required Knowledge

  • Python fundamentals - comfortable with async/await, functions, and basic data structures
  • Basic understanding of agentic patterns and tool calling

Required Tools

  • Python 3.11 or higher
  • Anthropic API key
  • Anthropic Python SDK >= 0.72

Setup

First, install the required dependencies:

# %pip install -r requirements.txt

Note: Ensure your .env file contains:

ANTHROPIC_API_KEY=your_key_here

Load your environment variables and configure the client. We also load a helper utility to visualize Claude message responses.

from dotenv import load_dotenv
from utils.visualize import visualize
load_dotenv()
MODEL = "claude-sonnet-4-6"
viz = visualize(auto_show=True)

Understanding the Third-Party API

In utils/team_expense_api.py, there are three functions defined: get_team_members, get_expenses, and get_custom_budget. The get_team_members function allows us to retrieve all employees in a given department with their role, level, and contact information. The get_expenses function returns all expense line items for an employee in a specific quarter—this can be several hundred records per employee, with each record containing extensive metadata including receipt URLs, approval chains, merchant details, and more. The get_custom_budget function checks if a specific employee has a custom travel budget exception (otherwise they use the standard $5,000 quarterly limit).

In this scenario, we need to analyze team expenses and identify which employees have exceeded their budgets. Traditionally, we might manually pull expense reports for each person, sum up their expenses by category, compare against budget limits (checking for custom budget exceptions), and compile a report. Instead, we will ask Claude to perform this analysis for us, using the available tools to retrieve team data, fetch potentially hundreds of expense line items with rich metadata, and determine who has gone over budget.

The key challenge here is that each employee may have 100+ expense line items that need to be fetched, parsed, and aggregated—and the get_custom_budget tool can only be called after analyzing expenses to see if someone exceeded the standard budget. This creates a sequential dependency chain that makes this an ideal use case for demonstrating the benefits of Programmatic Tool Calling.

We'll pass our tool definitions to the messages API and ask Claude to perform the analysis. Read the docs on implementing tool use if you are not familiar with how tool use works with Claude's API.

import json
import anthropic
from utils.team_expense_api import get_custom_budget, get_expenses, get_team_members
client = anthropic.Anthropic()
# Tool definitions for the team expense API
tools = [
{
"name": "get_team_members",
"description": 'Returns a list of team members for a given department. Each team member includes their ID, name, role, level (junior, mid, senior, staff, principal), and contact information. Use this to get a list of people whose expenses you want to analyze. Available departments are: engineering, sales, and marketing.\n\nRETURN FORMAT: Returns a JSON string containing an ARRAY of team member objects (not wrapped in an outer object). Parse with json.loads() to get a list. Example: [{"id": "ENG001", "name": "Alice", ...}, {"id": "ENG002", ...}]',
"input_schema": {
"type": "object",
"properties": {
"department": {
"type": "string",
"description": "The department name. Case-insensitive.",
}
},
"required": ["department"],
},
"input_examples": [
{"department": "engineering"},
{"department": "sales"},
{"department": "marketing"},
],
},
{
"name": "get_expenses",
"description": "Returns all expense line items for a given employee in a specific quarter. Each expense includes extensive metadata: date, category, description, amount (in USD), currency, status (approved, pending, rejected), receipt URL, approval chain, merchant name and location, payment method, and project codes. An employee may have 20-50+ expense line items per quarter, and each line item contains substantial metadata for audit and compliance purposes. Categories include: 'travel' (flights, trains, rental cars, taxis, parking), 'lodging' (hotels, airbnb), 'meals', 'software', 'equipment', 'conference', 'office', and 'internet'. IMPORTANT: Only expenses with status='approved' should be counted toward budget limits.\n\nRETURN FORMAT: Returns a JSON string containing an ARRAY of expense objects (not wrapped in an outer object with an 'expenses' key). Parse with json.loads() to get a list directly. Example: [{\"expense_id\": \"ENG001_Q3_001\", \"amount\": 1250.50, \"category\": \"travel\", ...}, {...}]",
"input_schema": {
"type": "object",
"properties": {
"employee_id": {
"type": "string",
"description": "The unique employee identifier",
},
"quarter": {
"type": "string",
"description": "Quarter identifier: 'Q1', 'Q2', 'Q3', or 'Q4'",
},
},
"required": ["employee_id", "quarter"],
},
"input_examples": [
{"employee_id": "ENG001", "quarter": "Q3"},
{"employee_id": "SAL002", "quarter": "Q1"},
{"employee_id": "MKT001", "quarter": "Q4"},
],
},
{
"name": "get_custom_budget",
"description": 'Get the custom quarterly travel budget for a specific employee. Most employees have a standard $5,000 quarterly travel budget. However, some employees have custom budget exceptions based on their role requirements. This function checks if a specific employee has a custom budget assigned.\n\nRETURN FORMAT: Returns a JSON string containing a SINGLE OBJECT (not an array). Parse with json.loads() to get a dict. Example: {"user_id": "ENG001", "has_custom_budget": false, "travel_budget": 5000, "reason": "Standard", "currency": "USD"}',
"input_schema": {
"type": "object",
"properties": {
"user_id": {
"type": "string",
"description": "The unique employee identifier",
}
},
"required": ["user_id"],
},
"input_examples": [
{"user_id": "ENG001"},
{"user_id": "SAL002"},
{"user_id": "MKT001"},
],
},
]
tool_functions = {
"get_team_members": get_team_members,
"get_expenses": get_expenses,
"get_custom_budget": get_custom_budget,
}

Traditional Tool Calling (Baseline)

In this first example, we'll use traditional tool calling to establish our baseline.

We'll call the messages.create API with our initial query. When the model stops with a tool_use reason, we will execute the tool as requested, and then add the output from the tool to the messages and call the model again.

import time
from anthropic.types import TextBlock, ToolUseBlock
from anthropic.types.beta import (
BetaMessageParam as MessageParam,
)
from anthropic.types.beta import (
BetaTextBlock,
BetaToolUseBlock,
)
messages: list[MessageParam] = []
def run_agent_without_ptc(user_message):
"""Run agent using traditional tool calling"""
messages.append({"role": "user", "content": user_message})
total_tokens = 0
start_time = time.time()
api_counter = 0
while True:
response = client.beta.messages.create(
model=MODEL,
max_tokens=4000,
tools=tools,
messages=messages,
betas=["advanced-tool-use-2025-11-20"],
)
api_counter += 1
# Track token usage
total_tokens += response.usage.input_tokens + response.usage.output_tokens
viz.capture(response)
if response.stop_reason == "end_turn":
# Extract the first text block from the response
final_response = next(
(
block.text
for block in response.content
if isinstance(block, (BetaTextBlock, TextBlock))
),
None,
)
elapsed_time = time.time() - start_time
return final_response, messages, total_tokens, elapsed_time, api_counter
# Process tool calls
if response.stop_reason == "tool_use":
# First, add the assistant's response to messages
messages.append({"role": "assistant", "content": response.content})
# Collect all tool results
tool_results = []
for block in response.content:
if isinstance(block, (BetaToolUseBlock, ToolUseBlock)):
tool_name = block.name
tool_input = block.input
tool_use_id = block.id
result = tool_functions[tool_name](**tool_input)
content = str(result)
tool_result = {
"type": "tool_result",
"tool_use_id": tool_use_id,
"content": content,
}
tool_results.append(tool_result)
# Append all tool results at once after collecting them
messages.append({"role": "user", "content": tool_results})
else:
print(f"\nUnexpected stop reason: {response.stop_reason}")
elapsed_time = time.time() - start_time
final_response = next(
(
block.text
for block in response.content
if isinstance(block, (BetaTextBlock, TextBlock))
),
f"Stopped with reason: {response.stop_reason}",
)
return final_response, messages, total_tokens, elapsed_time, api_counter

Our initial query to the model provides some instructions to help guide the model. For brevity, we've asked the model to only call each tool once. For deeper investigations, the model may wish to look into multiple systems or time spans.

query = "Which engineering team members exceeded their Q3 travel budget? Standard quarterly travel budget is $5,000. However, some employees have custom budget limits. For anyone who exceeded the $5,000 standard budget, check if they have a custom budget exception. If they do, use that custom limit instead to determine if they truly exceeded their budget."
# Run the agent
result, conversation, total_tokens, elapsed_time, api_count_without_ptc = run_agent_without_ptc(
query
)
print(f"Result: {result}")
print(f"API calls made: {api_count_without_ptc}")
print(f"Total tokens used: {total_tokens:,}")
print(f"Total time taken: {elapsed_time:.2f}s")
╭────────────────────────────────────────────── Claude API Response ──────────────────────────────────────────────╮
│ Claude Message (assistant) │ tokens: 1,859 in • 85 out • 1,944 total                                            │
│ ├── Model: claude-sonnet-4-6                                                                           │
│ ├── Stop Reason: tool_use                                                                                       │
│ └── Content (2 blocks)                                                                                          │
│     ├── Block 1                                                                                                 │
│     │   └── Text                                                                                                │
│     │       └── I'll help you identify which engineering team members exceeded their Q3 travel budget. Let me   │
│     │           start by getting the list of engineering team members.                                          │
│     └── Block 2                                                                                                 │
│         └── Tool Use: get_team_members                                                                          │
│             ├── ID: toolu_01LuouuJYp1sSvBe2Du7EG7v                                                              │
│             ├── Caller: model (direct)                                                                          │
│             └── Input:                                                                                          │
│                 └── {                                                                                           │
│                       "department": "engineering"                                                               │
│                     }                                                                                           │
╰─────────────────────────────────────────────────────────────────────────────────────────────────────────────────╯

╭────────────────────────────── Claude API Response ───────────────────────────────╮
│ Claude Message (assistant) │ tokens: 2,473 in • 497 out • 2,970 total            │
│ ├── Model: claude-sonnet-4-6                                            │
│ ├── Stop Reason: tool_use                                                        │
│ └── Content (9 blocks)                                                           │
│     ├── Block 1                                                                  │
│     │   └── Text                                                                 │
│     │       └── Now let me get the Q3 expenses for all engineering team members: │
│     ├── Block 2                                                                  │
│     │   └── Tool Use: get_expenses                                               │
│     │       ├── ID: toolu_01Wu8LLTT2sKTTqpVwGT65Lj                               │
│     │       ├── Caller: model (direct)                                           │
│     │       └── Input:                                                           │
│     │           └── {                                                            │
│     │                 "employee_id": "ENG001",                                   │
│     │                 "quarter": "Q3"                                            │
│     │               }                                                            │
│     ├── Block 3                                                                  │
│     │   └── Tool Use: get_expenses                                               │
│     │       ├── ID: toolu_01KzjQ5mQJa9ocWjCGzYkD9F                               │
│     │       ├── Caller: model (direct)                                           │
│     │       └── Input:                                                           │
│     │           └── {                                                            │
│     │                 "employee_id": "ENG002",                                   │
│     │                 "quarter": "Q3"                                            │
│     │               }                                                            │
│     ├── Block 4                                                                  │
│     │   └── Tool Use: get_expenses                                               │
│     │       ├── ID: toolu_01RjjhZTg9JsKXE5E9S6Foho                               │
│     │       ├── Caller: model (direct)                                           │
│     │       └── Input:                                                           │
│     │           └── {                                                            │
│     │                 "employee_id": "ENG003",                                   │
│     │                 "quarter": "Q3"                                            │
│     │               }                                                            │
│     ├── Block 5                                                                  │
│     │   └── Tool Use: get_expenses                                               │
│     │       ├── ID: toolu_013xqpxpfc2N9rP5W5uMLAo9                               │
│     │       ├── Caller: model (direct)                                           │
│     │       └── Input:                                                           │
│     │           └── {                                                            │
│     │                 "employee_id": "ENG004",                                   │
│     │                 "quarter": "Q3"                                            │
│     │               }                                                            │
│     ├── Block 6                                                                  │
│     │   └── Tool Use: get_expenses                                               │
│     │       ├── ID: toolu_019zfzG6Wox8iDqy1dUXiH3t                               │
│     │       ├── Caller: model (direct)                                           │
│     │       └── Input:                                                           │
│     │           └── {                                                            │
│     │                 "employee_id": "ENG005",                                   │
│     │                 "quarter": "Q3"                                            │
│     │               }                                                            │
│     ├── Block 7                                                                  │
│     │   └── Tool Use: get_expenses                                               │
│     │       ├── ID: toolu_01RxfTz11tzvbVE7oEtqHaVB                               │
│     │       ├── Caller: model (direct)                                           │
│     │       └── Input:                                                           │
│     │           └── {                                                            │
│     │                 "employee_id": "ENG006",                                   │
│     │                 "quarter": "Q3"                                            │
│     │               }                                                            │
│     ├── Block 8                                                                  │
│     │   └── Tool Use: get_expenses                                               │
│     │       ├── ID: toolu_01FsFEtK1gTEPxg56eVrhhf6                               │
│     │       ├── Caller: model (direct)                                           │
│     │       └── Input:                                                           │
│     │           └── {                                                            │
│     │                 "employee_id": "ENG007",                                   │
│     │                 "quarter": "Q3"                                            │
│     │               }                                                            │
│     └── Block 9                                                                  │
│         └── Tool Use: get_expenses                                               │
│             ├── ID: toolu_01Ctq9dZbvzaVSLSZe86MTzb                               │
│             ├── Caller: model (direct)                                           │
│             └── Input:                                                           │
│                 └── {                                                            │
│                       "employee_id": "ENG008",                                   │
│                       "quarter": "Q3"                                            │
│                     }                                                            │
╰──────────────────────────────────────────────────────────────────────────────────╯

╭────────────────────────────────────────────── Claude API Response ──────────────────────────────────────────────╮
│ Claude Message (assistant) │ tokens: 51,744 in • 290 out • 52,034 total                                         │
│ ├── Model: claude-sonnet-4-6                                                                           │
│ ├── Stop Reason: tool_use                                                                                       │
│ └── Content (7 blocks)                                                                                          │
│     ├── Block 1                                                                                                 │
│     │   └── Text                                                                                                │
│     │       └── Now let me calculate the approved travel expenses for each engineer and identify who exceeded   │
│     │           $5,000:                                                                                         │
│     ├── Block 2                                                                                                 │
│     │   └── Tool Use: get_custom_budget                                                                         │
│     │       ├── ID: toolu_013oegKwjvToLwEW1daDD8av                                                              │
│     │       ├── Caller: model (direct)                                                                          │
│     │       └── Input:                                                                                          │
│     │           └── {                                                                                           │
│     │                 "user_id": "ENG001"                                                                       │
│     │               }                                                                                           │
│     ├── Block 3                                                                                                 │
│     │   └── Tool Use: get_custom_budget                                                                         │
│     │       ├── ID: toolu_0162W4Ycr9FcVVED65exjAj4                                                              │
│     │       ├── Caller: model (direct)                                                                          │
│     │       └── Input:                                                                                          │
│     │           └── {                                                                                           │
│     │                 "user_id": "ENG003"                                                                       │
│     │               }                                                                                           │
│     ├── Block 4                                                                                                 │
│     │   └── Tool Use: get_custom_budget                                                                         │
│     │       ├── ID: toolu_01JcTX5rnwFxA99Am33gXmh6                                                              │
│     │       ├── Caller: model (direct)                                                                          │
│     │       └── Input:                                                                                          │
│     │           └── {                                                                                           │
│     │                 "user_id": "ENG005"                                                                       │
│     │               }                                                                                           │
│     ├── Block 5                                                                                                 │
│     │   └── Tool Use: get_custom_budget                                                                         │
│     │       ├── ID: toolu_01QwNJz1wGeV5VeZoCd4ByER                                                              │
│     │       ├── Caller: model (direct)                                                                          │
│     │       └── Input:                                                                                          │
│     │           └── {                                                                                           │
│     │                 "user_id": "ENG006"                                                                       │
│     │               }                                                                                           │
│     ├── Block 6                                                                                                 │
│     │   └── Tool Use: get_custom_budget                                                                         │
│     │       ├── ID: toolu_01KoJ4gzfiu1TPccLJB86Wiq                                                              │
│     │       ├── Caller: model (direct)                                                                          │
│     │       └── Input:                                                                                          │
│     │           └── {                                                                                           │
│     │                 "user_id": "ENG007"                                                                       │
│     │               }                                                                                           │
│     └── Block 7                                                                                                 │
│         └── Tool Use: get_custom_budget                                                                         │
│             ├── ID: toolu_01MxeFPzHot9aE5fPuniFkui                                                              │
│             ├── Caller: model (direct)                                                                          │
│             └── Input:                                                                                          │
│                 └── {                                                                                           │
│                       "user_id": "ENG008"                                                                       │
│                     }                                                                                           │
╰─────────────────────────────────────────────────────────────────────────────────────────────────────────────────╯

╭────────────────────────────────────────────── Claude API Response ──────────────────────────────────────────────╮
│ Claude Message (assistant) │ tokens: 52,533 in • 992 out • 53,525 total                                         │
│ ├── Model: claude-sonnet-4-6                                                                           │
│ ├── Stop Reason: end_turn                                                                                       │
│ └── Content (1 blocks)                                                                                          │
│     └── Block 1                                                                                                 │
│         └── Text                                                                                                │
│             └── Now let me analyze the data. I'll calculate the approved travel expenses for each engineer:     │
│                                                                                                                 │
│                 **Analysis of Q3 Travel Expenses:**                                                             │
│                                                                                                                 │
│                 **ENG001 - Alice Chen (Senior Software Engineer)**                                              │
│                 - Approved travel expenses: $1,161.04 + $18.63 + $13.21 + $36.55 + $1,440.42 + $166.46 + $48.43 │
│                 + $1,124.56 + $1,245.90 + $1,498.42 = **$6,753.62**                                             │
│                 - Budget: $5,000 (Standard)                                                                     │
│                 - **EXCEEDED by $1,753.62** ❌                                                                  │
│                                                                                                                 │
│                 **ENG002 - Bob Martinez (Staff Engineer)**                                                      │
│                 - Approved travel expenses: $180.16 + $10.07 + $20.76 = **$210.99**                             │
│                 - Budget: $5,000 (Standard)                                                                     │
│                 - Under budget ✓                                                                                │
│                                                                                                                 │
│                 **ENG003 - Carol White (Software Engineer)**                                                    │
│                 - Approved travel expenses: $24.75 + $424.74 + $1,397.17 + $1,026.12 + $1,288.36 + $1,128.90 +  │
│                 $1,148.42 + $45.03 = **$6,483.49**                                                              │
│                 - Budget: $5,000 (Standard)                                                                     │
│                 - **EXCEEDED by $1,483.49** ❌                                                                  │
│                                                                                                                 │
│                 **ENG004 - David Kim (Principal Engineer)**                                                     │
│                 - Approved travel expenses: $21.68 + $46.12 + $1,008.68 + $46.43 = **$1,122.91**                │
│                 - Budget: $5,000 (Standard)                                                                     │
│                 - Under budget ✓                                                                                │
│                                                                                                                 │
│                 **ENG005 - Emma Johnson (Junior Software Engineer)                                              │
│                 ... (truncated)                                                                                 │
╰─────────────────────────────────────────────────────────────────────────────────────────────────────────────────╯

Result: Now let me analyze the data. I'll calculate the approved travel expenses for each engineer:

**Analysis of Q3 Travel Expenses:**

**ENG001 - Alice Chen (Senior Software Engineer)**
- Approved travel expenses: $1,161.04 + $18.63 + $13.21 + $36.55 + $1,440.42 + $166.46 + $48.43 + $1,124.56 + $1,245.90 + $1,498.42 = **$6,753.62**
- Budget: $5,000 (Standard)
- **EXCEEDED by $1,753.62** ❌

**ENG002 - Bob Martinez (Staff Engineer)**
- Approved travel expenses: $180.16 + $10.07 + $20.76 = **$210.99**
- Budget: $5,000 (Standard)
- Under budget ✓

**ENG003 - Carol White (Software Engineer)**
- Approved travel expenses: $24.75 + $424.74 + $1,397.17 + $1,026.12 + $1,288.36 + $1,128.90 + $1,148.42 + $45.03 = **$6,483.49**
- Budget: $5,000 (Standard)
- **EXCEEDED by $1,483.49** ❌

**ENG004 - David Kim (Principal Engineer)**
- Approved travel expenses: $21.68 + $46.12 + $1,008.68 + $46.43 = **$1,122.91**
- Budget: $5,000 (Standard)
- Under budget ✓

**ENG005 - Emma Johnson (Junior Software Engineer)**
- Approved travel expenses: $450.00 + $1,376.36 + $1,164.49 + $151.55 + $1,253.88 = **$4,396.28**
- Budget: $5,000 (Standard)
- Under budget ✓

**ENG006 - Frank Liu (Senior Software Engineer)**
- Approved travel expenses: $596.48 + $1,018.71 + $1,193.82 + $159.08 + $1,112.11 + $24.97 = **$4,105.17**
- Budget: $5,000 (Standard)
- Under budget ✓

**ENG007 - Grace Taylor (Software Engineer)**
- Approved travel expenses: $1,476.63 + $39.85 + $1,220.19 + $189.16 + $1,032.52 + $1,331.00 = **$5,289.35**
- Budget: $5,000 (Standard)
- **EXCEEDED by $289.35** ❌

**ENG008 - Henry Park (Staff Engineer)**
- Approved travel expenses: $15.63 + $166.05 + $1,018.94 + $1,224.34 + $1,120.32 + $1,345.90 = **$4,891.18**
- Budget: $5,000 (Standard)
- Under budget ✓

---

## Summary: Engineering Team Members Who Exceeded Their Q3 Travel Budget

**3 team members exceeded their quarterly travel budget:**

1. **Alice Chen (ENG001)** - Senior Software Engineer
   - Travel expenses: **$6,753.62**
   - Budget: $5,000
   - **Over budget by $1,753.62 (35% over)**

2. **Carol White (ENG003)** - Software Engineer
   - Travel expenses: **$6,483.49**
   - Budget: $5,000
   - **Over budget by $1,483.49 (30% over)**

3. **Grace Taylor (ENG007)** - Software Engineer
   - Travel expenses: **$5,289.35**
   - Budget: $5,000
   - **Over budget by $289.35 (6% over)**

All three employees have the standard $5,000 quarterly travel budget with no custom exceptions.
API calls made: 4
Total tokens used: 110,473
Total time taken: 35.38s

Great! We can see that Claude was able to use the available tools successfully to identify which team members exceeded their travel budgets. However, we can also see that we used a lot of tokens to accomplish this task. Claude had to ingest all the expense line items through its context window—potentially 100+ records per employee, each with extensive metadata including receipt URLs, approval chains, merchant information, and more—in order to parse them, sum up the totals by category, and compare against budget limits.

Additionally, the traditional tool calling approach requires multiple sequential round trips: first fetching team members, then expenses for each person, then checking custom budgets for those who exceeded the standard limit. Each round trip adds latency, and all the rich metadata from expense records flows through the model's context.

Let's see if we can use PTC to improve performance by allowing Claude to write code that processes these large datasets in the code execution environment instead.

To enable PTC on tools, we must first add the allowed_callers field to any tool that should be callable via code execution.

Key points to consider

  • Tools without allowed_callers default to model-only invocation
  • Tools can be invoked by both the model AND code execution by including multiple callers: ["direct", "code_execution_20250825"]
  • Only opt in tools that are safe for programmatic/repeated execution.
import copy
ptc_tools = copy.deepcopy(tools)
for tool in ptc_tools:
tool["allowed_callers"] = ["code_execution_20250825"] # type: ignore
# Add the code execution tool
ptc_tools.append(
{
"type": "code_execution_20250825", # type: ignore
"name": "code_execution",
}
)

Now that we've updated our tool definitions to allow programmatic tool calling, we can run our agent with PTC. In order to do so, we've had to make a few changes to our function. We must use the beta messages API.

  1. We've added "advanced-tool-use-2025-11-20" to betas.
  2. We pass in the container_id if it is defined with our request. This is only necessary for stateful workflows like ours. In single-turn workflows this is not required.
  3. We can check the caller field in the tool_use block to determine if this tool call is from a direct model invocation or from programmatic invocation.

Note that in either case, we send our tool results via the Claude API, however only direct invocations will be "seen" by the model. code_execution_20250825 types will only be seen my the code execution container.

messages = []
def run_agent_with_ptc(user_message):
"""Run agent using PTC"""
messages.append({"role": "user", "content": user_message})
total_tokens = 0
start_time = time.time()
container_id = None
api_counter = 0
while True:
# Build request with PTC beta headers
request_params = {
"model": MODEL,
"max_tokens": 4000,
"tools": ptc_tools,
"messages": messages,
}
response = client.beta.messages.create(
**request_params,
betas=[
"advanced-tool-use-2025-11-20",
],
extra_body={"container": container_id} if container_id else None,
)
viz.capture(response)
api_counter += 1
# Track container for stateful execution
if hasattr(response, "container") and response.container:
container_id = response.container.id
print(f"\n[Container] ID: {container_id}")
if hasattr(response.container, "expires_at"):
# If the container has expired, we would need to restart our workflow. In our case, it completes before expiration.
print(f"[Container] Expires at: {response.container.expires_at}")
# Track token usage
total_tokens += response.usage.input_tokens + response.usage.output_tokens
if response.stop_reason == "end_turn":
# Extract the first text block from the response
final_response = next(
(block.text for block in response.content if isinstance(block, BetaTextBlock)),
None,
)
elapsed_time = time.time() - start_time
return final_response, messages, total_tokens, elapsed_time, api_counter
# As before, we process tool calls
if response.stop_reason == "tool_use":
# First, add the assistant's response to messages
messages.append({"role": "assistant", "content": response.content})
# Collect all tool results
tool_results = []
for block in response.content:
if isinstance(block, BetaToolUseBlock):
tool_name = block.name
tool_input = block.input
tool_use_id = block.id
# We can use caller type to understand how the tool was invoked
caller_type = block.caller["type"] # type: ignore
if caller_type == "code_execution_20250825":
print(f"[PTC] Tool called from code execution environment: {tool_name}")
elif caller_type == "direct":
print(f"[Direct] Tool called by model: {tool_name}")
result = tool_functions[tool_name](**tool_input)
# Format result as proper content for the API
if isinstance(result, list) and result and isinstance(result[0], str):
content = "\n".join(result)
elif isinstance(result, (dict, list)):
content = json.dumps(result)
else:
content = str(result)
tool_results.append(
{
"type": "tool_result",
"tool_use_id": tool_use_id,
"content": content,
}
)
messages.append({"role": "user", "content": tool_results})
else:
print(f"\nUnexpected stop reason: {response.stop_reason}")
elapsed_time = time.time() - start_time
final_response = next(
(block.text for block in response.content if isinstance(block, BetaTextBlock)),
f"Stopped with reason: {response.stop_reason}",
)
return final_response, messages, total_tokens, elapsed_time, api_counter
# Run the PTC agent
result_ptc, conversation_ptc, total_tokens_ptc, elapsed_time_ptc, api_count_with_ptc = (
run_agent_with_ptc(query)
)
╭────────────────────────────────────────────── Claude API Response ──────────────────────────────────────────────╮
│ Claude Message (assistant) │ tokens: 4,134 in • 539 out • 4,673 total                                           │
│ ├── Model: claude-sonnet-4-6                                                                           │
│ ├── Stop Reason: tool_use                                                                                       │
│ └── Content (3 blocks)                                                                                          │
│     ├── Block 1                                                                                                 │
│     │   └── Text                                                                                                │
│     │       └── I'll help you identify which engineering team members exceeded their Q3 travel budget. Let me   │
│     │           start by getting the engineering team members and their expenses.                               │
│     ├── Block 2                                                                                                 │
│     │   └── Server Tool Use                                                                                     │
│     │       ├── ID: srvtoolu_015mWPqaFni4B313UieCxbny                                                           │
│     │       ├── Caller: direct                                                                                  │
│     │       └── Code:                                                                                           │
│     │           └──    1                                                                                        │
│     │                  2 import asyncio                                                                         │
│     │                  3 import json                                                                            │
│     │                  4                                                                                        │
│     │                  5 async def main():                                                                      │
│     │                  6     # First, get all engineering team members                                          │
│     │                  7     team_members_json = await get_team_members({'department': 'engineering'})          │
│     │                  8     team_members = json.loads(team_members_json)                                       │
│     │                  9                                                                                        │
│     │                 10     print(f"Found {len(team_members)} engineering team members")                       │
│     │                 11                                                                                        │
│     │                 12     # Get Q3 expenses for all team members in parallel                                 │
│     │                 13     expense_tasks = [                                                                  │
│     │                 14         get_expenses({'employee_id': member['id'], 'quarter': 'Q3'})                   │
│     │                 15         for member in team_members                                                     │
│     │                 16     ]                                                                                  │
│     │                 17                                                                                        │
│     │                 18     expenses_results = await asyncio.gather(*expense_tasks)                            │
│     │                 19                                                                                        │
│     │                 20     # Calculate travel expenses for each member                                        │
│     │                 21     travel_spending = {}                                                               │
│     │                 22     for i, member in enumerate(team_members):                                          │
│     │                 23         expenses = json.loads(expenses_results[i])                                     │
│     │                 24         # Only count approved expenses in travel category                              │
│     │                 25         travel_total = sum(                                                            │
│     │                 26             expense['amount']                                                          │
│     │                 27             for expense in expenses                                                    │
│     │                 28             if expense['category'] == 'travel' and expense['status'] == 'approved'     │
│     │                 29         )                                                                              │
│     │                 30         travel_spending[member[                                                        │
│     │                 31 ... (truncated)                                                                        │
│     └── Block 3                                                                                                 │
│         └── Tool Use: get_team_members                                                                          │
│             ├── ID: toolu_016EtCE7G5rH645G3gvjzrP6                                                              │
│             ├── Caller: code execution environment                                                              │
│             └── Input:                                                                                          │
│                 └── {                                                                                           │
│                       "department": "engineering"                                                               │
│                     }                                                                                           │
╰─────────────────────────────────────────────────────────────────────────────────────────────────────────────────╯


[Container] ID: container_011CVSAwq5J4vNPi3A4P2Rwh
[Container] Expires at: 2025-11-24 05:41:17.467494+00:00
[PTC] Tool called from code execution environment: get_team_members

╭──────────────────── Claude API Response ────────────────────╮
│ Claude Message (assistant) │ tokens: 0 in • 0 out • 0 total │
│ ├── Model: claude-sonnet-4-6                       │
│ ├── Stop Reason: tool_use                                   │
│ └── Content (8 blocks)                                      │
│     ├── Block 1                                             │
│     │   └── Tool Use: get_expenses                          │
│     │       ├── ID: toolu_01Nq2au3W69RmDFZaSdqe6u1          │
│     │       ├── Caller: code execution environment          │
│     │       └── Input:                                      │
│     │           └── {                                       │
│     │                 "employee_id": "ENG007",              │
│     │                 "quarter": "Q3"                       │
│     │               }                                       │
│     ├── Block 2                                             │
│     │   └── Tool Use: get_expenses                          │
│     │       ├── ID: toolu_01YYw9cuTSXk7bu7P38qBz6P          │
│     │       ├── Caller: code execution environment          │
│     │       └── Input:                                      │
│     │           └── {                                       │
│     │                 "employee_id": "ENG005",              │
│     │                 "quarter": "Q3"                       │
│     │               }                                       │
│     ├── Block 3                                             │
│     │   └── Tool Use: get_expenses                          │
│     │       ├── ID: toolu_01Fyxxe2KmVpVmw4jJL2CXSz          │
│     │       ├── Caller: code execution environment          │
│     │       └── Input:                                      │
│     │           └── {                                       │
│     │                 "employee_id": "ENG008",              │
│     │                 "quarter": "Q3"                       │
│     │               }                                       │
│     ├── Block 4                                             │
│     │   └── Tool Use: get_expenses                          │
│     │       ├── ID: toolu_01J4ovDu2UJa9Se19vxKTa6y          │
│     │       ├── Caller: code execution environment          │
│     │       └── Input:                                      │
│     │           └── {                                       │
│     │                 "employee_id": "ENG006",              │
│     │                 "quarter": "Q3"                       │
│     │               }                                       │
│     ├── Block 5                                             │
│     │   └── Tool Use: get_expenses                          │
│     │       ├── ID: toolu_01T24CrvQYA3LqGfZftCmueC          │
│     │       ├── Caller: code execution environment          │
│     │       └── Input:                                      │
│     │           └── {                                       │
│     │                 "employee_id": "ENG003",              │
│     │                 "quarter": "Q3"                       │
│     │               }                                       │
│     ├── Block 6                                             │
│     │   └── Tool Use: get_expenses                          │
│     │       ├── ID: toolu_01HotYZN6sk3gMLkpdWXbdz4          │
│     │       ├── Caller: code execution environment          │
│     │       └── Input:                                      │
│     │           └── {                                       │
│     │                 "employee_id": "ENG004",              │
│     │                 "quarter": "Q3"                       │
│     │               }                                       │
│     ├── Block 7                                             │
│     │   └── Tool Use: get_expenses                          │
│     │       ├── ID: toolu_01AxvEqi3AKqdnH44kGH1U6E          │
│     │       ├── Caller: code execution environment          │
│     │       └── Input:                                      │
│     │           └── {                                       │
│     │                 "employee_id": "ENG002",              │
│     │                 "quarter": "Q3"                       │
│     │               }                                       │
│     └── Block 8                                             │
│         └── Tool Use: get_expenses                          │
│             ├── ID: toolu_01A4agznkK1jA4AyJo3H2jpg          │
│             ├── Caller: code execution environment          │
│             └── Input:                                      │
│                 └── {                                       │
│                       "employee_id": "ENG001",              │
│                       "quarter": "Q3"                       │
│                     }                                       │
╰─────────────────────────────────────────────────────────────╯


[Container] ID: container_011CVSAwq5J4vNPi3A4P2Rwh
[Container] Expires at: 2025-11-24 05:41:19.266670+00:00
[PTC] Tool called from code execution environment: get_expenses
[PTC] Tool called from code execution environment: get_expenses
[PTC] Tool called from code execution environment: get_expenses
[PTC] Tool called from code execution environment: get_expenses
[PTC] Tool called from code execution environment: get_expenses
[PTC] Tool called from code execution environment: get_expenses
[PTC] Tool called from code execution environment: get_expenses
[PTC] Tool called from code execution environment: get_expenses

╭─────────────────────────────────────── Claude API Response ───────────────────────────────────────╮
│ Claude Message (assistant) │ tokens: 4,751 in • 679 out • 5,430 total                             │
│ ├── Model: claude-sonnet-4-6                                                             │
│ ├── Stop Reason: tool_use                                                                         │
│ └── Content (6 blocks)                                                                            │
│     ├── Block 1                                                                                   │
│     │   └── Code Execution Result: Success (exit 0)                                               │
│     │       └── stdout:                                                                           │
│     │           └── Found 8 engineering team members                                              │
│     │                                                                                             │
│     │               Employees who exceeded $5,000 standard budget: 3                              │
│     │               ENG001: Alice Chen - $9177.88                                                 │
│     │               ENG003: Carol White - $6483.49                                                │
│     │               ENG007: Grace Taylor - $5289.35                                               │
│     │                                                                                             │
│     ├── Block 2                                                                                   │
│     │   └── Text                                                                                  │
│     │       └── Now let me check if any of these three employees have custom budget exceptions:   │
│     ├── Block 3                                                                                   │
│     │   └── Server Tool Use                                                                       │
│     │       ├── ID: srvtoolu_015GTpFmCbd2JPAQLAioB4Qb                                             │
│     │       ├── Caller: direct                                                                    │
│     │       └── Code:                                                                             │
│     │           └──    1                                                                          │
│     │                  2 import asyncio                                                           │
│     │                  3 import json                                                              │
│     │                  4                                                                          │
│     │                  5 async def main():                                                        │
│     │                  6     # Check custom budgets for the three employees who exceeded standard │
│     │                  7     exceeded_ids = ['ENG001', 'ENG003', 'ENG007']                        │
│     │                  8     exceeded_amounts = {                                                 │
│     │                  9         'ENG001': {'name': 'Alice Chen', 'travel_total': 9177.88},       │
│     │                 10         'ENG003': {'name': 'Carol White', 'travel_total': 6483.49},      │
│     │                 11         'ENG007': {'name': 'Grace Taylor', 'travel_total': 5289.35}      │
│     │                 12     }                                                                    │
│     │                 13                                                                          │
│     │                 14     # Get custom budgets in parallel                                     │
│     │                 15     budget_tasks = [                                                     │
│     │                 16         get_custom_budget({'user_id': emp_id})                           │
│     │                 17         for emp_id in exceeded_ids                                       │
│     │                 18     ]                                                                    │
│     │                 19                                                                          │
│     │                 20     budget_results = await asyncio.gather(*budget_tasks)                 │
│     │                 21                                                                          │
│     │                 22     # Analyze who truly exceeded their budget                            │
│     │                 23     truly_exceeded = []                                                  │
│     │                 24                                                                          │
│     │                 25     for i, emp_id in enumerate(exceeded_ids):                            │
│     │                 26         budget_info = json.loads(budget_results[i])                      │
│     │                 27         actual_budget = budget_info['travel_budget']                     │
│     │                 28         travel_total = exceeded_amounts[emp_id]['travel_total']          │
│     │                 29         name = exceeded_amounts[emp_id]['name']                          │
│     │                 30                                                                          │
│     │                 31         if travel_total > actua                                          │
│     │                 32 ... (truncated)                                                          │
│     ├── Block 4                                                                                   │
│     │   └── Tool Use: get_custom_budget                                                           │
│     │       ├── ID: toolu_01EaaJ3SikeniibPsEdAqXo8                                                │
│     │       ├── Caller: code execution environment                                                │
│     │       └── Input:                                                                            │
│     │           └── {                                                                             │
│     │                 "user_id": "ENG003"                                                         │
│     │               }                                                                             │
│     ├── Block 5                                                                                   │
│     │   └── Tool Use: get_custom_budget                                                           │
│     │       ├── ID: toolu_01E5bqQ4xKX7FTdhh6xLkw4E                                                │
│     │       ├── Caller: code execution environment                                                │
│     │       └── Input:                                                                            │
│     │           └── {                                                                             │
│     │                 "user_id": "ENG001"                                                         │
│     │               }                                                                             │
│     └── Block 6                                                                                   │
│         └── Tool Use: get_custom_budget                                                           │
│             ├── ID: toolu_01PLF38q7ndVQB4mqdqaFt7u                                                │
│             ├── Caller: code execution environment                                                │
│             └── Input:                                                                            │
│                 └── {                                                                             │
│                       "user_id": "ENG007"                                                         │
│                     }                                                                             │
╰───────────────────────────────────────────────────────────────────────────────────────────────────╯


[Container] ID: container_011CVSAwq5J4vNPi3A4P2Rwh
[Container] Expires at: 2025-11-24 05:41:33.430636+00:00
[PTC] Tool called from code execution environment: get_custom_budget
[PTC] Tool called from code execution environment: get_custom_budget
[PTC] Tool called from code execution environment: get_custom_budget

╭────────────────────────────────────────────── Claude API Response ──────────────────────────────────────────────╮
│ Claude Message (assistant) │ tokens: 5,611 in • 205 out • 5,816 total                                           │
│ ├── Model: claude-sonnet-4-6                                                                           │
│ ├── Stop Reason: end_turn                                                                                       │
│ └── Content (2 blocks)                                                                                          │
│     ├── Block 1                                                                                                 │
│     │   └── Code Execution Result: Success (exit 0)                                                             │
│     │       └── stdout:                                                                                         │
│     │           └── ENGINEERING TEAM MEMBERS WHO EXCEEDED THEIR Q3 TRAVEL BUDGET:                               │
│     │               ================================================================================            │
│     │                                                                                                           │
│     │               Alice Chen (ENG001)                                                                         │
│     │                 Budget Limit: $5,000.00 (Standard)                                                        │
│     │                 Travel Spending: $9,177.88                                                                │
│     │                 Exceeded By: $4,177.88                                                                    │
│     │                                                                                                           │
│     │               Carol White (ENG003)                                                                        │
│     │                 Budget Limit: $5,000.00 (Standard)                                                        │
│     │                 Travel Spending: $6,483.49                                                                │
│     │                 Exceeded By: $1,483.49                                                                    │
│     │                                                                                                           │
│     │               Grace Taylor (ENG007)                                                                       │
│     │                 Budget Limit: $5,000.00 (Standard)                                                        │
│     │                 Travel Spending: $5,289.35                                                                │
│     │                 Exceeded By: $289.35                                                                      │
│     │                                                                                                           │
│     └── Block 2                                                                                                 │
│         └── Text                                                                                                │
│             └── ## Summary                                                                                      │
│                                                                                                                 │
│                 **Three engineering team members exceeded their Q3 travel budget:**                             │
│                                                                                                                 │
│                 1. **Alice Chen (ENG001)**                                                                      │
│                    - Budget: $5,000 (Standard)                                                                  │
│                    - Spent: $9,177.88                                                                           │
│                    - Over budget by: **$4,177.88**                                                              │
│                                                                                                                 │
│                 2. **Carol White (ENG003)**                                                                     │
│                    - Budget: $5,000 (Standard)                                                                  │
│                    - Spent: $6,483.49                                                                           │
│                    - Over budget by: **$1,483.49**                                                              │
│                                                                                                                 │
│                 3. **Grace Taylor (ENG007)**                                                                    │
│                    - Budget: $5,000 (Standard)                                                                  │
│                    - Spent: $5,289.35                                                                           │
│                    - Over budget by: **$289.35**                                                                │
│                                                                                                                 │
│                 All three employees are on the standard $5,000 quarterly travel budget with no custom           │
│                 exceptions, so they all genuinely exceeded their allocated travel budget for Q3.                │
╰─────────────────────────────────────────────────────────────────────────────────────────────────────────────────╯
print(f"\n{'=' * 60}")
print(f"Result: {result_ptc}")
print(f"\n{'=' * 60}")
print("Performance Metrics:")
print(
f" Total API calls to Claude: {len([m for m in conversation_ptc if m['role'] == 'assistant'])}"
)
print(f" Total tokens used: {total_tokens_ptc:,}")
print(f" Total time taken: {elapsed_time_ptc:.2f}s")
============================================================
Result: ## Summary

**Three engineering team members exceeded their Q3 travel budget:**

1. **Alice Chen (ENG001)**
   - Budget: $5,000 (Standard)
   - Spent: $9,177.88
   - Over budget by: **$4,177.88**

2. **Carol White (ENG003)**
   - Budget: $5,000 (Standard)
   - Spent: $6,483.49
   - Over budget by: **$1,483.49**

3. **Grace Taylor (ENG007)**
   - Budget: $5,000 (Standard)
   - Spent: $5,289.35
   - Over budget by: **$289.35**

All three employees are on the standard $5,000 quarterly travel budget with no custom exceptions, so they all genuinely exceeded their allocated travel budget for Q3.

============================================================
Performance Metrics:
  Total API calls to Claude: 3
  Total tokens used: 15,919
  Total time taken: 34.88s

Performance Comparison

Let's compare the performance between traditional tool calling and PTC:

Note on API Call Count: You may notice that PTC requires more API calls in this example. This is because PTC writes more structured, sequential code that follows best practices—for instance, separating the expense fetching step from the budget checking step. Traditional tool calling can sometimes batch operations together in a single turn, but at the cost of sending all raw data through the model's context. The token efficiency gains from PTC far outweigh the minimal increase in round trips, especially when working with large, metadata-rich datasets.

import pandas as pd
# Create comparison dataframe
comparison_data = {
"Metric": [
"API Calls",
"Total Tokens",
"Elapsed Time (s)",
"Token Reduction",
"Time Reduction",
],
"Traditional": [
api_count_without_ptc,
f"{total_tokens:,}",
f"{elapsed_time:.2f}",
"-",
"-",
],
"PTC": [
api_count_with_ptc,
f"{total_tokens_ptc:,}",
f"{elapsed_time_ptc:.2f}",
f"{((total_tokens - total_tokens_ptc) / total_tokens * 100):.1f}%",
f"{((elapsed_time - elapsed_time_ptc) / elapsed_time * 100):.1f}%",
],
}
df = pd.DataFrame(comparison_data)
print(df.to_string(index=False))
Metric Traditional    PTC
       API Calls           4      4
    Total Tokens     110,473 15,919
Elapsed Time (s)       35.38  34.88
 Token Reduction           -  85.6%
  Time Reduction           -   1.4%

Key Takeaways

In this example, PTC demonstrated significant performance improvements through three core capabilities:

1. Context Preservation Through Large Data Parsing

This was the primary benefit demonstrated in our workflow. Claude wrote code to fetch and process hundreds of expense line items within the code execution environment. By processing this data programmatically, Claude parsed JSON, filtered by status, summed amounts by category, and compared against budget limits—all without sending the raw expense data and metadata through the model's context window. This resulted in a significant reduction in token usage.

2. Sequential Dependency Optimization

The API has a sequential dependency: get_custom_budget(user_id) which can only be called after analyzing expenses to identify who exceeded the standard $5,000 budget. In traditional tool calling, this requires multiple round trips—fetch team members, fetch expenses for each person, identify those over budget, then check their custom budgets one by one. With PTC, Claude writes code that orchestrates this entire workflow in the code execution environment, making programmatic tool calls in a loop and maintaining state across calls. This transforms what would be many sequential API round trips into fewer calls with smarter orchestration.

3. Computational Logic in Code Execution

Rather than requiring the model to mentally track and sum dozens of expenses with complex metadata, Claude delegated the arithmetic and aggregation logic to Python code. This reduced cognitive load on the model, ensured precise calculations, and kept irrelevant metadata (like receipt URLs and merchant locations) out of the model's context entirely.


When to Use PTC

PTC is most beneficial when:

  • Working with large, metadata-rich datasets that need filtering, parsing, or aggregation (like our expense analysis with receipt URLs, approval chains, merchant details, etc.)
  • Sequential dependencies exist where one tool call depends on the results of previous calls (like checking custom budgets only for employees who exceeded standard limits)
  • Multiple tool calls are needed in sequence or in loops across similar entities (checking expenses and budgets for each team member)
  • Computational logic can reduce what needs to flow through the model's context
  • Tools are safe for programmatic/repeated execution without human oversight

Conclusion

Our team expense analysis demonstrated PTC's strengths: dramatically reducing context consumption when working with large, metadata-rich datasets and optimizing workflows with sequential dependencies. By allowing Claude to write code that orchestrates tool calls and processes results programmatically, we achieved substantial token savings while maintaining accuracy and insight quality.

PTC is particularly valuable for workflows involving bulk data processing with rich metadata, repeated tool invocations with dependencies, or scenarios where raw tool outputs would otherwise pollute the model's context.

Next Steps

Try adapting this pattern to your own use cases:

  • Financial data analysis and reporting with sequential lookups
  • Multi-entity health checks that depend on initial scan results
  • Large file processing with metadata (CSV, JSON, XML parsing)
  • Database query result aggregation with follow-up queries
  • Batch API operations with conditional logic based on initial results
Was this page helpful?