Claude Cookbook

Tool search with embeddings

Scale Claude applications to thousands of tools using semantic embeddings for dynamic tool discovery.

Henry Keetay
Henry Keetay
@henrykeetay
Published on November 24, 2025
Was this page helpful?

Tool Search with Embeddings: Scaling Claude to Thousands of Tools

Building Claude applications with dozens of specialized tools quickly hits a wall: providing all tool definitions upfront consumes your context window, increases latency and costs, and makes it harder for Claude to find the right tool. Beyond ~100 tools, this approach becomes impractical.

Semantic tool search solves this by treating tools as discoverable resources. Instead of front-loading hundreds of definitions, you give Claude a single tool_search tool that returns relevant capabilities on demand, cutting context usage by 90%+ while enabling applications that scale to thousands of tools.

By the end of this cookbook, you'll be able to:

  • Implement client-side tool search to scale Claude applications from dozens to thousands of tools
  • Use semantic embeddings to dynamically discover relevant tools based on task context
  • Apply this pattern to domain-specific tool libraries (APIs, databases, internal systems)

This pattern is used in production by teams managing large tool ecosystems where context efficiency is critical. While we'll demonstrate with a small set of tools for clarity, the same approach scales seamlessly to libraries with hundreds or thousands of tools.

Prerequisites

Before following this guide, ensure you have:

Required Knowledge

  • Python fundamentals - comfortable with functions, dictionaries, and basic data structures
  • Basic understanding of Claude tool use - we recommend reading the Tool Use Guide first

Required Tools

Setup

First, install the required dependencies:

# Note: we use -q to avoid printing too much to stdout
# Use --only-binary to avoid build issues with pythran
%pip install --only-binary :all: -q anthropic sentence-transformers numpy python-dotenv
huggingface/tokenizers: The current process just got forked, after parallelism has already been used. Disabling parallelism to avoid deadlocks...
To disable this warning, you can either:
	- Avoid using `tokenizers` before the fork if possible
	- Explicitly set the environment variable TOKENIZERS_PARALLELISM=(true | false)

Note: you may need to restart the kernel to use updated packages.

Ensure your .env file contains:

ANTHROPIC_API_KEY=your_key_here

Load your environment variables and configure the client:

import json
import random
from datetime import datetime, timedelta
from typing import Any
import anthropic
import numpy as np
from dotenv import load_dotenv
from sentence_transformers import SentenceTransformer
# Load environment variables from .env file
load_dotenv()
# Define model constant for easy updates
MODEL = "claude-sonnet-5-5"
# Initialize Claude client (API key loaded from environment)
claude_client = anthropic.Anthropic()
# Load the SentenceTransformer model
# all-MiniLM-L6-v2 is a lightweight model with 384 dimensional embeddings
# It will be downloaded from HuggingFace on first use
print("Loading SentenceTransformer model...")
embedding_model = SentenceTransformer("sentence-transformers/all-MiniLM-L6-v2")
print("✓ Clients initialized successfully")
Loading SentenceTransformer model...
✓ Clients initialized successfully

Define Tool Library

Before we can implement semantic search, we need tools to search through. We'll create a library of 8 tools across two categories: Weather and Finance.

In production applications, you might manage hundreds or thousands of tools across your internal APIs, database operations, or third-party integrations. The semantic search approach scales to these larger libraries without modification - we're using a small set here purely for demonstration clarity.

# Define our tool library with 2 domains
TOOL_LIBRARY = [
# Weather Tools
{
"name": "get_weather",
"description": "Get the current weather in a given location",
"input_schema": {
"type": "object",
"properties": {
"location": {
"type": "string",
"description": "The city and state, e.g. San Francisco, CA",
},
"unit": {
"type": "string",
"enum": ["celsius", "fahrenheit"],
"description": "The unit of temperature",
},
},
"required": ["location"],
},
},
{
"name": "get_forecast",
"description": "Get the weather forecast for multiple days ahead",
"input_schema": {
"type": "object",
"properties": {
"location": {
"type": "string",
"description": "The city and state",
},
"days": {
"type": "number",
"description": "Number of days to forecast (1-10)",
},
},
"required": ["location", "days"],
},
},
{
"name": "get_timezone",
"description": "Get the current timezone and time for a location",
"input_schema": {
"type": "object",
"properties": {
"location": {
"type": "string",
"description": "City name or timezone identifier",
}
},
"required": ["location"],
},
},
{
"name": "get_air_quality",
"description": "Get current air quality index and pollutant levels for a location",
"input_schema": {
"type": "object",
"properties": {
"location": {
"type": "string",
"description": "City name or coordinates",
}
},
"required": ["location"],
},
},
# Finance Tools
{
"name": "get_stock_price",
"description": "Get the current stock price and market data for a given ticker symbol",
"input_schema": {
"type": "object",
"properties": {
"ticker": {
"type": "string",
"description": "Stock ticker symbol (e.g., AAPL, GOOGL)",
},
"include_history": {
"type": "boolean",
"description": "Include historical data",
},
},
"required": ["ticker"],
},
},
{
"name": "convert_currency",
"description": "Convert an amount from one currency to another using current exchange rates",
"input_schema": {
"type": "object",
"properties": {
"amount": {
"type": "number",
"description": "Amount to convert",
},
"from_currency": {
"type": "string",
"description": "Source currency code (e.g., USD)",
},
"to_currency": {
"type": "string",
"description": "Target currency code (e.g., EUR)",
},
},
"required": ["amount", "from_currency", "to_currency"],
},
},
{
"name": "calculate_compound_interest",
"description": "Calculate compound interest for investments over time",
"input_schema": {
"type": "object",
"properties": {
"principal": {
"type": "number",
"description": "Initial investment amount",
},
"rate": {
"type": "number",
"description": "Annual interest rate (as percentage)",
},
"years": {"type": "number", "description": "Number of years"},
"frequency": {
"type": "string",
"enum": ["daily", "monthly", "quarterly", "annually"],
"description": "Compounding frequency",
},
},
"required": ["principal", "rate", "years"],
},
},
{
"name": "get_market_news",
"description": "Get recent financial news and market updates for a specific company or sector",
"input_schema": {
"type": "object",
"properties": {
"query": {
"type": "string",
"description": "Company name, ticker symbol, or sector",
},
"limit": {
"type": "number",
"description": "Maximum number of news articles to return",
},
},
"required": ["query"],
},
},
]
print(f"✓ Defined {len(TOOL_LIBRARY)} tools in the library")
✓ Defined 8 tools in the library

Create Tool Embeddings

Semantic search works by comparing the meaning of text, rather than just searching for keywords. To enable this, we need to convert each tool definition into an embedding vector that captures its semantic meaning.

Since our tool definitions are structured JSON objects with names, descriptions, and parameters, we first convert each tool into a human-readable text representation, then generate embedding vectors using SentenceTransformer's all-MiniLM-L6-v2 model.

We picked this model because it is:

  • Lightweight and fast (only 384 dimensions vs 768+ for larger models)
  • Runs locally without requiring API calls
  • Sufficient for tool search (you can experiment with larger models for better accuracy)

Let's start by creating a function that converts tool definitions into searchable text:

def tool_to_text(tool: dict[str, Any]) -> str:
"""
Convert a tool definition into a text representation for embedding.
Combines the tool name, description, and parameter information.
"""
text_parts = [
f"Tool: {tool['name']}",
f"Description: {tool['description']}",
]
# Add parameter information
if "input_schema" in tool and "properties" in tool["input_schema"]:
params = tool["input_schema"]["properties"]
param_descriptions = []
for param_name, param_info in params.items():
param_desc = param_info.get("description", "")
param_type = param_info.get("type", "")
param_descriptions.append(f"{param_name} ({param_type}): {param_desc}")
if param_descriptions:
text_parts.append("Parameters: " + ", ".join(param_descriptions))
return "\n".join(text_parts)
# Test with one tool
sample_text = tool_to_text(TOOL_LIBRARY[0])
print("Sample tool text representation:")
print(sample_text)
Sample tool text representation:
Tool: get_weather
Description: Get the current weather in a given location
Parameters: location (string): The city and state, e.g. San Francisco, CA, unit (string): The unit of temperature

Now let's create embeddings for all our tools:

# Create embeddings for all tools
print("Creating embeddings for all tools...")
tool_texts = [tool_to_text(tool) for tool in TOOL_LIBRARY]
# Embed all tools at once using SentenceTransformer
# The model returns normalized embeddings by default
tool_embeddings = embedding_model.encode(tool_texts, convert_to_numpy=True)
print(f"✓ Created embeddings with shape: {tool_embeddings.shape}")
print(f" - {tool_embeddings.shape[0]} tools")
print(f" - {tool_embeddings.shape[1]} dimensions per embedding")
Creating embeddings for all tools...
✓ Created embeddings with shape: (8, 384)
  - 8 tools
  - 384 dimensions per embedding

With our tools embedded as vectors, we can now implement semantic search. If two pieces of text have similar meanings, their embedding vectors will be close together in vector space. We measure this "closeness" using cosine similarity.

The search process:

  1. Embed the query: Convert Claude's natural language search request into the same vector space as our tools
  2. Calculate similarity: Compute cosine similarity between the query vector and each tool vector
  3. Rank and return: Sort tools by similarity score and return the top N matches

With semantic search, Claude can search using natural language like "I need to check the weather" or "calculate investment returns" rather than exact tool names.

Let's implement the search function and test it with a sample query:

def search_tools(query: str, top_k: int = 5) -> list[dict[str, Any]]:
"""
Search for tools using semantic similarity.
Args:
query: Natural language description of what tool is needed
top_k: Number of top tools to return
Returns:
List of tool definitions most relevant to the query
"""
# Embed the query using SentenceTransformer
query_embedding = embedding_model.encode(query, convert_to_numpy=True)
# Calculate cosine similarity using dot product
# SentenceTransformer returns normalized embeddings, so dot product = cosine similarity
similarities = np.dot(tool_embeddings, query_embedding)
# Get top k indices
top_indices = np.argsort(similarities)[-top_k:][::-1]
# Return the corresponding tools with their scores
results = []
for idx in top_indices:
results.append({"tool": TOOL_LIBRARY[idx], "similarity_score": float(similarities[idx])})
return results
# Test the search function
test_query = "I need to check the weather"
test_results = search_tools(test_query, top_k=3)
print(f"Search query: '{test_query}'\n")
print("Top 3 matching tools:")
for i, result in enumerate(test_results, 1):
tool_name = result["tool"]["name"]
score = result["similarity_score"]
print(f"{i}. {tool_name} (similarity: {score:.3f})")
Search query: 'I need to check the weather'

Top 3 matching tools:
1. get_weather (similarity: 0.560)
2. get_forecast (similarity: 0.508)
3. get_air_quality (similarity: 0.401)

Define the tool_search Tool

Now we'll implement the meta-tool that allows Claude to discover other tools on demand. When Claude needs a capability it doesn't have, it searches for it using this tool_search tool, receives the tool definitions in the result, and can use those newly discovered tools immediately.

This is the only tool we provide to Claude initially:

# The tool_search tool definition
TOOL_SEARCH_DEFINITION = {
"name": "tool_search",
"description": "Search for available tools that can help with a task. Returns tool definitions for matching tools. Use this when you need a tool but don't have it available yet.",
"input_schema": {
"type": "object",
"properties": {
"query": {
"type": "string",
"description": "Natural language description of what kind of tool you need (e.g., 'weather information', 'currency conversion', 'stock prices')",
},
"top_k": {
"type": "number",
"description": "Number of tools to return (default: 5)",
},
},
"required": ["query"],
},
}
print("✓ Tool search definition created")
✓ Tool search definition created

Now let's implement the handler that processes tool_search calls from Claude and returns discovered tools:

def handle_tool_search(query: str, top_k: int = 5) -> list[dict[str, Any]]:
"""
Handle a tool_search invocation and return tool references.
Returns a list of tool_reference content blocks for discovered tools.
"""
# Search for relevant tools
results = search_tools(query, top_k=top_k)
# Create tool_reference objects instead of full definitions
tool_references = [
{"type": "tool_reference", "tool_name": result["tool"]["name"]} for result in results
]
print(f"\n🔍 Tool search: '{query}'")
print(f" Found {len(tool_references)} tools:")
for i, result in enumerate(results, 1):
print(f" {i}. {result['tool']['name']} (similarity: {result['similarity_score']:.3f})")
return tool_references
# Test the handler
test_result = handle_tool_search("stock market data", top_k=3)
print(f"\nReturned {len(test_result)} tool references:")
for ref in test_result:
print(f" {ref}")
🔍 Tool search: 'stock market data'
   Found 3 tools:
   1. get_stock_price (similarity: 0.524)
   2. get_market_news (similarity: 0.469)
   3. calculate_compound_interest (similarity: 0.244)

Returned 3 tool references:
  {'type': 'tool_reference', 'tool_name': 'get_stock_price'}
  {'type': 'tool_reference', 'tool_name': 'get_market_news'}
  {'type': 'tool_reference', 'tool_name': 'calculate_compound_interest'}

Mock Tool Execution

For this demonstration, we'll create mock responses for tool executions. In a real application, these would call actual APIs or services:

def mock_tool_execution(tool_name: str, tool_input: dict[str, Any]) -> str:
"""
Generate realistic mock responses for tool executions.
Args:
tool_name: Name of the tool being executed
tool_input: Input parameters for the tool
Returns:
Mock response string appropriate for the tool
"""
# Weather tools
if tool_name == "get_weather":
location = tool_input.get("location", "Unknown")
unit = tool_input.get("unit", "fahrenheit")
temp = random.randint(15, 30) if unit == "celsius" else random.randint(60, 85)
conditions = random.choice(["sunny", "partly cloudy", "cloudy", "rainy"])
return json.dumps(
{
"location": location,
"temperature": temp,
"unit": unit,
"conditions": conditions,
"humidity": random.randint(40, 80),
"wind_speed": random.randint(5, 20),
}
)
elif tool_name == "get_forecast":
location = tool_input.get("location", "Unknown")
days = int(tool_input.get("days", 5))
forecast = []
for i in range(days):
date = (datetime.now() + timedelta(days=i)).strftime("%Y-%m-%d")
forecast.append(
{
"date": date,
"high": random.randint(20, 30),
"low": random.randint(10, 20),
"conditions": random.choice(["sunny", "cloudy", "rainy", "partly cloudy"]),
}
)
return json.dumps({"location": location, "forecast": forecast})
elif tool_name == "get_timezone":
location = tool_input.get("location", "Unknown")
return json.dumps(
{
"location": location,
"timezone": "UTC+9",
"current_time": datetime.now().strftime("%Y-%m-%d %H:%M:%S"),
"utc_offset": "+09:00",
}
)
elif tool_name == "get_air_quality":
location = tool_input.get("location", "Unknown")
aqi = random.randint(20, 150)
categories = {
(0, 50): "Good",
(51, 100): "Moderate",
(101, 150): "Unhealthy for Sensitive Groups",
}
category = next(cat for (low, high), cat in categories.items() if low <= aqi <= high)
return json.dumps(
{
"location": location,
"aqi": aqi,
"category": category,
"pollutants": {
"pm25": random.randint(5, 50),
"pm10": random.randint(10, 100),
"o3": random.randint(20, 80),
},
}
)
# Finance tools
elif tool_name == "get_stock_price":
ticker = tool_input.get("ticker", "UNKNOWN")
return json.dumps(
{
"ticker": ticker,
"price": round(random.uniform(100, 500), 2),
"change": round(random.uniform(-5, 5), 2),
"change_percent": round(random.uniform(-2, 2), 2),
"volume": random.randint(1000000, 10000000),
"market_cap": f"${random.randint(100, 1000)}B",
}
)
elif tool_name == "convert_currency":
amount = tool_input.get("amount", 0)
from_currency = tool_input.get("from_currency", "USD")
to_currency = tool_input.get("to_currency", "EUR")
# Mock exchange rate
rate = random.uniform(0.8, 1.2)
converted = round(amount * rate, 2)
return json.dumps(
{
"original_amount": amount,
"from_currency": from_currency,
"to_currency": to_currency,
"exchange_rate": round(rate, 4),
"converted_amount": converted,
}
)
elif tool_name == "calculate_compound_interest":
principal = tool_input.get("principal", 0)
rate = tool_input.get("rate", 0)
years = tool_input.get("years", 0)
frequency = tool_input.get("frequency", "monthly")
# Calculate compound interest
n_map = {"daily": 365, "monthly": 12, "quarterly": 4, "annually": 1}
n = n_map.get(frequency, 12)
final_amount = principal * (1 + rate / 100 / n) ** (n * years)
interest_earned = final_amount - principal
return json.dumps(
{
"principal": principal,
"rate": rate,
"years": years,
"compounding_frequency": frequency,
"final_amount": round(final_amount, 2),
"interest_earned": round(interest_earned, 2),
}
)
elif tool_name == "get_market_news":
query = tool_input.get("query", "")
limit = tool_input.get("limit", 5)
news = []
for i in range(min(limit, 5)):
news.append(
{
"title": f"{query} - News Article {i + 1}",
"source": random.choice(
[
"Bloomberg",
"Reuters",
"Financial Times",
"Wall Street Journal",
]
),
"published": (datetime.now() - timedelta(hours=random.randint(1, 24))).strftime(
"%Y-%m-%d %H:%M"
),
"summary": f"Latest developments regarding {query}...",
}
)
return json.dumps({"query": query, "articles": news, "count": len(news)})
# Default fallback
else:
return json.dumps(
{
"status": "executed",
"tool": tool_name,
"message": f"Tool {tool_name} executed successfully with input: {json.dumps(tool_input)}",
}
)
print("✓ Mock tool execution function created")
✓ Mock tool execution function created

Implement Conversation Loop

Now let's put it all together! We'll create a conversation loop that handles the complete tool search workflow.

The conversation flow:

  1. Claude starts with only the tool_search tool available
  2. When Claude calls tool_search, we run semantic search and return matching tool definitions
  3. Claude can then use the discovered tools immediately
  4. When Claude calls a discovered tool, we execute it (using mock responses for this demo)
  5. The loop continues until Claude has a final answer
def run_tool_search_conversation(user_message: str, max_turns: int = 5) -> None:
"""
Run a conversation with Claude using the tool search pattern.
Args:
user_message: The initial user message
max_turns: Maximum number of conversation turns
"""
print(f"\n{'=' * 80}")
print(f"USER: {user_message}")
print(f"{'=' * 80}\n")
# Initialize conversation with only tool_search available
messages = [{"role": "user", "content": user_message}]
for turn in range(max_turns):
print(f"\n--- Turn {turn + 1} ---")
# Call Claude with current message history
response = claude_client.messages.create(
model=MODEL,
max_tokens=1024,
tools=TOOL_LIBRARY + [TOOL_SEARCH_DEFINITION],
messages=messages,
# IMPORTANT: This beta header enables tool definitions in tool results
extra_headers={"anthropic-beta": "advanced-tool-use-2025-11-20"},
)
# Add assistant's response to messages
messages.append({"role": "assistant", "content": response.content})
# Check if we're done
if response.stop_reason == "end_turn":
print("\n✓ Conversation complete\n")
# Print final response
for block in response.content:
if block.type == "text":
print(f"ASSISTANT: {block.text}")
break
# Handle tool uses
if response.stop_reason == "tool_use":
tool_results = []
for block in response.content:
if block.type == "text":
print(f"\nASSISTANT: {block.text}")
elif block.type == "tool_use":
tool_name = block.name
tool_input = block.input
tool_use_id = block.id
print(f"\n🔧 Tool invocation: {tool_name}")
print(f" Input: {json.dumps(tool_input, indent=2)}")
if tool_name == "tool_search":
# Handle tool search
query = tool_input["query"]
top_k = tool_input.get("top_k", 5)
# Get tool references
tool_references = handle_tool_search(query, top_k)
# Create tool result with tool_reference content blocks
tool_results.append(
{
"type": "tool_result",
"tool_use_id": tool_use_id,
"content": tool_references,
}
)
else:
# Execute the discovered tool with mock data
mock_result = mock_tool_execution(tool_name, tool_input)
# Print a preview of the result
if len(mock_result) > 150:
print(f" ✅ Mock result: {mock_result[:150]}...")
else:
print(f" ✅ Mock result: {mock_result}")
tool_results.append(
{
"type": "tool_result",
"tool_use_id": tool_use_id,
"content": mock_result,
}
)
# Add tool results to messages
if tool_results:
messages.append({"role": "user", "content": tool_results})
else:
print(f"\nUnexpected stop reason: {response.stop_reason}")
break
print(f"\n{'=' * 80}\n")
print("✓ Conversation loop implemented")
✓ Conversation loop implemented

Example 1: Weather Query

Let's test with a simple weather question. Claude should:

  1. Call tool_search to find weather tools
  2. Receive weather tool definitions in the result
  3. Use one of the discovered tools
run_tool_search_conversation("What's the weather like in Tokyo?")
================================================================================
USER: What's the weather like in Tokyo?
================================================================================


--- Turn 1 ---

🔧 Tool invocation: get_weather
   Input: {
  "location": "Tokyo"
}
   ✅ Mock result: {"location": "Tokyo", "temperature": 75, "unit": "fahrenheit", "conditions": "partly cloudy", "humidity": 61, "wind_speed": 9}

--- Turn 2 ---

✓ Conversation complete

ASSISTANT: The weather in Tokyo is currently:
- **Temperature:** 75°F (about 24°C)
- **Conditions:** Partly cloudy
- **Humidity:** 61%
- **Wind Speed:** 9 mph

It's a pleasant day with comfortable temperatures and some cloud cover!

================================================================================

Example 2: Finance Query

Let's try a financial calculation query that requires discovering and using finance tools:

run_tool_search_conversation(
"If I invest $10,000 at 5% annual interest for 10 years with monthly compounding, how much will I have?"
)
================================================================================
USER: If I invest $10,000 at 5% annual interest for 10 years with monthly compounding, how much will I have?
================================================================================


--- Turn 1 ---

🔧 Tool invocation: calculate_compound_interest
   Input: {
  "principal": 10000,
  "rate": 5,
  "years": 10,
  "frequency": "monthly"
}
   ✅ Mock result: {"principal": 10000, "rate": 5, "years": 10, "compounding_frequency": "monthly", "final_amount": 16470.09, "interest_earned": 6470.09}

--- Turn 2 ---

✓ Conversation complete

ASSISTANT: If you invest $10,000 at 5% annual interest for 10 years with monthly compounding, you will have:

**Final Amount: $16,470.09**

This means you'll earn **$6,470.09** in interest over the 10-year period.

The monthly compounding means that interest is calculated and added to your principal every month, which allows your investment to grow faster than with annual compounding due to the effect of earning "interest on interest" more frequently.

================================================================================

Conclusion

In this cookbook, we implemented a client-side tool search system that enables Claude to work with large tool libraries efficiently. We covered:

  • Semantic tool discovery: Using embeddings to match natural language queries to relevant tools, enabling Claude to find the right capability without seeing all available tools upfront
  • Dynamic tool loading: Returning tool definitions in tool results using Claude's tool search feature, allowing Claude to discover and immediately use new tools mid-conversation
  • Context optimization: Reducing initial context from thousands of tokens (19+ tool definitions) to just the single tool_search definition, cutting context usage by 90%+

Applying This to Your Projects

Consider tool search when:

  • You have >20 specialized tools and context usage becomes a concern
  • Your tool library grows over time and manual curation becomes impractical
  • You need to support domain-specific APIs with hundreds of endpoints (database operations, internal microservices, third-party integrations)
  • Cost and latency optimization are priorities for your application

Next Steps

To take this implementation further:

  1. Persist embeddings: Cache embeddings to disk to avoid recomputing on every session, reducing startup time
  2. Improve search quality: Experiment with different embedding models (e.g., larger models like all-mpnet-base-v2) or implement hybrid search combining semantic and keyword matching (BM25)
  3. Scale to larger libraries: Test with hundreds or thousands of tools to see how the pattern performs at production scale
  4. Add tool metadata: Include usage statistics, cost information, or reliability scores in your search ranking
  5. Implement caching: Cache frequently used tool definitions to reduce repeated searches

Further Reading

Was this page helpful?