Claude Cookbook

Note-saving tool with Pydantic and Anthropic tool use

Create validated tools using Pydantic models for type-safe Claude tool use interactions.

Alex Albert
Alex Albert
@alexalbertt
Published on April 12, 2024
Was this page helpful?

Note-Saving Tool with Pydantic and Anthropic Tool Use

In this example, we'll create a tool that saves a note with the author and metadata, and use Pydantic to validate the model's response when calling the tool. We'll define the necessary Pydantic models, process the tool call, and ensure that the model's response conforms to the expected schema.

Step 1: Set up the environment

First, let's install the required libraries and set up the Claude API client.

%pip install anthropic pydantic 'pydantic[email]'
from anthropic import Anthropic
from pydantic import BaseModel, EmailStr, Field
client = Anthropic()
MODEL_NAME = "claude-opus-5-5"

Step 2: Define the Pydantic models

We'll define Pydantic models to represent the expected schema for the note, author, and the model's response. This will allow us to validate and type-check the model's response when saving a note.

class Author(BaseModel):
name: str
email: EmailStr
class Note(BaseModel):
note: str
author: Author
tags: list[str] | None = None
priority: int = Field(ge=1, le=5, default=3)
is_public: bool = False
class SaveNoteResponse(BaseModel):
success: bool
message: str

Step 3: Define the client-side tool

Next, we'll define the client-side tool that our chatbot will use to save notes.

tools = [
{
"name": "save_note",
"description": "A tool that saves a note with the author and metadata.",
"input_schema": {
"type": "object",
"properties": {
"note": {"type": "string", "description": "The content of the note to be saved."},
"author": {
"type": "object",
"properties": {
"name": {"type": "string", "description": "The name of the author."},
"email": {
"type": "string",
"format": "email",
"description": "The email address of the author.",
},
},
"required": ["name", "email"],
},
"priority": {
"type": "integer",
"minimum": 1,
"maximum": 5,
"default": 3,
"description": "The priority level of the note (1-5).",
},
"is_public": {
"type": "boolean",
"default": False,
"description": "Indicates whether the note is publicly accessible.",
},
},
"required": ["note", "author"],
},
}
]

Step 4: Implement the note-saving tool

We'll create a dummy note saving function that just prints out that the note was saved successfully. If you actually want this note to be saved somewhere, you can implement this function.

def save_note(note: str, author: dict, priority: int = 3, is_public: bool = False) -> None:
print("Note saved successfully!")

Step 5: Process the tool call and generate the response

We'll create functions to process the tool call made by Claude and generate the response indicating the success of saving the note.

def process_tool_call(tool_name, tool_input):
if tool_name == "save_note":
note = Note(
note=tool_input["note"],
author=Author(name=tool_input["author"]["name"], email=tool_input["author"]["email"]),
priority=tool_input.get("priority", 3),
is_public=tool_input.get("is_public", False),
)
save_note(note.note, note.author.model_dump(), note.priority, note.is_public)
return SaveNoteResponse(success=True, message="Note saved successfully!")
def generate_response(save_note_response):
return f"Response: {save_note_response.message}"

Step 6: Interact with the chatbot

Now, let's create a function to interact with the chatbot. We'll send a user message, process the tool call made by Claude, generate the response, validate the model's response using Pydantic, and return the final response to the user.

def chatbot_interaction(user_message):
print(f"\n{'=' * 50}\nUser Message: {user_message}\n{'=' * 50}")
messages = [{"role": "user", "content": user_message}]
message = client.messages.create(
model=MODEL_NAME, max_tokens=4096, tools=tools, messages=messages
)
print("\nInitial Response:")
print(f"Stop Reason: {message.stop_reason}")
print(f"Content: {message.content}")
if message.stop_reason == "tool_use":
tool_use = next(block for block in message.content if block.type == "tool_use")
tool_name = tool_use.name
tool_input = tool_use.input
print(f"\nTool Used: {tool_name}")
print(f"Tool Input: {tool_input}")
save_note_response = process_tool_call(tool_name, tool_input)
print(f"Tool Result: {save_note_response}")
response = client.messages.create(
model=MODEL_NAME,
max_tokens=4096,
messages=[
{"role": "user", "content": user_message},
{"role": "assistant", "content": message.content},
{
"role": "user",
"content": [
{
"type": "tool_result",
"tool_use_id": tool_use.id,
"content": str(save_note_response),
}
],
},
],
tools=tools,
)
else:
response = message
final_response = next(
(block.text for block in response.content if hasattr(block, "text")),
None,
)
print(response.content)
print(f"\nFinal Response: {final_response}")
return final_response

Step 7: Test the chatbot

Let's test our chatbot with a sample query to save a note.

chatbot_interaction("""
Can you save a private note with the following details?
Note: Remember to buy milk and eggs.
Author: John Doe (johndoe@gmail.com)
Priority: 4
""")
==================================================
User Message: 
Can you save a private note with the following details?
Note: Remember to buy milk and eggs.
Author: John Doe (johndoe@gmail.com)
Priority: 4

==================================================

Initial Response:
Stop Reason: tool_use
Content: [ContentBlock(text='<thinking>\nThe relevant tool to use here is save_note, as the request is to save a note with specific details.\n\nLet\'s go through the parameters one-by-one:\n\nnote: The user provided the note content: "Remember to buy milk and eggs."\nauthor: The user provided the author details: \n{\n  "name": "John Doe",\n  "email": "johndoe@gmail.com"\n}\nis_public: While the user didn\'t explicitly specify, they asked for a "private note", so we can infer is_public should be false.\npriority: The user specified a priority of 4.\n\nAll the required parameters have been provided or can be reasonably inferred from the request. We have enough information to make the save_note call.\n</thinking>', type='text'), ContentBlockToolUse(id='toolu_015iteV2eC1C7aUodbkotfiS', input={'note': 'Remember to buy milk and eggs.', 'author': {'name': 'John Doe', 'email': 'johndoe@gmail.com'}, 'is_public': False, 'priority': 4}, name='save_note', type='tool_use')]

Tool Used: save_note
Tool Input: {'note': 'Remember to buy milk and eggs.', 'author': {'name': 'John Doe', 'email': 'johndoe@gmail.com'}, 'is_public': False, 'priority': 4}
Note saved successfully!
Tool Result: success=True message='Note saved successfully!'
[ContentBlock(text='Your private note has been saved successfully with the following details:\n\nNote: Remember to buy milk and eggs. \nAuthor: John Doe (johndoe@gmail.com)\nPriority: 4\nVisibility: Private\n\nPlease let me know if you need anything else!', type='text')]

Final Response: Your private note has been saved successfully with the following details:

Note: Remember to buy milk and eggs. 
Author: John Doe (johndoe@gmail.com)
Priority: 4
Visibility: Private

Please let me know if you need anything else!

'Your private note has been saved successfully with the following details:\n\nNote: Remember to buy milk and eggs. \nAuthor: John Doe (johndoe@gmail.com)\nPriority: 4\nVisibility: Private\n\nPlease let me know if you need anything else!'

In this example, we've created a tool that saves a note with the author and metadata. The chatbot uses the save_note tool to save the note, and Pydantic is used to validate the model's response when calling the tool. The Note, Author, and SaveNoteResponse models ensure that the tool input and the model's response conform to the expected schema.

By defining clear Pydantic models and using them to validate the model's response, we add an extra layer of reliability and safety when interacting with the chatbot and saving notes.

Was this page helpful?