Claude Cookbook

Using vision with tools

Combine Claude's vision with tools to extract structured data from images like nutrition labels.

Alex Albert
Alex Albert
@alexalbertt
Published on May 15, 2024
Was this page helpful?

Using Vision with Tools

In this recipe, we'll demonstrate how to combine Vision with tool use to analyze an image of a nutrition label and extract structured nutrition information using a custom tool.

Setup

First, let's install the necessary libraries and set up the Claude API client:

%pip install anthropic IPython
import base64
from anthropic import Anthropic
from IPython.display import Image
client = Anthropic()
MODEL_NAME = "claude-opus-5-5"

Defining the Nutrition Label Extraction Tool

Next, we'll define a custom tool called "print_nutrition_info" that extracts structured nutrition information from an image. The tool has properties for calories, total fat, cholesterol, total carbs, and protein:

nutrition_tool = {
"name": "print_nutrition_info",
"description": "Extracts nutrition information from an image of a nutrition label",
"input_schema": {
"type": "object",
"properties": {
"calories": {"type": "integer", "description": "The number of calories per serving"},
"total_fat": {
"type": "integer",
"description": "The amount of total fat in grams per serving",
},
"cholesterol": {
"type": "integer",
"description": "The amount of cholesterol in milligrams per serving",
},
"total_carbs": {
"type": "integer",
"description": "The amount of total carbohydrates in grams per serving",
},
"protein": {
"type": "integer",
"description": "The amount of protein in grams per serving",
},
},
"required": ["calories", "total_fat", "cholesterol", "total_carbs", "protein"],
},
}

Analyzing the Nutrition Label Image

Now, let's put it all together. We'll load a nutrition label image, pass it to Claude along with a prompt, and have Claude call the "print_nutrition_info" tool to extract the structured nutrition information into a nicely formatted JSON object:

Image(filename="../images/tool_use/nutrition_label.png")

Output image

def get_base64_encoded_image(image_path):
with open(image_path, "rb") as image_file:
binary_data = image_file.read()
base_64_encoded_data = base64.b64encode(binary_data)
base64_string = base_64_encoded_data.decode("utf-8")
return base64_string
message_list = [
{
"role": "user",
"content": [
{
"type": "image",
"source": {
"type": "base64",
"media_type": "image/png",
"data": get_base64_encoded_image("../images/tool_use/nutrition_label.png"),
},
},
{
"type": "text",
"text": "Please print the nutrition information from this nutrition label image.",
},
],
}
]
response = client.messages.create(
model=MODEL_NAME, max_tokens=4096, messages=message_list, tools=[nutrition_tool]
)
if response.stop_reason == "tool_use":
last_content_block = next(
(b for b in response.content if b.type == "tool_use"), response.content[-1]
)
if last_content_block.type == "tool_use":
tool_name = last_content_block.name
tool_inputs = last_content_block.input
print(f"=======Claude Wants To Call The {tool_name} Tool=======")
print(tool_inputs)
else:
print("No tool was called. This shouldn't happen!")
=======Claude Wants To Call The print_nutrition_info Tool=======
{'calories': 200, 'total_fat': 15, 'cholesterol': 30, 'total_carbs': 30, 'protein': 5}
Was this page helpful?